---
title: Features overview
url: https://platform.claude.com/docs/en/build-with-claude/overview
description: Explore Claude's advanced features and capabilities.
---

For each feature’s eligibility under zero data retention (ZDR) and HIPAA readiness, see [API and data retention](https://platform.claude.com/docs/en/manage-claude/api-and-data-retention#feature-eligibility).

For administration and governance, see the [Admin API](https://platform.claude.com/docs/en/manage-claude/admin-api), the [Usage and Cost Analytics API](https://platform.claude.com/docs/en/manage-claude/usage-cost-analytics-api), and the [Compliance API](https://platform.claude.com/docs/en/manage-claude/compliance-api).

## Platform features

Features of the Claude Platform that work across its APIs. Each feature’s page says where you can use it.

<Tip>
  You can discover which capabilities a model supports programmatically. The [Models API](https://platform.claude.com/docs/en/api/models/list) returns `max_input_tokens`, `max_tokens`, and a `capabilities` object for every available model.
</Tip>

| Feature | Description |
| :---- | :---- |
| [Advisor tool](https://platform.claude.com/docs/en/agents-and-tools/tool-use/advisor-tool) | Lets a faster executor model consult a more capable advisor model mid-generation for a plan or a course correction. |
| [Agent Skills](https://platform.claude.com/docs/en/agents-and-tools/agent-skills/overview) | Reusable packages of instructions, metadata and optional scripts that Claude uses automatically when they are relevant to a task. |
| ↳ [Custom Skills](https://platform.claude.com/docs/en/build-with-claude/skills-guide#managing-custom-skills) | Skills you write and upload to your workspace. |
| ↳ [Pre-built Agent Skills](https://platform.claude.com/docs/en/agents-and-tools/agent-skills/overview#pre-built-agent-skills) | Anthropic’s pre-built skills for PowerPoint, Excel, Word and PDF files. |
| [Batch processing](https://platform.claude.com/docs/en/build-with-claude/batch-processing) | Processes many Messages API requests asynchronously in one batch, at half the standard price. |
| [Browser and computer use SDK toolsets](https://platform.claude.com/docs/en/agents-and-tools/tool-use/browser-use-sdk) | Classes in the Python and TypeScript SDKs that connect the browser use or computer use tool to a browser or desktop that you supply. |
| [Browser use tool](https://platform.claude.com/docs/en/agents-and-tools/tool-use/browser-use-tool) | Lets Claude navigate, read, and interact with webpages in your own browser environment. |
| [Citations](https://platform.claude.com/docs/en/build-with-claude/citations) | Claude’s answers about your documents cite the exact passages that support each claim. |
| [Classifier refusals](https://platform.claude.com/docs/en/build-with-claude/refusals-and-fallback) | Safety classifiers on some models can decline a request; the decline comes back as a normal response, not an error. |
| ↳ [Client-side fallback](https://platform.claude.com/docs/en/build-with-claude/refusals-and-fallback/client-side-fallback) | A middleware in the Anthropic SDKs that retries a refused request on the fallback models you list. |
| ↳ [Fallback credit](https://platform.claude.com/docs/en/build-with-claude/fallback-credit) | Bills a retry of a refused request on another model as if the conversation had been on that model from the start, so you do not pay the prompt-cache write twice. |
| ↳ [Server-side fallback](https://platform.claude.com/docs/en/build-with-claude/refusals-and-fallback/server-side-fallback) | The API retries a refused request on a fallback model within the same call and returns one response. |
| [Computer use tool](https://platform.claude.com/docs/en/agents-and-tools/tool-use/computer-use-tool) | Gives Claude screenshot, mouse, and keyboard control of a desktop environment. |
| [Custom tools](https://platform.claude.com/docs/en/agents-and-tools/tool-use/define-tools) | Tools you define with a name, description and input schema. Claude asks to call them; your code runs them and returns the result. |
| [Data residency](https://platform.claude.com/docs/en/manage-claude/data-residency) | Controls for where model inference runs (inference geo) and where data is stored at rest (workspace geo). |
| [Effort](https://platform.claude.com/docs/en/build-with-claude/effort) | A setting that controls how many tokens Claude spends on a response, trading thoroughness for token efficiency. |
| ↳ [Per-message effort](https://platform.claude.com/docs/en/build-with-claude/effort-per-message) | Changing the effort level for later turns of a conversation with a per-message `output_config`, which keeps the prompt cache. |
| [Fast mode](https://platform.claude.com/docs/en/build-with-claude/fast-mode) | Up to 2.5 times more output tokens per second from supported models, at premium pricing. |
| [Files API](https://platform.claude.com/docs/en/build-with-claude/files) | Upload a file once and refer to it by `file_id` in later requests, and download files that skills or the code execution tool create. |
| [MCP connector](https://platform.claude.com/docs/en/agents-and-tools/mcp-connector) | Connect Claude to remote MCP servers so it can call their tools, without running your own MCP client. |
| ↳ [Client-side MCP helpers](https://platform.claude.com/docs/en/agents-and-tools/mcp-connector#client-side-mcp-helpers) | SDK helpers that convert between MCP types and Claude API types, for when you run your own MCP client, for example for local servers, prompts or resources. |
| [MCP tunnels](https://platform.claude.com/docs/en/agents-and-tools/mcp-tunnels/claude-platform/overview) | Connect Claude to MCP servers inside your private network over an outbound-only connection, with no inbound ports open. |
| [Mid-conversation system messages](https://platform.claude.com/docs/en/build-with-claude/mid-conversation-system-messages) | A system instruction added partway through a conversation, without changing the top-level system prompt or the cached prefix before it. |
| ↳ [Mid-conversation tool changes](https://platform.claude.com/docs/en/build-with-claude/mid-conversation-system-messages#mid-conversation-tool-changes) | Offer or withdraw tools partway through a conversation without changing the tools array, so the cached prefix stays valid. |
| ↳ [Turn-scoped system messages](https://platform.claude.com/docs/en/build-with-claude/mid-conversation-system-messages#turn-scoped-system-messages) | A mid-conversation system message that applies only until the next user message, then stays in the history but renders nothing and costs no input tokens. |
| [Multilingual support](https://platform.claude.com/docs/en/build-with-claude/multilingual-support) | Claude works in many languages, with strong performance relative to English. |
| [OpenTelemetry](https://platform.claude.com/docs/en/manage-claude/opentelemetry) | Traces your Messages API requests, tool uses, and Managed Agents sessions with OpenTelemetry spans from the Anthropic SDK and the Claude API. |
| ↳ [API tracing](https://platform.claude.com/docs/en/manage-claude/opentelemetry/api) | OpenTelemetry spans that the Claude API sends to your observability platform for each model request and tool use that it runs. |
| ↳ [SDK tracing](https://platform.claude.com/docs/en/manage-claude/opentelemetry/sdk) | OpenTelemetry spans that the Anthropic SDK emits in your application for each request it sends and each tool that its tool runner runs. |
| [Parallel tool use](https://platform.claude.com/docs/en/agents-and-tools/tool-use/parallel-tool-use) | Claude can call several tools in one response. |
| [PDF support](https://platform.claude.com/docs/en/build-with-claude/pdf-support) | Send PDFs to Claude so it can read the text, pictures, charts and tables in them. |
| [Programmatic tool calling](https://platform.claude.com/docs/en/agents-and-tools/tool-use/programmatic-tool-calling) | Lets Claude call your tools from code in the code execution container, instead of one model round trip for each call. |
| [Prompt caching](https://platform.claude.com/docs/en/build-with-claude/prompt-caching) | Reuses a cached prompt prefix from a recent request to reduce processing time and cost. |
| ↳ [1-hour duration](https://platform.claude.com/docs/en/build-with-claude/prompt-caching#1-hour-cache-duration) | A 1-hour prompt cache lifetime, for a higher cache write price than the 5-minute default. |
| ↳ [5-minute duration (default)](https://platform.claude.com/docs/en/build-with-claude/prompt-caching#how-prompt-caching-works) | The default prompt cache lifetime. Each use of the cached content refreshes it at no extra cost. |
| ↳ [Automatic caching](https://platform.claude.com/docs/en/build-with-claude/prompt-caching#automatic-caching) | Prompt caching with one top-level `cache_control` field: the cache breakpoint goes on the last cacheable block and moves forward as the conversation grows. |
| ↳ [Cache diagnostics](https://platform.claude.com/docs/en/build-with-claude/cache-diagnostics) | Compares a request with your previous one and reports where the prompt prefix changed, to explain cache misses. |
| ↳ [Explicit cache breakpoints](https://platform.claude.com/docs/en/build-with-claude/prompt-caching#explicit-cache-breakpoints) | Prompt caching with `cache_control` on individual content blocks, to choose exactly what is cached. |
| [SDK middleware](https://platform.claude.com/docs/en/cli-sdks-libraries/middleware) | A hook in the Anthropic SDKs that runs your code before each request is sent and after its response is received. |
| [Search results](https://platform.claude.com/docs/en/build-with-claude/search-results) | Content blocks that hold your own search results, with a source and title, so Claude can cite them the same way it cites web search results. |
| [Service tiers](https://platform.claude.com/docs/en/api/service-tiers) | Lets a request use your organization’s Priority Tier capacity. |
| [Session budgets](https://platform.claude.com/docs/en/managed-agents/budgets) | A hard spending limit in US dollars on one session, measured at public list prices. |
| [Streaming refusals](https://platform.claude.com/docs/en/test-and-evaluate/strengthen-guardrails/handle-streaming-refusals) | A streamed response ends with `stop_reason` `"refusal"` when streaming classifiers stop it for a possible policy violation. |
| [Structured outputs](https://platform.claude.com/docs/en/build-with-claude/structured-outputs) | Makes Claude’s response follow a JSON schema that you give. |
| [Task budgets](https://platform.claude.com/docs/en/build-with-claude/task-budgets) | Tells Claude how many tokens it has for a full agentic loop, so it can plan its work and finish before the budget runs out. |
| [Thinking](https://platform.claude.com/docs/en/build-with-claude/thinking) | Claude works through a problem in thinking blocks before it writes its answer. |
| ↳ [Adaptive thinking](https://platform.claude.com/docs/en/build-with-claude/thinking/adaptive) | Thinking mode in which Claude decides, for each request, whether to think and how much. |
| ↳ [Extended thinking](https://platform.claude.com/docs/en/build-with-claude/extended-thinking) | Manual thinking mode in which you set a fixed thinking token budget (`budget_tokens`) on each request. |
| ↳ [Interleaved thinking](https://platform.claude.com/docs/en/build-with-claude/thinking/interleaved) | Claude thinks between tool calls, about each result, before it acts. |
| ↳ [Preserved thinking](https://platform.claude.com/docs/en/build-with-claude/preserved-thinking) | Claude uses thinking blocks from earlier turns only if the current model can read them and nothing before them (system prompt, tools, earlier messages) has changed. |
| ↳ [Progress updates](https://platform.claude.com/docs/en/build-with-claude/thinking/progress-updates) | Short notes that Claude writes between tool calls, returned as text while the reasoning stays hidden. |
| ↳ [Thinking titles](https://platform.claude.com/docs/en/build-with-claude/thinking/titles) | Short status lines that say what Claude is working on, streamed while it thinks. |
| ↳ [Turning off thinking](https://platform.claude.com/docs/en/build-with-claude/thinking/turn-off) | Answer with no up-front thinking, on the models that allow it. |
| [Threshold compaction](https://platform.claude.com/docs/en/build-with-claude/compaction-threshold) | Automatic compaction: when a conversation reaches a token threshold, the API summarizes older context inside the request. |
| [Token counting](https://platform.claude.com/docs/en/build-with-claude/token-counting) | Counts the tokens in a message before you send it to Claude. |
| [Tool runner](https://platform.claude.com/docs/en/agents-and-tools/tool-use/tool-runner) | An SDK helper that runs the tool-use loop for you: it runs your tools when Claude calls them and sends the results back. |
| [Tool search tool](https://platform.claude.com/docs/en/agents-and-tools/tool-use/tool-search-tool) | Lets Claude search your tool catalog and load only the tool definitions it needs. |
| [Vision (images)](https://platform.claude.com/docs/en/build-with-claude/vision) | Claude can read and analyze images that you send to it. |
| [Web domain restrictions](https://platform.claude.com/docs/en/managed-agents/tools-web-restrictions) | Lists of allowed or blocked domains that control which sites the web search and web fetch tools can reach. |
| [Web fetch tool](https://platform.claude.com/docs/en/agents-and-tools/tool-use/web-fetch-tool) | A server tool that lets Claude get the full content of web pages and PDF documents at given URLs. |
| ↳ [Dynamic filtering](https://platform.claude.com/docs/en/agents-and-tools/tool-use/web-fetch-tool#dynamic-filtering) | Claude writes and runs code that filters fetched content before it reaches the context window. |
| [Web search tool](https://platform.claude.com/docs/en/agents-and-tools/tool-use/web-search-tool) | A server tool that lets Claude search the web for current information. |
| ↳ [Dynamic filtering](https://platform.claude.com/docs/en/agents-and-tools/tool-use/web-search-tool#dynamic-filtering) | Claude writes and runs code that filters search results before they reach the context window. |

## Messages API features

| Feature | Description |
| :---- | :---- |
| [Apple Foundation Models](https://platform.claude.com/docs/en/cli-sdks-libraries/libraries/apple-foundation-models) | A Swift package that makes Claude available as a language model in Apple’s Foundation Models framework. |
| [Async tools](https://platform.claude.com/docs/en/agents-and-tools/tool-use/async-tools) | Answer a slow tool call right away, let Claude keep working, and send the tool’s result when it’s ready. |
| [Bash tool](https://platform.claude.com/docs/en/agents-and-tools/tool-use/bash-tool) | Lets Claude request shell commands, which run in a bash session that keeps its state between commands. |
| [Code execution tool](https://platform.claude.com/docs/en/agents-and-tools/tool-use/code-execution-tool) | Lets Claude run Python and Bash code in a sandboxed container. |
| [Context editing](https://platform.claude.com/docs/en/build-with-claude/context-editing) | Clears selected content, such as old tool results or old thinking blocks, from the conversation history as it grows. |
| [Enterprise Frontier Safeguards](https://platform.claude.com/docs/en/manage-claude/enterprise-frontier-safeguards/overview) | Zero Data Retention (ZDR) for eligible organizations that use Claude’s most capable models. Sealed Safety Data, the encrypted copies of your prompts and responses, is written to storage that you own. Anthropic Human Review is always off, so your own team reviews flagged cases that automated safety monitoring finds. |
| ↳ [Enterprise Frontier Safeguards for customer traffic](https://platform.claude.com/docs/en/manage-claude/enterprise-frontier-safeguards/platforms) | Lets an approved company offer Enterprise Frontier Safeguards to its own eligible customers. |
| ↳ [Safety Cases API](https://platform.claude.com/docs/en/manage-claude/enterprise-frontier-safeguards/safety-cases-api) | Lets your own tools list Safety Cases, read their flagged messages, and send your team’s response. |
| [Forced tool use](https://platform.claude.com/docs/en/agents-and-tools/tool-use/define-tools#forcing-tool-use) | Makes Claude call a tool, or one specific tool, instead of answering directly. |
| [Linked billing](https://platform.claude.com/docs/en/manage-claude/oauth-apps/linked-billing) | Lets your customers pay for the Claude usage in your product through their own Claude organization. |
| [Memory tool](https://platform.claude.com/docs/en/agents-and-tools/tool-use/memory-tool) | Lets Claude store and read information across conversations in a directory of memory files. |
| ↳ [Memory tool helpers](https://platform.claude.com/docs/en/agents-and-tools/tool-use/memory-tool#implement-the-memory-handler) | SDK helpers that handle the memory tool’s interface and tool-use loop, so your code supplies only the storage. |
| [Message streaming](https://platform.claude.com/docs/en/build-with-claude/streaming) | Receiving a Messages API response incrementally, as server-sent events, while it is generated. |
| ↳ [Fine-grained tool streaming](https://platform.claude.com/docs/en/agents-and-tools/tool-use/fine-grained-tool-streaming) | Streams a tool’s input to your client as Claude writes it, without the server first buffering and checking the JSON. On models later than Claude 5.5, a strict tool’s input can arrive in larger parts or all at once. |
| [Message threads](https://platform.claude.com/docs/en/build-with-claude/message-threads) | Give long-running agents a faster time to first token, especially in long conversations, by sending only the new messages on each request. |
| [On-demand compaction](https://platform.claude.com/docs/en/build-with-claude/compaction-on-demand) | Replaces the earlier messages of a conversation with a summary that Claude writes when your application asks for it. |
| ↳ [Background compaction](https://platform.claude.com/docs/en/build-with-claude/compaction-background) | Runs the on-demand compaction request while the conversation continues on its full history, then swaps in the summary when it arrives. |
| ↳ [Compaction and preserved thinking](https://platform.claude.com/docs/en/build-with-claude/compaction-thinking-blocks) | Thinking blocks in the turns you keep after on-demand compaction can stay valid, under stated conditions, on models with preserved thinking. |
| ↳ [Keep-tail compaction](https://platform.claude.com/docs/en/build-with-claude/compaction-keep-recent-turns) | On-demand compaction that summarizes the older turns and keeps the last few turns word for word after the summary. |
| ↳ [Tool runner compaction helper](https://platform.claude.com/docs/en/build-with-claude/compaction-on-demand#compact-in-a-loop) | A method on the SDK tool runner that sends the compaction request for you once the current turn and its tool calls finish. |
| [OpenAI SDK compatibility](https://platform.claude.com/docs/en/cli-sdks-libraries/libraries/openai-sdk) | A compatibility layer that lets you call the Claude API with the OpenAI SDK, meant for testing and comparing models. |
| [Resumable Messages](https://platform.claude.com/docs/en/build-with-claude/resumption) | Continues a long response from where it stopped, with a resumption token. |
| [Strict tool use](https://platform.claude.com/docs/en/agents-and-tools/tool-use/strict-tool-use) | Makes Claude’s tool inputs follow the tool’s JSON Schema. |
| [Text editor tool](https://platform.claude.com/docs/en/agents-and-tools/tool-use/text-editor-tool) | Lets Claude view, create, and edit text files with an Anthropic-defined tool. |
| [Typed structured output helpers](https://platform.claude.com/docs/en/build-with-claude/structured-outputs#usage) | SDK helpers that build the JSON schema from a type in your code and parse Claude’s response into that type. |

## Managed Agents features

| Feature | Description |
| :---- | :---- |
| [Agent configurations](https://platform.claude.com/docs/en/managed-agents/agent-setup) | A reusable, versioned configuration of the model, system prompt, tools, MCP servers and skills that a session runs. |
| [Agent toolset](https://platform.claude.com/docs/en/managed-agents/tools) | A set of built-in tools (bash, read, write, edit, glob, grep, web fetch and web search) that the agent uses in its sandbox. |
| [Async tools in Claude Managed Agents](https://platform.claude.com/docs/en/managed-agents/async-tools) | Let the agent keep working and respond to your messages while its tool calls run. |
| [Cloud sandboxes](https://platform.claude.com/docs/en/managed-agents/environments) | Isolated Linux containers on Anthropic-managed infrastructure where a session’s tools and code run. |
| [Console agent builder](https://platform.claude.com/docs/en/managed-agents/onboarding) | A visual interface in the Claude Console to create, configure and test agents. |
| [Dreams](https://platform.claude.com/docs/en/managed-agents/dreams) | A job that reads a memory store and past session transcripts and writes a new, reorganized memory store. |
| [Event deltas](https://platform.claude.com/docs/en/managed-agents/event-deltas) | Live previews of the agent’s response text on the session event stream while the model is still generating it. |
| [GitHub access](https://platform.claude.com/docs/en/managed-agents/github) | Access to GitHub from a session: repositories mounted in the sandbox, and the GitHub MCP server for pull requests. |
| [Memory stores](https://platform.claude.com/docs/en/managed-agents/memory) | Collections of text documents that an agent reads and writes, so that information persists across sessions. |
| [Multiagent orchestration](https://platform.claude.com/docs/en/managed-agents/multiagent-orchestration) | Lets the agent of a session hand work to other agents, as subagents or in workflows, and consult an advisor model. |
| ↳ [Dynamic workflows](https://platform.claude.com/docs/en/managed-agents/workflow-runs) | Programs that an agent writes to run many agents in the background and combine their results. |
| ↳ [Session threads](https://platform.claude.com/docs/en/managed-agents/session-threads) | The thread in which each agent of a multiagent session works, which you can list, stream, interrupt and archive. |
| [Outcomes](https://platform.claude.com/docs/en/managed-agents/define-outcomes) | A target result for a session, with a rubric that a separate grader uses to check the agent’s work until the target is met. |
| [Permission policies](https://platform.claude.com/docs/en/managed-agents/permission-policies) | Settings that control whether each call to the agent’s built-in, MCP, and custom tools is allowed, waits for your approval, or is checked by the server. |
| [Scheduled deployments](https://platform.claude.com/docs/en/managed-agents/scheduled-deployments) | Runs an agent on a cron schedule, so that the agent starts sessions by itself. |
| [Self-hosted Claude Managed Agents](https://platform.claude.com/docs/en/managed-agents/self-hosted) | The whole Managed Agents service on your own infrastructure: you host the API, the agent loop, the storage, and the sandboxes. |
| [Self-hosted sandboxes](https://platform.claude.com/docs/en/managed-agents/self-hosted-sandboxes) | Sandboxes on your own infrastructure that run the agent’s tool calls, while Claude still runs on Anthropic’s side. |
| ↳ [Memory stores in self-hosted sandboxes](https://platform.claude.com/docs/en/managed-agents/self-hosted-sandboxes-memory) | Memory stores that your worker downloads into a self-hosted sandbox and syncs back to the store. |
| ↳ [Prebuilt self-hosted workers](https://platform.claude.com/docs/en/managed-agents/self-hosted-sandboxes-workers) | Workers in the `ant` CLI and the Python, TypeScript, and Go SDKs that claim sessions from a self-hosted environment and run their tool calls. |
| [Session viewer](https://platform.claude.com/docs/en/managed-agents/session-observability) | A session viewer in the Claude Console and per-session usage totals, to see what an agent did and what it used. |
| [Vaults](https://platform.claude.com/docs/en/managed-agents/vaults) | Stores of per-user credentials for third-party services that you register once and reference by ID when you create a session. |
| ↳ [Workload authorization grants](https://platform.claude.com/docs/en/managed-agents/workload-authorization-grants) | Short-lived signed grants that let an agent call an OAuth-protected MCP server as itself, with no secret for you to store. |
| [Webhooks](https://platform.claude.com/docs/en/managed-agents/webhooks) | Notifications to your HTTPS endpoint when events happen in your Managed Agents resources, such as a change in a session’s status. |