---
title: Stop reasons and fallback
url: https://platform.claude.com/docs/en/build-with-claude/handling-stop-reasons
description: Learn what each stop_reason value means and how to handle truncation, tool use, paused turns, and refusals in your application.
---

Every Messages API response includes a [`stop_reason`](https://platform.claude.com/docs/en/api/messages/create#message.stop_reason) field that tells you why Claude stopped generating. Check this field to decide whether to use the response as-is, continue the conversation, retry, or fall back to another model.

For the full response schema, see the [Messages API reference](https://platform.claude.com/docs/en/api/messages/create).

## Quick reference

| Value | When it occurs | What to do |
| ----- | ----- | ----- |
| [`end_turn`](https://platform.claude.com/docs/en/build-with-claude/handling-stop-reasons#end-turn) | Claude completed its response naturally. | Use the response. With async tools, a tool call can still be running: [send the call’s result when it’s ready](https://platform.claude.com/docs/en/agents-and-tools/tool-use/make-tool-calls-async#continue-after-claude-ends-its-turn). |
| [`max_tokens`](https://platform.claude.com/docs/en/build-with-claude/handling-stop-reasons#max-tokens) | The response reached your `max_tokens` limit. | Raise `max_tokens` or [continue the response](https://platform.claude.com/docs/en/build-with-claude/handling-stop-reasons#ensuring-complete-responses). |
| [`stop_sequence`](https://platform.claude.com/docs/en/build-with-claude/handling-stop-reasons#stop-sequence) | Claude emitted one of your `stop_sequences`. | Read `stop_sequence` to see which one fired. |
| [`tool_use`](https://platform.claude.com/docs/en/build-with-claude/handling-stop-reasons#tool-use) | Claude is calling a tool. | Run the tool and return the result. A server tool call still missing its result block completes in a later response. |
| [`pause_turn`](https://platform.claude.com/docs/en/build-with-claude/handling-stop-reasons#pause-turn) | A server-tool loop reached its iteration limit. | Send the assistant content back to continue. |
| [`refusal`](https://platform.claude.com/docs/en/build-with-claude/handling-stop-reasons#refusal) | Claude declined to respond. | Read `stop_details` and [retry on a fallback model](https://platform.claude.com/docs/en/build-with-claude/refusals-and-fallback). |
| [`model_context_window_exceeded`](https://platform.claude.com/docs/en/build-with-claude/handling-stop-reasons#model-context-window-exceeded) | The response filled the model’s context window. | Treat the response as truncated. |
| [`server_timeout`](https://platform.claude.com/docs/en/build-with-claude/handling-stop-reasons#server-timeout) (beta) | The API ended a request with Resumable Messages enabled at or before its [server timeout](https://platform.claude.com/docs/en/build-with-claude/resumption-requests#server-timeout). | Treat the response as truncated. [Resume the turn](https://platform.claude.com/docs/en/build-with-claude/resumption#resume-a-turn) if `stop_details.resumption` has the type `available`. |
| [`schema_enforcement_failed`](https://platform.claude.com/docs/en/build-with-claude/handling-stop-reasons#schema-enforcement-failed) | In rare cases, the output doesn’t match your schema. | Discard the response, and don’t run its tool calls. |

With Resumable Messages, which are in beta, one turn can span several requests. If a request enables them, follow [Resumable Messages](https://platform.claude.com/docs/en/build-with-claude/resumption) instead of this page’s steps and samples for `max_tokens`, `tool_use`, `pause_turn`, `refusal`, and `model_context_window_exceeded`.

## The stop\_reason field

The `stop_reason` field is part of every successful Messages API response. Unlike errors, which indicate failures in processing your request, `stop_reason` tells you why Claude completed its response generation.

```json Example response
{
  "id": "msg_01234",
  "type": "message",
  "role": "assistant",
  "content": [
    {
      "type": "text",
      "text": "Here's the answer to your question..."
    }
  ],
  "stop_reason": "end_turn",
  "stop_sequence": null,
  "stop_details": null,
  "usage": {
    "input_tokens": 100,
    "output_tokens": 50
  }
}
```

## Stop reason values

### end\_turn

The most common stop reason. Indicates Claude completed its response naturally.

<CodeGroup>
  ```bash cURL
  curl https://api.anthropic.com/v1/messages \
    -H "x-api-key: $ANTHROPIC_API_KEY" \
    -H "anthropic-version: 2026-10-21" \
    -H "content-type: application/json" \
    -d '{
      "model": "claude-opus-5-6",
      "max_tokens": 1024,
      "messages": [{"role": "user", "content": "Hello!"}]
    }'
  ```

  ```bash CLI
  ant messages create \
    --model claude-opus-5-6 \
    --max-tokens 1024 \
    --message '{role: user, content: "Hello!"}'
  ```

  ```python Python
  client = anthropic.Anthropic()

  response = client.messages.create(
      model="claude-opus-5-6",
      max_tokens=1024,
      messages=[{"role": "user", "content": "Hello!"}],
  )
  if response.stop_reason == "end_turn":
      # Process the complete response
      for block in response.content:
          if block.type == "text":
              print(block.text)
  ```

  ```typescript TypeScript
  const client = new Anthropic();

  const response = await client.messages.create({
    model: "claude-opus-5-6",
    max_tokens: 1024,
    messages: [{ role: "user", content: "Hello!" }]
  });

  if (response.stop_reason === "end_turn") {
    // Process the complete response
    const textBlock = response.content.find((block) => block.type === "text");
    console.log(textBlock?.text);
  }
  ```

  ```csharp C#
  AnthropicClient client = new();

  var response = await client.Messages.Create(new MessageCreateParams
  {
      Model = Model.ClaudeOpus5_6,
      MaxTokens = 1024,
      Messages = [new UserMessageParam { Content = "Hello!" }]
  });

  if (response.StopReason == "end_turn")
  {
      // Process the complete response
      foreach (var block in response.Content)
      {
          if (block.TryPickText(out var textBlock))
          {
              Console.WriteLine(textBlock.Text);
          }
      }
  }
  ```

  ```go Go
  client := anthropic.NewClient()

  response, err := client.Messages.New(context.TODO(), anthropic.MessageNewParams{
  	Model:     anthropic.ModelClaudeOpus5_6,
  	MaxTokens: 1024,
  	Messages: []anthropic.MessageParam{
  		anthropic.NewUserMessage(anthropic.NewTextBlock("Hello!")),
  	},
  })
  if err != nil {
  	log.Fatal(err)
  }

  if response.StopReason == "end_turn" {
  	// Process the complete response
  	for _, block := range response.Content {
  		if textBlock, ok := block.AsAny().(anthropic.TextBlock); ok {
  			fmt.Println(textBlock.Text)
  		}
  	}
  }
  ```

  ```java Java
  AnthropicClient client = AnthropicOkHttpClient.fromEnv();

  Message response = client.messages().create(
      MessageCreateParams.builder()
          .model(Model.CLAUDE_OPUS_5_6)
          .maxTokens(1024L)
          .addUserMessage("Hello!")
          .build()
  );

  if (response.stopReason().map(StopReason.END_TURN::equals).orElse(false)) {
      // Process the complete response
      response.content().stream()
          .flatMap(block -> block.text().stream())
          .forEach(textBlock -> IO.println(textBlock.text()));
  }
  ```

  ```php PHP
  $client = new Client();

  $response = $client->messages->create(
      maxTokens: 1024,
      messages: [['role' => 'user', 'content' => 'Hello!']],
      model: 'claude-opus-5-6',
  );

  if ($response->stopReason === 'end_turn') {
      // Process the complete response
      foreach ($response->content as $block) {
          if ($block->type === 'text') {
              echo $block->text, PHP_EOL;
          }
      }
  }
  ```

  ```ruby Ruby
  client = Anthropic::Client.new

  response = client.messages.create(
    model: Anthropic::Model::CLAUDE_OPUS_5_6,
    max_tokens: 1024,
    messages: [{ role: "user", content: "Hello!" }]
  )

  if response.stop_reason == :end_turn
    # Process the complete response
    response.content.each do |block|
      puts block.text if block.type == :text
    end
  end
  ```

  ```rust Rust
  let client = Client::from_env()?;

  let question = MessageParam::user("Hello!");
  let params = MessageCreateParams::builder()
      .model(Model::ClaudeOpus5_6)
      .max_tokens(1024)
      .messages([question])
      .build();
  let response = client.messages().create(params).await?;

  if response.stop_reason == Some(StopReason::EndTurn) {
      // Process the complete response
      println!("{}", response.text());
  }
  ```
</CodeGroup>

If you use [async tools](https://platform.claude.com/docs/en/agents-and-tools/tool-use/async-tools), Claude can end its turn while a tool call that you answered with `status: "running"` hasn’t finished. The samples on this page don’t wait for such a call, so follow [Continue after Claude ends its turn](https://platform.claude.com/docs/en/agents-and-tools/tool-use/make-tool-calls-async#continue-after-claude-ends-its-turn) in Make tool calls async instead.

<Accordion title="Empty responses with end_turn">
  Sometimes Claude returns an empty response (exactly 2–3 tokens with no content) with `stop_reason: "end_turn"`. This typically occurs when Claude determines that the assistant turn is complete, particularly after tool results.

  **Common causes:**

  * Adding text blocks immediately after tool results (the history then shows user text after every tool result, so Claude ends its turn to follow that pattern)
  * Sending Claude’s completed response back without adding anything (Claude already determined it’s done, so it will remain done)

  **How to prevent empty responses:**

  <CodeGroup exclude="shell">
    ```python Python
    # INCORRECT: Adding text immediately after tool_result
    messages = [
        {"role": "user", "content": "Calculate the sum of 1234 and 5678"},
        {
            "role": "assistant",
            "content": [
                {
                    "type": "tool_use",
                    "id": "toolu_123",
                    "name": "calculator",
                    "input": {"operation": "add", "a": 1234, "b": 5678},
                }
            ],
        },
        {
            "role": "user",
            "content": [
                {"type": "tool_result", "tool_use_id": "toolu_123", "content": "6912"},
                {
                    "type": "text",
                    "text": "Here's the result",  # Don't add text after tool_result
                },
            ],
        },
    ]

    # CORRECT: Send tool results directly without additional text
    messages = [
        {"role": "user", "content": "Calculate the sum of 1234 and 5678"},
        {
            "role": "assistant",
            "content": [
                {
                    "type": "tool_use",
                    "id": "toolu_123",
                    "name": "calculator",
                    "input": {"operation": "add", "a": 1234, "b": 5678},
                }
            ],
        },
        {
            "role": "user",
            "content": [
                {"type": "tool_result", "tool_use_id": "toolu_123", "content": "6912"}
            ],
        },  # Only the tool_result, no additional text
    ]
    ```

    ```typescript TypeScript
    // INCORRECT: Adding text immediately after tool_result
    let messages: Anthropic.MessageParam[] = [
      { role: "user", content: "Calculate the sum of 1234 and 5678" },
      {
        role: "assistant",
        content: [
          {
            type: "tool_use",
            id: "toolu_123",
            name: "calculator",
            input: { operation: "add", a: 1234, b: 5678 }
          }
        ]
      },
      {
        role: "user",
        content: [
          { type: "tool_result", tool_use_id: "toolu_123", content: "6912" },
          { type: "text", text: "Here's the result" } // Don't add text after tool_result
        ]
      }
    ];

    // CORRECT: Send tool results directly without additional text
    messages = [
      { role: "user", content: "Calculate the sum of 1234 and 5678" },
      {
        role: "assistant",
        content: [
          {
            type: "tool_use",
            id: "toolu_123",
            name: "calculator",
            input: { operation: "add", a: 1234, b: 5678 }
          }
        ]
      },
      {
        role: "user",
        // Only the tool_result, no additional text
        content: [{ type: "tool_result", tool_use_id: "toolu_123", content: "6912" }]
      }
    ];
    ```

    ```csharp C#
    using System.Text.Json;
    using Anthropic.Models.Messages;

    var input = JsonSerializer.Deserialize<Dictionary<string, JsonElement>>(
        """{"operation":"add","a":1234,"b":5678}"""
    )!;

    // INCORRECT: Adding text immediately after tool_result
    List<MessageParam> messages =
    [
        new UserMessageParam { Content = "Calculate the sum of 1234 and 5678" },
        new AssistantMessageParam
        {
            Content = new List<ContentBlockParam>
            {
                new ToolUseBlockParam { ID = "toolu_123", Name = "calculator", Input = input }
            }
        },
        new UserMessageParam
        {
            Content = new List<ContentBlockParam>
            {
                new ToolResultBlockParam { ToolUseID = "toolu_123", Content = "6912" },
                new TextBlockParam { Text = "Here's the result" } // Don't add text after tool_result
            }
        }
    ];

    // CORRECT: Send tool results directly without additional text
    messages =
    [
        new UserMessageParam { Content = "Calculate the sum of 1234 and 5678" },
        new AssistantMessageParam
        {
            Content = new List<ContentBlockParam>
            {
                new ToolUseBlockParam { ID = "toolu_123", Name = "calculator", Input = input }
            }
        },
        new UserMessageParam
        {
            // Only the tool_result, no additional text
            Content = new List<ContentBlockParam>
            {
                new ToolResultBlockParam { ToolUseID = "toolu_123", Content = "6912" }
            }
        }
    ];
    ```

    ```go Go
    input := map[string]any{"operation": "add", "a": 1234, "b": 5678}

    // INCORRECT: Adding text immediately after tool_result
    messages := []anthropic.MessageParam{
    	anthropic.NewUserMessage(anthropic.NewTextBlock("Calculate the sum of 1234 and 5678")),
    	anthropic.NewAssistantMessage(
    		anthropic.NewToolUseBlock("toolu_123", input, "calculator"),
    	),
    	anthropic.NewUserMessage(
    		anthropic.NewToolResultBlock("toolu_123", "6912", false),
    		anthropic.NewTextBlock("Here's the result"), // Don't add text after tool_result
    	),
    }

    // CORRECT: Send tool results directly without additional text
    messages = []anthropic.MessageParam{
    	anthropic.NewUserMessage(anthropic.NewTextBlock("Calculate the sum of 1234 and 5678")),
    	anthropic.NewAssistantMessage(
    		anthropic.NewToolUseBlock("toolu_123", input, "calculator"),
    	),
    	// Only the tool_result, no additional text
    	anthropic.NewUserMessage(
    		anthropic.NewToolResultBlock("toolu_123", "6912", false),
    	),
    }
    ```

    ```java Java
    ToolUseBlockParam toolUse = ToolUseBlockParam.builder()
        .id("toolu_123")
        .name("calculator")
        .input(ToolUseBlockParam.Input.builder()
            .putAdditionalProperty("operation", JsonValue.from("add"))
            .putAdditionalProperty("a", JsonValue.from(1234))
            .putAdditionalProperty("b", JsonValue.from(5678))
            .build())
        .build();

    // INCORRECT: Adding text immediately after tool_result
    List<MessageParam> messages = List.of(
        MessageParam.ofUser("Calculate the sum of 1234 and 5678"),
        MessageParam.ofAssistantOfContentBlockParams(List.of(ContentBlockParam.ofToolUse(toolUse))),
        MessageParam.ofUserOfContentBlockParams(List.of(
            ContentBlockParam.ofToolResult(
                ToolResultBlockParam.builder()
                    .toolUseId("toolu_123")
                    .content("6912")
                    .build()),
            // Don't add text after tool_result
            ContentBlockParam.ofText(TextBlockParam.builder()
                .text("Here's the result")
                .build())
        ))
    );

    // CORRECT: Send tool results directly without additional text
    messages = List.of(
        MessageParam.ofUser("Calculate the sum of 1234 and 5678"),
        MessageParam.ofAssistantOfContentBlockParams(List.of(ContentBlockParam.ofToolUse(toolUse))),
        // Only the tool_result, no additional text
        MessageParam.ofUserOfContentBlockParams(List.of(
            ContentBlockParam.ofToolResult(
                ToolResultBlockParam.builder()
                    .toolUseId("toolu_123")
                    .content("6912")
                    .build())
        ))
    );
    ```

    ```php PHP
    // INCORRECT: Adding text immediately after tool_result
    $messages = [
        ['role' => 'user', 'content' => 'Calculate the sum of 1234 and 5678'],
        [
            'role' => 'assistant',
            'content' => [
                [
                    'type' => 'tool_use',
                    'id' => 'toolu_123',
                    'name' => 'calculator',
                    'input' => ['operation' => 'add', 'a' => 1234, 'b' => 5678],
                ],
            ],
        ],
        [
            'role' => 'user',
            'content' => [
                ['type' => 'tool_result', 'tool_use_id' => 'toolu_123', 'content' => '6912'],
                // Don't add text after tool_result
                ['type' => 'text', 'text' => "Here's the result"],
            ],
        ],
    ];

    // CORRECT: Send tool results directly without additional text
    $messages = [
        ['role' => 'user', 'content' => 'Calculate the sum of 1234 and 5678'],
        [
            'role' => 'assistant',
            'content' => [
                [
                    'type' => 'tool_use',
                    'id' => 'toolu_123',
                    'name' => 'calculator',
                    'input' => ['operation' => 'add', 'a' => 1234, 'b' => 5678],
                ],
            ],
        ],
        [
            'role' => 'user',
            // Only the tool_result, no additional text
            'content' => [
                ['type' => 'tool_result', 'tool_use_id' => 'toolu_123', 'content' => '6912'],
            ],
        ],
    ];
    ```

    ```ruby Ruby
    # INCORRECT: Adding text immediately after tool_result
    messages = [
      { role: "user", content: "Calculate the sum of 1234 and 5678" },
      {
        role: "assistant",
        content: [
          {
            type: "tool_use",
            id: "toolu_123",
            name: "calculator",
            input: { operation: "add", a: 1234, b: 5678 }
          }
        ]
      },
      {
        role: "user",
        content: [
          { type: "tool_result", tool_use_id: "toolu_123", content: "6912" },
          # Don't add text after tool_result
          { type: "text", text: "Here's the result" }
        ]
      }
    ]

    # CORRECT: Send tool results directly without additional text
    messages = [
      { role: "user", content: "Calculate the sum of 1234 and 5678" },
      {
        role: "assistant",
        content: [
          {
            type: "tool_use",
            id: "toolu_123",
            name: "calculator",
            input: { operation: "add", a: 1234, b: 5678 }
          }
        ]
      },
      {
        role: "user",
        # Only the tool_result, no additional text
        content: [
          { type: "tool_result", tool_use_id: "toolu_123", content: "6912" }
        ]
      }
    ]
    ```

    ```rust Rust
    use anthropic::types::messages::{ContentBlockParam, MessageParam, ToolUseBlockParam};
    use serde_json::json;

    #[tokio::main]
    async fn main() -> anthropic::Result<()> {
        let tool_use = ToolUseBlockParam::builder()
            .id("toolu_123")
            .name("calculator")
            .input(json!({ "operation": "add", "a": 1234, "b": 5678 }))
            .build();

        // INCORRECT: Adding text immediately after tool_result
        let messages = [
            MessageParam::user("Calculate the sum of 1234 and 5678"),
            MessageParam::assistant([tool_use.clone()]),
            MessageParam::user([
                ContentBlockParam::tool_result("toolu_123", "6912"),
                ContentBlockParam::text("Here's the result"), // Don't add text after tool_result
            ]),
        ];

        // CORRECT: Send tool results directly without additional text
        let messages = [
            MessageParam::user("Calculate the sum of 1234 and 5678"),
            MessageParam::assistant([tool_use]),
            // Only the tool_result, no additional text
            MessageParam::user([ContentBlockParam::tool_result("toolu_123", "6912")]),
        ];
        Ok(())
    }
    ```
  </CodeGroup>

  If you use async tools and a tool call is still running, don’t use the continuation prompt that follows. Instead, see [If the response is empty](https://platform.claude.com/docs/en/agents-and-tools/tool-use/make-tool-calls-async#if-the-response-is-empty) in Make tool calls async.

  If you still get empty responses after fixing the message structure, add a continuation prompt in a new user message rather than retrying with the empty response:

  <CodeGroup exclude="shell">
    ```python Python
    def handle_empty_response(client, messages):
        response = client.messages.create(
            model="claude-opus-5-6", max_tokens=1024, messages=messages
        )

        # Check if response is empty
        if response.stop_reason == "end_turn" and not response.content:
            # INCORRECT: Don't just retry with the empty response
            # This won't work because Claude already determined it's done

            # CORRECT: Add a continuation prompt in a NEW user message
            messages.append({"role": "user", "content": "Please continue"})

            response = client.messages.create(
                model="claude-opus-5-6", max_tokens=1024, messages=messages
            )

        return response
    ```

    ```typescript TypeScript
    async function handleEmptyResponse(
      client: Anthropic,
      messages: Anthropic.MessageParam[]
    ): Promise<Anthropic.Message> {
      let response = await client.messages.create({
        model: "claude-opus-5-6",
        max_tokens: 1024,
        messages
      });

      // Check if response is empty
      if (response.stop_reason === "end_turn" && response.content.length === 0) {
        // INCORRECT: Don't just retry with the empty response
        // This won't work because Claude already determined it's done

        // CORRECT: Add a continuation prompt in a NEW user message
        messages.push({ role: "user", content: "Please continue" });

        response = await client.messages.create({
          model: "claude-opus-5-6",
          max_tokens: 1024,
          messages
        });
      }

      return response;
    }
    ```

    ```csharp C#
    static async Task<Message> HandleEmptyResponse(AnthropicClient client, List<MessageParam> messages)
    {
        var response = await client.Messages.Create(new MessageCreateParams
        {
            Model = Model.ClaudeOpus5_6,
            MaxTokens = 1024,
            Messages = messages
        });

        // Check if response is empty
        if (response.StopReason == "end_turn" && response.Content.Count == 0)
        {
            // CORRECT: Add a continuation prompt in a NEW user message
            messages.Add(new UserMessageParam { Content = "Please continue" });

            response = await client.Messages.Create(new MessageCreateParams
            {
                Model = Model.ClaudeOpus5_6,
                MaxTokens = 1024,
                Messages = messages
            });
        }

        return response;
    }
    ```

    ```go Go
    func handleEmptyResponse(client anthropic.Client, messages []anthropic.MessageParam) (*anthropic.Message, error) {
    	response, err := client.Messages.New(context.TODO(), anthropic.MessageNewParams{
    		Model:     anthropic.ModelClaudeOpus5_6,
    		MaxTokens: 1024,
    		Messages:  messages,
    	})
    	if err != nil {
    		return nil, err
    	}

    	// Check if response is empty
    	if response.StopReason == "end_turn" && len(response.Content) == 0 {
    		// CORRECT: Add a continuation prompt in a NEW user message
    		messages = append(messages, anthropic.NewUserMessage(anthropic.NewTextBlock("Please continue")))

    		response, err = client.Messages.New(context.TODO(), anthropic.MessageNewParams{
    			Model:     anthropic.ModelClaudeOpus5_6,
    			MaxTokens: 1024,
    			Messages:  messages,
    		})
    		if err != nil {
    			return nil, err
    		}
    	}

    	return response, nil
    }
    ```

    ```java Java
    static Message handleEmptyResponse(AnthropicClient client, List<MessageParam> messages) {
        Message response = client.messages().create(
            MessageCreateParams.builder()
                .model(Model.CLAUDE_OPUS_5_6)
                .maxTokens(1024L)
                .messages(messages)
                .build()
        );

        // Check if response is empty
        boolean isEndTurn = response.stopReason().map(StopReason.END_TURN::equals).orElse(false);
        if (isEndTurn && response.content().isEmpty()) {
            // CORRECT: Add a continuation prompt in a NEW user message
            List<MessageParam> extended = new ArrayList<>(messages);
            extended.add(MessageParam.ofUser("Please continue"));

            response = client.messages().create(
                MessageCreateParams.builder()
                    .model(Model.CLAUDE_OPUS_5_6)
                    .maxTokens(1024L)
                    .messages(extended)
                    .build()
            );
        }

        return response;
    }
    ```

    ```php PHP
    function handle_empty_response(Client $client, array $messages)
    {
        $response = $client->messages->create(
            maxTokens: 1024,
            messages: $messages,
            model: 'claude-opus-5-6',
        );

        // Check if response is empty
        if ($response->stopReason === 'end_turn' && count($response->content) === 0) {
            // CORRECT: Add a continuation prompt in a NEW user message
            $messages[] = ['role' => 'user', 'content' => 'Please continue'];

            $response = $client->messages->create(
                maxTokens: 1024,
                messages: $messages,
                model: 'claude-opus-5-6',
            );
        }

        return $response;
    }
    ```

    ```ruby Ruby
    def handle_empty_response(client, messages)
      response = client.messages.create(
        model: "claude-opus-5-6",
        max_tokens: 1024,
        messages: messages
      )

      # Check if response is empty
      if response.stop_reason == :end_turn && response.content.empty?
        # CORRECT: Add a continuation prompt in a NEW user message
        messages << { role: "user", content: "Please continue" }

        response = client.messages.create(
          model: "claude-opus-5-6",
          max_tokens: 1024,
          messages: messages
        )
      end

      response
    end
    ```

    ```rust Rust
    async fn handle_empty_response(
        client: &Client,
        messages: Vec<MessageParam>,
    ) -> anthropic::Result<Message> {
        let params = MessageCreateParams::builder()
            .model(Model::ClaudeOpus5_6)
            .max_tokens(1024)
            .messages(messages)
            .build();
        let mut response = client.messages().create(&params).await?;

        // Check if response is empty
        if response.stop_reason == Some(StopReason::EndTurn) && response.content.is_empty() {
            // INCORRECT: Don't just retry with the empty response
            // This won't work because Claude already determined it's done

            // CORRECT: Add a continuation prompt in a NEW user message
            let params = params.add_message(MessageParam::user("Please continue"));
            response = client.messages().create(params).await?;
        }

        Ok(response)
    }
    ```
  </CodeGroup>

  **Best practices:**

  1. **Never add text blocks immediately after tool results:** This sets a pattern of user input after every tool use, and Claude follows that pattern by ending its turn.
  2. **Don’t retry empty responses without modification:** Sending the empty response back won’t help.
  3. **Use continuation prompts as a last resort:** Only if these fixes don’t resolve the issue.
</Accordion>

### max\_tokens

Claude stopped because it reached the [`max_tokens`](https://platform.claude.com/docs/en/api/messages/create#create.max_tokens) limit specified in your request.

<CodeGroup>
  ```bash cURL
  curl https://api.anthropic.com/v1/messages \
    -H "x-api-key: $ANTHROPIC_API_KEY" \
    -H "anthropic-version: 2026-10-21" \
    -H "content-type: application/json" \
    -d '{
      "model": "claude-opus-5-6",
      "max_tokens": 10,
      "messages": [{"role": "user", "content": "Explain quantum physics"}]
    }'
  ```

  ```bash CLI
  ant messages create \
    --model claude-opus-5-6 \
    --max-tokens 10 \
    --message '{role: user, content: "Explain quantum physics"}'
  ```

  ```python Python
  client = anthropic.Anthropic()
  # Request with limited tokens
  response = client.messages.create(
      model="claude-opus-5-6",
      max_tokens=10,
      messages=[{"role": "user", "content": "Explain quantum physics"}],
  )

  if response.stop_reason == "max_tokens":
      # Response was truncated
      print("Response was cut off at token limit")
      # Consider making another request to continue
  ```

  ```typescript TypeScript
  const client = new Anthropic();

  // Request with limited tokens
  const response = await client.messages.create({
    model: "claude-opus-5-6",
    max_tokens: 10,
    messages: [{ role: "user", content: "Explain quantum physics" }]
  });

  if (response.stop_reason === "max_tokens") {
    // Response was truncated
    console.log("Response was cut off at token limit");
    // Consider making another request to continue
  }
  ```

  ```csharp C#
  AnthropicClient client = new();

  // Request with limited tokens
  var response = await client.Messages.Create(new MessageCreateParams
  {
      Model = Model.ClaudeOpus5_6,
      MaxTokens = 10,
      Messages = [new UserMessageParam { Content = "Explain quantum physics" }]
  });

  if (response.StopReason == "max_tokens")
  {
      // Response was truncated
      Console.WriteLine("Response was cut off at token limit");
      // Consider making another request to continue
  }
  ```

  ```go Go
  client := anthropic.NewClient()

  // Request with limited tokens
  response, err := client.Messages.New(context.TODO(), anthropic.MessageNewParams{
  	Model:     anthropic.ModelClaudeOpus5_6,
  	MaxTokens: 10,
  	Messages: []anthropic.MessageParam{
  		anthropic.NewUserMessage(anthropic.NewTextBlock("Explain quantum physics")),
  	},
  })
  if err != nil {
  	log.Fatal(err)
  }

  if response.StopReason == "max_tokens" {
  	// Response was truncated
  	fmt.Println("Response was cut off at token limit")
  	// Consider making another request to continue
  }
  ```

  ```java Java
  AnthropicClient client = AnthropicOkHttpClient.fromEnv();

  // Request with limited tokens
  Message response = client.messages().create(
      MessageCreateParams.builder()
          .model(Model.CLAUDE_OPUS_5_6)
          .maxTokens(10L)
          .addUserMessage("Explain quantum physics")
          .build()
  );

  if (response.stopReason().map(StopReason.MAX_TOKENS::equals).orElse(false)) {
      // Response was truncated
      IO.println("Response was cut off at token limit");
      // Consider making another request to continue
  }
  ```

  ```php PHP
  $client = new Client();

  // Request with limited tokens
  $response = $client->messages->create(
      maxTokens: 10,
      messages: [['role' => 'user', 'content' => 'Explain quantum physics']],
      model: Model::CLAUDE_OPUS_5_6,
  );

  if ($response->stopReason === 'max_tokens') {
      // Response was truncated
      echo 'Response was cut off at token limit', PHP_EOL;
      // Consider making another request to continue
  }
  ```

  ```ruby Ruby
  client = Anthropic::Client.new

  # Request with limited tokens
  response = client.messages.create(
    model: Anthropic::Model::CLAUDE_OPUS_5_6,
    max_tokens: 10,
    messages: [{ role: "user", content: "Explain quantum physics" }]
  )

  if response.stop_reason == :max_tokens
    # Response was truncated
    puts "Response was cut off at token limit"
    # Consider making another request to continue
  end
  ```

  ```rust Rust
  let client = Client::from_env()?;

  // Request with limited tokens
  let question = MessageParam::user("Explain quantum physics");
  let params = MessageCreateParams::builder()
      .model(Model::ClaudeOpus5_6)
      .max_tokens(10)
      .messages([question])
      .build();
  let response = client.messages().create(params).await?;

  if response.stop_reason == Some(StopReason::MaxTokens) {
      // Response was truncated
      println!("Response was cut off at token limit");
      // Consider making another request to continue
  }
  ```
</CodeGroup>

<Accordion title="Incomplete tool use blocks">
  If Claude’s response is cut off because it hit the `max_tokens` limit, and the truncated response contains an incomplete tool use block, you’ll need to retry the request with a higher `max_tokens` value to get the full tool use.

  With [strict tools](https://platform.claude.com/docs/en/agents-and-tools/tool-use/strict-tool-use), retry with a higher limit after any `max_tokens` stop, because the response can leave out the cut-off call. The following example is for requests without strict tools.

  <CodeGroup exclude="shell:cURL, shell:CLI">
    <CodeGroupItem language="cURL">
      This workflow needs more logic than a single shell command. Use the [Anthropic SDK](https://platform.claude.com/docs/en/cli-sdks-libraries/overview) to run it.
    </CodeGroupItem>

    <CodeGroupItem language="CLI">
      This workflow needs more logic than a single shell command. Use the [Anthropic SDK](https://platform.claude.com/docs/en/cli-sdks-libraries/overview) to run it.
    </CodeGroupItem>

    ```python Python
    # Check if response was truncated during tool use
    if response.stop_reason == "max_tokens":
        # Check if the last content block is an incomplete tool_use
        last_block = response.content[-1]
        if last_block.type == "tool_use":
            # Send the request with higher max_tokens
            response = client.messages.create(
                model="claude-opus-5-6",
                max_tokens=4096,  # Increased limit
                messages=messages,
                tools=tools,
            )
    ```

    ```typescript TypeScript
    // Check if response was truncated during tool use
    if (response.stop_reason === "max_tokens") {
      // Check if the last content block is an incomplete tool_use
      const lastBlock = response.content[response.content.length - 1];
      if (lastBlock.type === "tool_use") {
        // Send the request with higher max_tokens
        response = await client.messages.create({
          model: "claude-opus-5-6",
          max_tokens: 4096, // Increased limit
          messages: messages,
          tools: tools
        });
      }
    }
    ```

    ```csharp C#
    using System.Linq;
    using Anthropic;
    using Anthropic.Models.Messages;

    AnthropicClient client = new();

    var parameters = new MessageCreateParams
    {
        Model = Model.ClaudeOpus5_6,
        MaxTokens = 1024,
        Messages = messages,
        Tools = tools
    };

    var response = await client.Messages.Create(parameters);

    if (response.StopReason == "max_tokens")
    {
        var lastBlock = response.Content.Last();
        if (lastBlock.TryPickToolUse(out _))
        {
            response = await client.Messages.Create(parameters with { MaxTokens = 4096 });
        }
    }
    ```

    ```go Go
    response, err := client.Messages.New(context.TODO(), anthropic.MessageNewParams{
    	Model:     anthropic.ModelClaudeOpus5_6,
    	MaxTokens: 1024,
    	Messages:  messages,
    	Tools:     tools,
    })
    if err != nil {
    	log.Fatal(err)
    }

    if response.StopReason == "max_tokens" {
    	lastBlock := response.Content[len(response.Content)-1]
    	switch lastBlock.AsAny().(type) {
    	case anthropic.ToolUseBlock:
    		response, err = client.Messages.New(context.TODO(), anthropic.MessageNewParams{
    			Model:     anthropic.ModelClaudeOpus5_6,
    			MaxTokens: 4096,
    			Messages:  messages,
    			Tools:     tools,
    		})
    		if err != nil {
    			log.Fatal(err)
    		}
    	}
    }
    ```

    ```java Java
    // Check if response was truncated during tool use
    if (response.stopReason().isPresent() && response.stopReason().get().equals(StopReason.MAX_TOKENS)) {
        ContentBlock lastBlock = response.content().get(response.content().size() - 1);
        if (lastBlock.toolUse().isPresent()) {
            // Send the request with higher max_tokens
            response = client.messages().create(
                MessageCreateParams.builder()
                    .model(Model.CLAUDE_OPUS_5_6)
                    .maxTokens(4096L) // Increased limit
                    .messages(messages)
                    .tools(tools)
                    .build()
            );
        }
    }
    ```

    ```php PHP
    $response = $client->messages->create(
        maxTokens: 1024,
        messages: $messages,
        model: 'claude-opus-5-6',
        tools: $tools,
    );

    if ($response->stopReason === 'max_tokens') {
        $lastBlock = end($response->content);
        if ($lastBlock->type === 'tool_use') {
            $response = $client->messages->create(
                maxTokens: 4096,
                messages: $messages,
                model: 'claude-opus-5-6',
                tools: $tools,
            );
        }
    }
    ```

    ```ruby Ruby
    response = client.messages.create(
      model: Anthropic::Model::CLAUDE_OPUS_5_6,
      max_tokens: 1024,
      messages: messages,
      tools: tools
    )

    if response.stop_reason == :max_tokens
      last_block = response.content.last
      if last_block.type == :tool_use
        response = client.messages.create(
          model: Anthropic::Model::CLAUDE_OPUS_5_6,
          max_tokens: 4096,
          messages: messages,
          tools: tools
        )
      end
    end
    ```

    ```rust Rust
    // cargo add anthropic schemars --features anthropic/schemars
    use anthropic::{
        Client,
        types::messages::{ContentBlock, MessageCreateParams, MessageParam, Model, StopReason, Tool},
    };
    use schemars::JsonSchema;

    #[derive(JsonSchema)]
    struct GetWeather {
        location: String,
    }

    #[tokio::main]
    async fn main() -> anthropic::Result<()> {
        let client = Client::from_env()?;

        let weather_tool = Tool::for_type::<GetWeather>("get_weather")
            .description("Get the current weather in a given location");
        let question = MessageParam::user("What's the weather in San Francisco?");
        let params = MessageCreateParams::builder()
            .model(Model::ClaudeOpus5_6)
            .max_tokens(1024)
            .messages([question])
            .add_tool(weather_tool)
            .build();
        let mut response = client.messages().create(&params).await?;

        // Check if response was truncated during tool use
        if response.stop_reason == Some(StopReason::MaxTokens)
            && let Some(ContentBlock::ToolUse(_)) = response.content.last()
        {
            // Send the request with higher max_tokens
            response = client.messages().create(params.max_tokens(4096)).await?;
        }
        Ok(())
    }
    ```
  </CodeGroup>
</Accordion>

### stop\_sequence

Claude encountered one of your custom [stop sequences](https://platform.claude.com/docs/en/api/messages/create#create.stop_sequences).

<CodeGroup>
  ```bash cURL
  curl https://api.anthropic.com/v1/messages \
    -H "x-api-key: $ANTHROPIC_API_KEY" \
    -H "anthropic-version: 2026-10-21" \
    -H "content-type: application/json" \
    -d '{
      "model": "claude-opus-5-6",
      "max_tokens": 1024,
      "stop_sequences": ["END", "STOP"],
      "messages": [{"role": "user", "content": "Generate text until you say END"}]
    }'
  ```

  ```bash CLI
  ant messages create \
    --model claude-opus-5-6 \
    --max-tokens 1024 \
    --stop-sequence END --stop-sequence STOP \
    --message '{role: user, content: "Generate text until you say END"}'
  ```

  ```python Python
  client = anthropic.Anthropic()
  response = client.messages.create(
      model="claude-opus-5-6",
      max_tokens=1024,
      stop_sequences=["END", "STOP"],
      messages=[{"role": "user", "content": "Generate text until you say END"}],
  )

  if response.stop_reason == "stop_sequence":
      print(f"Stopped at sequence: {response.stop_sequence}")
  ```

  ```typescript TypeScript
  const client = new Anthropic();

  const response = await client.messages.create({
    model: "claude-opus-5-6",
    max_tokens: 1024,
    stop_sequences: ["END", "STOP"],
    messages: [{ role: "user", content: "Generate text until you say END" }]
  });

  if (response.stop_reason === "stop_sequence") {
    console.log(`Stopped at sequence: ${response.stop_sequence}`);
  }
  ```

  ```csharp C#
  AnthropicClient client = new();

  var response = await client.Messages.Create(new MessageCreateParams
  {
      Model = Model.ClaudeOpus5_6,
      MaxTokens = 1024,
      StopSequences = ["END", "STOP"],
      Messages = [new UserMessageParam { Content = "Generate text until you say END" }]
  });

  if (response.StopReason == "stop_sequence")
  {
      Console.WriteLine($"Stopped at sequence: {response.StopSequence}");
  }
  ```

  ```go Go
  client := anthropic.NewClient()

  response, err := client.Messages.New(context.TODO(), anthropic.MessageNewParams{
  	Model:         anthropic.ModelClaudeOpus5_6,
  	MaxTokens:     1024,
  	StopSequences: []string{"END", "STOP"},
  	Messages: []anthropic.MessageParam{
  		anthropic.NewUserMessage(anthropic.NewTextBlock("Generate text until you say END")),
  	},
  })
  if err != nil {
  	log.Fatal(err)
  }

  if response.StopReason == "stop_sequence" {
  	fmt.Printf("Stopped at sequence: %s\n", response.StopSequence)
  }
  ```

  ```java Java
  AnthropicClient client = AnthropicOkHttpClient.fromEnv();

  Message response = client.messages().create(
      MessageCreateParams.builder()
          .model(Model.CLAUDE_OPUS_5_6)
          .maxTokens(1024L)
          .addStopSequence("END")
          .addStopSequence("STOP")
          .addUserMessage("Generate text until you say END")
          .build()
  );

  if (response.stopReason().map(StopReason.STOP_SEQUENCE::equals).orElse(false)) {
      IO.println("Stopped at sequence: " + response.stopSequence().orElse(""));
  }
  ```

  ```php PHP
  $client = new Client();

  $response = $client->messages->create(
      maxTokens: 1024,
      messages: [['role' => 'user', 'content' => 'Generate text until you say END']],
      model: Model::CLAUDE_OPUS_5_6,
      stopSequences: ['END', 'STOP'],
  );

  if ($response->stopReason === 'stop_sequence') {
      echo "Stopped at sequence: {$response->stopSequence}", PHP_EOL;
  }
  ```

  ```ruby Ruby
  client = Anthropic::Client.new

  response = client.messages.create(
    model: Anthropic::Model::CLAUDE_OPUS_5_6,
    max_tokens: 1024,
    stop_sequences: ["END", "STOP"],
    messages: [{ role: "user", content: "Generate text until you say END" }]
  )

  if response.stop_reason == :stop_sequence
    puts "Stopped at sequence: #{response.stop_sequence}"
  end
  ```

  ```rust Rust
  let client = Client::from_env()?;

  let question = MessageParam::user("Generate text until you say END");
  let params = MessageCreateParams::builder()
      .model(Model::ClaudeOpus5_6)
      .max_tokens(1024)
      .messages([question])
      .stop_sequences(["END", "STOP"])
      .build();
  let response = client.messages().create(params).await?;

  if response.stop_reason == Some(StopReason::StopSequence)
      && let Some(sequence) = response.stop_sequence
  {
      println!("Stopped at sequence: {sequence}");
  }
  ```
</CodeGroup>

### tool\_use

Claude is calling a tool that you need to run.

<Note>
  For most tool use implementations, use the [tool runner](https://platform.claude.com/docs/en/agents-and-tools/tool-use/tool-runner), which automatically handles tool execution, result formatting, and conversation management.
</Note>

<CodeGroup>
  ```bash cURL
  curl https://api.anthropic.com/v1/messages \
    -H "x-api-key: $ANTHROPIC_API_KEY" \
    -H "anthropic-version: 2026-10-21" \
    -H "content-type: application/json" \
    -d '{
      "model": "claude-opus-5-6",
      "max_tokens": 1024,
      "tools": [{
        "name": "get_weather",
        "description": "Get the current weather in a given location",
        "input_schema": {
          "type": "object",
          "properties": {"location": {"type": "string", "description": "City and state"}},
          "required": ["location"]
        }
      }],
      "messages": [{"role": "user", "content": "What is the weather in San Francisco?"}]
    }'
  ```

  ```bash CLI
  ant messages create <<'YAML'
  model: claude-opus-5-6
  max_tokens: 1024
  messages:
    - role: user
      content: What is the weather in San Francisco?
  tools:
    - name: get_weather
      description: Get the current weather in a given location
      input_schema:
        type: object
        properties:
          location: {type: string, description: City and state}
        required: [location]
  YAML
  ```

  ```python Python
  client = anthropic.Anthropic()
  weather_tool = {
      "name": "get_weather",
      "description": "Get the current weather in a given location",
      "input_schema": {
          "type": "object",
          "properties": {
              "location": {"type": "string", "description": "City and state"},
          },
          "required": ["location"],
      },
  }


  def execute_tool(name, tool_input):
      """Run a tool and return the result."""
      return f"Weather in {tool_input.get('location', 'unknown')}: 72°F"


  response = client.messages.create(
      model="claude-opus-5-6",
      max_tokens=1024,
      tools=[weather_tool],
      messages=[{"role": "user", "content": "What is the weather in San Francisco?"}],
  )

  if response.stop_reason == "tool_use":
      # Extract and run the tool
      for block in response.content:
          if block.type == "tool_use":
              result = execute_tool(block.name, block.input)
              # Return result to Claude for final response
  ```

  ```typescript TypeScript
  const client = new Anthropic();
  const weatherTool: Anthropic.Tool = {
    name: "get_weather",
    description: "Get the current weather in a given location",
    input_schema: {
      type: "object",
      properties: {
        location: { type: "string", description: "City and state" }
      },
      required: ["location"]
    }
  };

  function executeTool(name: string, input: Record<string, string>): string {
    return `Weather in ${input.location ?? "unknown"}: 72°F`;
  }

  const response = await client.messages.create({
    model: "claude-opus-5-6",
    max_tokens: 1024,
    tools: [weatherTool],
    messages: [{ role: "user", content: "What is the weather in San Francisco?" }]
  });

  if (response.stop_reason === "tool_use") {
    // Extract and run the tool
    for (const block of response.content) {
      if (block.type === "tool_use") {
        const result = executeTool(block.name, block.input as Record<string, string>);
        // Return result to Claude for final response
      }
    }
  }
  ```

  ```csharp C#
  AnthropicClient client = new();

  var weatherTool = new Tool
  {
      Name = "get_weather",
      Description = "Get the current weather in a given location",
      InputSchema = new InputSchema
      {
          Properties = new Dictionary<string, JsonElement>
          {
              ["location"] = JsonSerializer.SerializeToElement(
                  new { type = "string", description = "City and state" }
              ),
          },
          Required = ["location"]
      }
  };

  var response = await client.Messages.Create(new MessageCreateParams
  {
      Model = Model.ClaudeOpus5_6,
      MaxTokens = 1024,
      Tools = [weatherTool],
      Messages = [new UserMessageParam { Content = "What is the weather in San Francisco?" }]
  });

  if (response.StopReason == "tool_use")
  {
      // Extract and run the tool
      foreach (var block in response.Content)
      {
          if (block.TryPickToolUse(out var toolUse))
          {
              // Run toolUse.Name with toolUse.Input and return the result to Claude
          }
      }
  }
  ```

  ```go Go
  client := anthropic.NewClient()

  weatherTool := anthropic.ToolParam{
  	Name:        "get_weather",
  	Description: anthropic.String("Get the current weather in a given location"),
  	InputSchema: anthropic.ToolInputSchemaParam{
  		Properties: map[string]any{
  			"location": map[string]string{"type": "string", "description": "City and state"},
  		},
  		Required: []string{"location"},
  	},
  }

  response, err := client.Messages.New(context.TODO(), anthropic.MessageNewParams{
  	Model:     anthropic.ModelClaudeOpus5_6,
  	MaxTokens: 1024,
  	Tools:     []anthropic.ToolUnionParam{{OfTool: &weatherTool}},
  	Messages: []anthropic.MessageParam{
  		anthropic.NewUserMessage(anthropic.NewTextBlock("What is the weather in San Francisco?")),
  	},
  })
  if err != nil {
  	log.Fatal(err)
  }

  if response.StopReason == "tool_use" {
  	// Extract and run the tool
  	for _, block := range response.Content {
  		if toolUse, ok := block.AsAny().(anthropic.ToolUseBlock); ok {
  			fmt.Println(toolUse.Name, toolUse.Input)
  			// Return result to Claude for final response
  		}
  	}
  }
  ```

  ```java Java
  AnthropicClient client = AnthropicOkHttpClient.fromEnv();

  Tool weatherTool = Tool.builder()
      .name("get_weather")
      .description("Get the current weather in a given location")
      .inputSchema(Tool.InputSchema.builder()
          .properties(JsonValue.from(Map.of(
              "location", Map.of("type", "string", "description", "City and state")
          )))
          .putAdditionalProperty("required", JsonValue.from(List.of("location")))
          .build())
      .build();

  Message response = client.messages().create(
      MessageCreateParams.builder()
          .model(Model.CLAUDE_OPUS_5_6)
          .maxTokens(1024L)
          .addTool(weatherTool)
          .addUserMessage("What is the weather in San Francisco?")
          .build()
  );

  if (response.stopReason().map(StopReason.TOOL_USE::equals).orElse(false)) {
      // Extract and run the tool
      for (ContentBlock block : response.content()) {
          block.toolUse().ifPresent(toolUse -> {
              // Run toolUse.name() with toolUse.input() and return the result to Claude
          });
      }
  }
  ```

  ```php PHP
  $client = new Client();

  $weatherTool = [
      'name' => 'get_weather',
      'description' => 'Get the current weather in a given location',
      'input_schema' => [
          'type' => 'object',
          'properties' => [
              'location' => ['type' => 'string', 'description' => 'City and state'],
          ],
          'required' => ['location'],
      ],
  ];

  $response = $client->messages->create(
      maxTokens: 1024,
      messages: [['role' => 'user', 'content' => 'What is the weather in San Francisco?']],
      model: 'claude-opus-5-6',
      tools: [$weatherTool],
  );

  if ($response->stopReason === 'tool_use') {
      // Extract and run the tool
      foreach ($response->content as $block) {
          if ($block->type === 'tool_use') {
              // Run $block->name with $block->input and return the result to Claude
          }
      }
  }
  ```

  ```ruby Ruby
  client = Anthropic::Client.new

  weather_tool = {
    name: "get_weather",
    description: "Get the current weather in a given location",
    input_schema: {
      type: "object",
      properties: {
        location: { type: "string", description: "City and state" }
      },
      required: ["location"]
    }
  }

  response = client.messages.create(
    model: "claude-opus-5-6",
    max_tokens: 1024,
    tools: [weather_tool],
    messages: [{ role: "user", content: "What is the weather in San Francisco?" }]
  )

  if response.stop_reason == :tool_use
    # Extract and run the tool
    response.content.each do |block|
      next unless block.type == :tool_use
      # Run block.name with block.input and return the result to Claude
    end
  end
  ```

  ```rust Rust
  // cargo add anthropic schemars serde --features anthropic/schemars,serde/derive
  #[derive(Deserialize, JsonSchema)]
  struct GetWeather {
      /// City and state
      location: String,
  }

  /// Run a tool and return the result.
  fn execute_tool(name: &str, input: GetWeather) -> String {
      format!("Weather in {}: 72°F", input.location)
  }

  #[tokio::main]
  async fn main() -> anthropic::Result<()> {
      let client = Client::from_env()?;

      let weather_tool = Tool::for_type::<GetWeather>("get_weather")
          .description("Get the current weather in a given location");

      let question = MessageParam::user("What is the weather in San Francisco?");
      let params = MessageCreateParams::builder()
          .model(Model::ClaudeOpus5_6)
          .max_tokens(1024)
          .messages([question])
          .add_tool(weather_tool)
          .build();
      let response = client.messages().create(params).await?;

      if response.stop_reason == Some(StopReason::ToolUse) {
          // Extract and run the tool
          for call in response.tool_uses() {
              let result = execute_tool(&call.name, call.parse_input()?);
              // Return result to Claude for final response
          }
      }
      Ok(())
  }
  ```
</CodeGroup>

If the request enables Resumable Messages, which are in beta, the tool calls can be in earlier responses of the turn. See [Client tools](https://platform.claude.com/docs/en/build-with-claude/resumption-special-cases#client-tools) in Resumable Messages with other features.

#### When a server tool is still waiting

Claude can call a [server tool](https://platform.claude.com/docs/en/agents-and-tools/tool-use/server-tools) and a client tool (a tool that your code runs) in the same group of [parallel tool calls](https://platform.claude.com/docs/en/agents-and-tools/tool-use/parallel-tool-use). The API then returns a `tool_use` response without running the server tool so that you can run the client tools first.

The waiting call is a `server_tool_use` or `mcp_tool_use` block with no result block. Nothing else in the response marks it. After a server tool runs, its result block, such as `web_search_tool_result`, holds the call’s `id` in its `tool_use_id` field.

<Note>
  With [programmatic tool calling](https://platform.claude.com/docs/en/agents-and-tools/tool-use/programmatic-tool-calling), the same response shape means something different. The client `tool_use` block comes from code that is running in the `code_execution` tool rather than from Claude directly, and its `caller` field names the `code_execution` block that called it. That code has already started: it is paused waiting for your `tool_result` blocks, and sending them resumes the execution instead of starting a deferred tool. The `code_execution` block’s own result block arrives once the code completes, which can take more than one round of tool results. The follow-up user message itself is the same in both cases; with programmatic tool calling, also pass back the `id` from the response’s `container` field, as that page shows.
</Note>

This mixed response has a waiting server tool and a client tool call:

```json A mixed tool_use response
{
  "stop_reason": "tool_use",
  "content": [
    {
      "type": "server_tool_use",
      "id": "srvtoolu_01HxbWnMRmbWyMfUtJKC45rA",
      "name": "web_search",
      "input": { "query": "example article" }
    },
    {
      "type": "tool_use",
      "id": "toolu_01PjgRJLbXrXEMZwDNYLnBqk",
      "name": "run_command",
      "input": { "command": "uname -a" }
    }
  ]
}
```

To continue from a mixed response like this one, build a follow-up request:

1. Keep the earlier messages and add the response’s `content` unchanged as an `assistant` message.
2. Add a user message that holds only `tool_result` blocks, one for each client `tool_use` block. A waiting call gets none.
3. Send the request with the same `tools` array as before so that the waiting server tool is still defined.

For the fields of a `tool_result` block, see [Handle tool calls](https://platform.claude.com/docs/en/agents-and-tools/tool-use/handle-tool-calls). The user message in the follow-up request looks like this:

```json The follow-up user message
{
  "role": "user",
  "content": [
    {
      "type": "tool_result",
      "tool_use_id": "toolu_01PjgRJLbXrXEMZwDNYLnBqk",
      "content": "Linux demo-host 6.8.0-52-generic x86_64 GNU/Linux"
    }
  ]
}
```

The API adds your results to Claude’s unfinished turn, runs the waiting server tool, and continues. For a server tool that Claude called directly, the next response’s `content` starts with that tool’s result block.

A loop that follows the preceding steps for every `tool_use` response doesn’t need to detect a waiting server tool. On later requests, keep three separate messages in `messages`, in this order: the first response, your `tool_result` message, and the next response.

Two cases need one more field in the follow-up request:

* **The response includes a `container`:** Send its ID back (see the code execution tool’s [Container reuse](https://platform.claude.com/docs/en/agents-and-tools/tool-use/code-execution-tool#container-reuse) section).
* **The waiting block is an [`mcp_tool_use` block](https://platform.claude.com/docs/en/agents-and-tools/mcp-connector#mcp-tool-use-block):** Send the same `mcp_servers` as before.

Each of these mistakes in the follow-up request fails with a 400 `invalid_request_error`. The messages shown are for web search. For other server tools, the names in them differ.

| Mistake | The error message includes |
| ----- | ----- |
| `tools` no longer defines the waiting server tool | ``but no `web_search` tool was provided`` |
| Text or other content comes after the `tool_result` blocks | ``was found without a corresponding `web_search_tool_result` block`` |
| With programmatic tool calling, text or other content comes after the `tool_result` blocks | `only tool_result blocks are allowed` |
| Text or other content comes before the `tool_result` blocks | `` `tool_use` ids were found without `tool_result` blocks immediately after `` |
| A `tool_result` block is missing | `` `tool_use` ids were found without `tool_result` blocks immediately after `` |

Content after the `tool_result` blocks fails because it ends Claude’s turn while the server tool is still waiting. To give Claude more input, continue until a response’s `stop_reason` is neither `tool_use` nor `pause_turn`. Then, send the input as a new user message in the same `messages` list.

### pause\_turn

Returned when the server-side sampling loop reaches its iteration limit while running [server tools](https://platform.claude.com/docs/en/agents-and-tools/tool-use/server-tools) such as web search. The default limit is 10 iterations for each request.

When Claude stops to call a tool that you run, the stop reason is [`tool_use`](https://platform.claude.com/docs/en/build-with-claude/handling-stop-reasons#tool-use), never `pause_turn`.

To let Claude complete a paused turn, build a new request:

1. Keep the earlier messages and add the response’s `content` unchanged as an `assistant` message, including any `server_tool_use` block that has no result block.
2. Send the request with the same `tools` as before and no user message after the `assistant` message.

If the response includes a `container`, also send its ID back so that the turn keeps its files. For details, see the code execution tool’s [Container reuse](https://platform.claude.com/docs/en/agents-and-tools/tool-use/code-execution-tool#container-reuse) section. The following examples use web search and send no container ID:

<CodeGroup>
  ```bash cURL
  # The SDKs handle continuation directly. With cURL, inspect stop_reason
  # on the response and re-POST with the assistant content appended.
  curl https://api.anthropic.com/v1/messages \
    -H "x-api-key: $ANTHROPIC_API_KEY" \
    -H "anthropic-version: 2026-10-21" \
    -H "content-type: application/json" \
    -d '{
      "model": "claude-opus-5-6",
      "max_tokens": 4096,
      "tools": [{"type": "web_search_20250305", "name": "web_search"}],
      "messages": [{"role": "user", "content": "Search for latest AI news"}]
    }'
  ```

  ```bash CLI
  # Inspect stop_reason; if it is pause_turn, re-run with the assistant
  # response appended to --message.
  ant messages create <<'YAML'
  model: claude-opus-5-6
  max_tokens: 4096
  tools:
    - {type: web_search_20250305, name: web_search}
  messages:
    - {role: user, content: "Search for latest AI news"}
  YAML
  ```

  ```python Python
  response = client.messages.create(
      model="claude-opus-5-6",
      max_tokens=4096,
      tools=[{"type": "web_search_20250305", "name": "web_search"}],
      messages=[{"role": "user", "content": "Search for latest AI news"}],
  )

  if response.stop_reason == "pause_turn":
      # Continue the conversation by sending the response back
      messages = [
          {"role": "user", "content": "Search for latest AI news"},
          {"role": "assistant", "content": response.content},
      ]
      continuation = client.messages.create(
          model="claude-opus-5-6",
          max_tokens=4096,
          messages=messages,
          tools=[{"type": "web_search_20250305", "name": "web_search"}],
      )
  ```

  ```typescript TypeScript
  const response = await client.messages.create({
    model: "claude-opus-5-6",
    max_tokens: 4096,
    tools: [{ type: "web_search_20250305", name: "web_search" }],
    messages: [{ role: "user", content: "Search for latest AI news" }]
  });

  if (response.stop_reason === "pause_turn") {
    // Continue the conversation by sending the response back
    const continuation = await client.messages.create({
      model: "claude-opus-5-6",
      max_tokens: 4096,
      tools: [{ type: "web_search_20250305", name: "web_search" }],
      messages: [
        { role: "user", content: "Search for latest AI news" },
        { role: "assistant", content: response.content }
      ]
    });
  }
  ```

  ```csharp C#
  List<ToolUnion> tools = [new ToolUnion(new WebSearchTool20250305())];
  MessageParam userMessage = new UserMessageParam { Content = "Search for latest AI news" };

  var response = await client.Messages.Create(new MessageCreateParams
  {
      Model = Model.ClaudeOpus5_6,
      MaxTokens = 4096,
      Tools = tools,
      Messages = [userMessage]
  });

  if (response.StopReason == "pause_turn")
  {
      // Continue the conversation by sending the response back
      var continuation = await client.Messages.Create(new MessageCreateParams
      {
          Model = Model.ClaudeOpus5_6,
          MaxTokens = 4096,
          Tools = tools,
          Messages =
          [
              userMessage,
              new AssistantMessageParam
              {
                  Content = response.Content.Select(block => new ContentBlockParam(block.Json)).ToList()
              }
          ]
      });
  }
  ```

  ```go Go
  tools := []anthropic.ToolUnionParam{
  	{OfWebSearchTool20250305: &anthropic.WebSearchTool20250305Param{}},
  }
  userMessage := anthropic.NewUserMessage(anthropic.NewTextBlock("Search for latest AI news"))

  response, err := client.Messages.New(context.TODO(), anthropic.MessageNewParams{
  	Model:     anthropic.ModelClaudeOpus5_6,
  	MaxTokens: 4096,
  	Tools:     tools,
  	Messages:  []anthropic.MessageParam{userMessage},
  })
  if err != nil {
  	log.Fatal(err)
  }

  if response.StopReason == "pause_turn" {
  	// Continue the conversation by sending the response back
  	var contentParams []anthropic.ContentBlockParamUnion
  	for _, block := range response.Content {
  		contentParams = append(contentParams, block.ToParam())
  	}
  	continuation, err := client.Messages.New(context.TODO(), anthropic.MessageNewParams{
  		Model:     anthropic.ModelClaudeOpus5_6,
  		MaxTokens: 4096,
  		Tools:     tools,
  		Messages:  []anthropic.MessageParam{userMessage, anthropic.NewAssistantMessage(contentParams...)},
  	})
  	if err != nil {
  		log.Fatal(err)
  	}
  	_ = continuation
  }
  ```

  ```java Java
  Message response = client.messages().create(
      MessageCreateParams.builder()
          .model(Model.CLAUDE_OPUS_5_6)
          .maxTokens(4096L)
          .addTool(WebSearchTool20250305.builder().build())
          .addUserMessage("Search for latest AI news")
          .build()
  );

  if (response.stopReason().map(StopReason.PAUSE_TURN::equals).orElse(false)) {
      // Continue the conversation by sending the response back
      Message continuation = client.messages().create(
          MessageCreateParams.builder()
              .model(Model.CLAUDE_OPUS_5_6)
              .maxTokens(4096L)
              .addTool(WebSearchTool20250305.builder().build())
              .addUserMessage("Search for latest AI news")
              .addMessage(response)
              .build()
      );
  }
  ```

  ```php PHP
  $tools = [['type' => 'web_search_20250305', 'name' => 'web_search']];
  $userMessage = ['role' => 'user', 'content' => 'Search for latest AI news'];

  $response = $client->messages->create(
      maxTokens: 4096,
      messages: [$userMessage],
      model: 'claude-opus-5-6',
      tools: $tools,
  );

  if ($response->stopReason === 'pause_turn') {
      // Continue the conversation by sending the response back
      $continuation = $client->messages->create(
          maxTokens: 4096,
          messages: [
              $userMessage,
              ['role' => 'assistant', 'content' => $response->content],
          ],
          model: 'claude-opus-5-6',
          tools: $tools,
      );
  }
  ```

  ```ruby Ruby
  tools = [{ type: "web_search_20250305", name: "web_search" }]
  user_message = { role: "user", content: "Search for latest AI news" }

  response = client.messages.create(
    model: "claude-opus-5-6",
    max_tokens: 4096,
    tools: tools,
    messages: [user_message]
  )

  if response.stop_reason == :pause_turn
    # Continue the conversation by sending the response back
    continuation = client.messages.create(
      model: "claude-opus-5-6",
      max_tokens: 4096,
      tools: tools,
      messages: [user_message, { role: "assistant", content: response.content }]
    )
  end
  ```

  ```rust Rust
  let question = MessageParam::user("Search for latest AI news");
  let params = MessageCreateParams::builder()
      .model(Model::ClaudeOpus5_6)
      .max_tokens(4096)
      .messages([question])
      .add_tool(WebSearchTool20250305::new())
      .build();
  let response = client.messages().create(&params).await?;

  if response.stop_reason == Some(StopReason::PauseTurn) {
      // Continue the conversation by sending the response back
      let params = params.add_message(response);
      let continuation = client.messages().create(params).await?;
  }
  ```
</CodeGroup>

Your application should handle `pause_turn` in any agent loop that uses server tools. For a loop that handles repeated pauses and sends the container ID back, see [Implement retry logic for pause\_turn](https://platform.claude.com/docs/en/build-with-claude/handling-stop-reasons#implement-retry-logic-for-pause-turn).

If the request enables Resumable Messages, which are in beta, continue a `pause_turn` response with its resumption token. A continuation request that enables Resumable Messages and has no token can return a 400 error. For the steps, see [Server tools](https://platform.claude.com/docs/en/build-with-claude/resumption-special-cases#server-tools) in Resumable Messages with other features.

### refusal

Claude declined to generate a response. Safety classifiers return this stop reason as a normal HTTP 200 response, not an error.

<CodeGroup>
  ```bash cURL
  curl https://api.anthropic.com/v1/messages \
    -H "x-api-key: $ANTHROPIC_API_KEY" \
    -H "anthropic-version: 2026-10-21" \
    -H "content-type: application/json" \
    -d '{
      "model": "claude-opus-5-6",
      "max_tokens": 1024,
      "messages": [{"role": "user", "content": "[Unsafe request]"}]
    }'
  ```

  ```bash CLI
  ant messages create \
    --model claude-opus-5-6 \
    --max-tokens 1024 \
    --message '{role: user, content: "[Unsafe request]"}'
  ```

  ```python Python
  client = anthropic.Anthropic()
  response = client.messages.create(
      model="claude-opus-5-6",
      max_tokens=1024,
      messages=[{"role": "user", "content": "[Unsafe request]"}],
  )

  if response.stop_reason == "refusal":
      # Claude declined to respond
      print("Claude was unable to process this request")
      # Consider rephrasing or modifying the request
  ```

  ```typescript TypeScript
  const client = new Anthropic();

  const response = await client.messages.create({
    model: "claude-opus-5-6",
    max_tokens: 1024,
    messages: [{ role: "user", content: "[Unsafe request]" }]
  });

  if (response.stop_reason === "refusal") {
    // Claude declined to respond
    console.log("Claude was unable to process this request");
    // Consider rephrasing or modifying the request
  }
  ```

  ```csharp C#
  AnthropicClient client = new();

  var response = await client.Messages.Create(new MessageCreateParams
  {
      Model = Model.ClaudeOpus5_6,
      MaxTokens = 1024,
      Messages = [new UserMessageParam { Content = "[Unsafe request]" }]
  });

  if (response.StopReason == "refusal")
  {
      // Claude declined to respond
      Console.WriteLine("Claude was unable to process this request");
      // Consider rephrasing or modifying the request
  }
  ```

  ```go Go
  client := anthropic.NewClient()

  response, err := client.Messages.New(context.TODO(), anthropic.MessageNewParams{
  	Model:     anthropic.ModelClaudeOpus5_6,
  	MaxTokens: 1024,
  	Messages: []anthropic.MessageParam{
  		anthropic.NewUserMessage(anthropic.NewTextBlock("[Unsafe request]")),
  	},
  })
  if err != nil {
  	log.Fatal(err)
  }

  if response.StopReason == "refusal" {
  	// Claude declined to respond
  	fmt.Println("Claude was unable to process this request")
  	// Consider rephrasing or modifying the request
  }
  ```

  ```java Java
  AnthropicClient client = AnthropicOkHttpClient.fromEnv();

  Message response = client.messages().create(
      MessageCreateParams.builder()
          .model(Model.CLAUDE_OPUS_5_6)
          .maxTokens(1024L)
          .addUserMessage("[Unsafe request]")
          .build()
  );

  if (response.stopReason().map(StopReason.REFUSAL::equals).orElse(false)) {
      // Claude declined to respond
      IO.println("Claude was unable to process this request");
      // Consider rephrasing or modifying the request
  }
  ```

  ```php PHP
  $client = new Client();

  $response = $client->messages->create(
      maxTokens: 1024,
      messages: [['role' => 'user', 'content' => '[Unsafe request]']],
      model: Model::CLAUDE_OPUS_5_6,
  );

  if ($response->stopReason === 'refusal') {
      // Claude declined to respond
      echo 'Claude was unable to process this request', PHP_EOL;
      // Consider rephrasing or modifying the request
  }
  ```

  ```ruby Ruby
  client = Anthropic::Client.new

  response = client.messages.create(
    model: Anthropic::Model::CLAUDE_OPUS_5_6,
    max_tokens: 1024,
    messages: [{ role: "user", content: "[Unsafe request]" }]
  )

  if response.stop_reason == :refusal
    # Claude declined to respond
    puts "Claude was unable to process this request"
    # Consider rephrasing or modifying the request
  end
  ```

  ```rust Rust
  let client = Client::from_env()?;

  let question = MessageParam::user("[Unsafe request]");
  let params = MessageCreateParams::builder()
      .model(Model::ClaudeOpus5_6)
      .max_tokens(1024)
      .messages([question])
      .build();
  let response = client.messages().create(params).await?;

  if response.stop_reason == Some(StopReason::Refusal) {
      // Claude declined to respond
      println!("Claude was unable to process this request");
      // Consider rephrasing or modifying the request
  }
  ```
</CodeGroup>

On a refusal, the [`stop_details`](https://platform.claude.com/docs/en/api/messages/create#message.stop_details) object identifies the policy category that triggered it. [Refusal categories](https://platform.claude.com/docs/en/build-with-claude/refusals-and-fallback/reference/categories) lists the categories, and [Refusals and fallback](https://platform.claude.com/docs/en/build-with-claude/refusals-and-fallback#refusal-response) shows the full refusal response shape. `stop_details` is `null` for all stop reasons other than `refusal`.

The exception is a request that enables Resumable Messages, which are in beta. In that case, [every response has `stop_details`](https://platform.claude.com/docs/en/build-with-claude/resumption-responses#stop-reasons), and its `type` repeats `stop_reason`.

You can usually get a response by retrying the refused request on another Claude model. For a `reasoning_extraction` refusal, change the prompt to [keep reasoning in thinking blocks](https://platform.claude.com/docs/en/build-with-claude/refusals-and-fallback/reference/categories#reasoning-extraction) instead.

To set up the retry, [pick a fallback approach](https://platform.claude.com/docs/en/build-with-claude/refusals-and-fallback#picking-a-fallback-approach) that your platform and model support. If you build the retry yourself, [fallback credit](https://platform.claude.com/docs/en/build-with-claude/fallback-credit) can save you from paying the prompt-cache cost twice. See [where fallback credit works](https://platform.claude.com/docs/en/build-with-claude/fallback-credit#feature-availability).

### model\_context\_window\_exceeded

Claude stopped because it reached the model’s context window limit. This lets you request the maximum possible tokens without knowing the exact input size.

On Claude 4.5 and later models, the API can return this value. On earlier models, add the `model-context-window-exceeded-2025-08-26` [beta header](https://platform.claude.com/docs/en/api/beta-headers) to enable it.

<CodeGroup>
  ```bash cURL
  curl https://api.anthropic.com/v1/messages \
    -H "x-api-key: $ANTHROPIC_API_KEY" \
    -H "anthropic-version: 2026-10-21" \
    -H "content-type: application/json" \
    -d '{
      "model": "claude-opus-5-6",
      "max_tokens": 20000,
      "messages": [{"role": "user", "content": "Large input that uses most of context window..."}]
    }'
  ```

  ```bash CLI
  ant messages create \
    --model claude-opus-5-6 \
    --max-tokens 20000 \
    --message '{role: user, content: "Large input that uses most of context window..."}'
  ```

  ```python Python
  client = anthropic.Anthropic()

  # Request with maximum tokens to get as much as possible
  response = client.beta.messages.create(
      model="claude-opus-5-6",
      max_tokens=20000,  # Python SDK requires streaming for max_tokens above ~21k
      messages=[
          {"role": "user", "content": "Large input that uses most of context window..."}
      ],
  )

  if response.stop_reason == "model_context_window_exceeded":
      # Response hit context window limit before max_tokens
      print("Response reached model's context window limit")
      # The response is still valid but was limited by context window
  ```

  ```typescript TypeScript
  const client = new Anthropic();

  // Request with maximum tokens to get as much as possible
  const response = await client.beta.messages.create({
    model: "claude-opus-5-6",
    max_tokens: 20000,
    messages: [{ role: "user", content: "Large input that uses most of context window..." }]
  });

  if (response.stop_reason === "model_context_window_exceeded") {
    // Response hit context window limit before max_tokens
    console.log("Response reached model's context window limit");
    // The response is still valid but was limited by context window
  }
  ```

  ```csharp C#
  AnthropicClient client = new();

  // Request with maximum tokens to get as much as possible
  var response = await client.Beta.Messages.Create(new MessageCreateParams
  {
      Model = Model.ClaudeOpus5_6,
      MaxTokens = 20000,
      Messages = [new BetaUserMessageParam { Content = "Large input that uses most of context window..." }]
  });

  if (response.StopReason?.Value() == BetaStopReason.ModelContextWindowExceeded)
  {
      // Response hit context window limit before max_tokens
      Console.WriteLine("Response reached model's context window limit");
      // The response is still valid but was limited by context window
  }
  ```

  ```go Go
  client := anthropic.NewClient()

  // Request with maximum tokens to get as much as possible
  response, err := client.Beta.Messages.New(context.TODO(), anthropic.BetaMessageNewParams{
  	Model:     anthropic.ModelClaudeOpus5_6,
  	MaxTokens: 20000,
  	Messages: []anthropic.BetaMessageParam{
  		anthropic.NewBetaUserMessage(anthropic.NewBetaTextBlock("Large input that uses most of context window...")),
  	},
  })
  if err != nil {
  	log.Fatal(err)
  }

  if response.StopReason == anthropic.BetaStopReasonModelContextWindowExceeded {
  	// Response hit context window limit before max_tokens
  	fmt.Println("Response reached model's context window limit")
  	// The response is still valid but was limited by context window
  }
  ```

  ```java Java
  AnthropicClient client = AnthropicOkHttpClient.fromEnv();

  // Request with maximum tokens to get as much as possible
  BetaMessage response = client.beta().messages().create(
      MessageCreateParams.builder()
          .model(Model.CLAUDE_OPUS_5_6)
          .maxTokens(20000L)
          .addUserMessage("Large input that uses most of context window...")
          .build()
  );

  if (response.stopReason().map(BetaStopReason.MODEL_CONTEXT_WINDOW_EXCEEDED::equals).orElse(false)) {
      // Response hit context window limit before max_tokens
      IO.println("Response reached model's context window limit");
      // The response is still valid but was limited by context window
  }
  ```

  ```php PHP
  $client = new Client();

  // Request with maximum tokens to get as much as possible
  $response = $client->beta->messages->create(
      maxTokens: 20000,
      messages: [['role' => 'user', 'content' => 'Large input that uses most of context window...']],
      model: 'claude-opus-5-6',
  );

  if ($response->stopReason === 'model_context_window_exceeded') {
      // Response hit context window limit before max_tokens
      echo 'Response reached model\'s context window limit', PHP_EOL;
      // The response is still valid but was limited by context window
  }
  ```

  ```ruby Ruby
  client = Anthropic::Client.new

  # Request with maximum tokens to get as much as possible
  response = client.beta.messages.create(
    model: "claude-opus-5-6",
    max_tokens: 20000,
    messages: [{ role: "user", content: "Large input that uses most of context window..." }]
  )

  if response.stop_reason == :model_context_window_exceeded
    # Response hit context window limit before max_tokens
    puts "Response reached model's context window limit"
    # The response is still valid but was limited by context window
  end
  ```

  ```rust Rust
  let client = Client::from_env()?;

  // Request with maximum tokens to get as much as possible
  let question = BetaMessageParam::user("Large input that uses most of context window...");
  let params = MessageCreateParams::builder()
      .model(Model::ClaudeOpus5_6)
      .max_tokens(20_000)
      .messages([question])
      .build();
  let response = client.beta().messages().create(params).await?;

  if response.stop_reason == Some(BetaStopReason::ModelContextWindowExceeded) {
      // Response hit context window limit before max_tokens
      println!("Response reached model's context window limit");
      // The response is still valid but was limited by context window
  }
  ```
</CodeGroup>

### server\_timeout

The API ended the request at or before its [server timeout](https://platform.claude.com/docs/en/build-with-claude/resumption-requests#server-timeout). Only a request that enables Resumable Messages, which are in beta, gets this value. Treat the response as truncated, because `content` holds only the complete blocks. The `type` of `stop_details.resumption` determines what you do next:

* **`available`:** [Resume the turn](https://platform.claude.com/docs/en/build-with-claude/resumption#resume-a-turn) with the token in that object.
* **Any other type:** See [The response has no token](https://platform.claude.com/docs/en/build-with-claude/resumption-troubleshooting#the-response-has-no-token) in Resumable Messages troubleshooting.

### schema\_enforcement\_failed

In rare cases, a response with [structured outputs](https://platform.claude.com/docs/en/build-with-claude/structured-outputs) or [strict tool use](https://platform.claude.com/docs/en/agents-and-tools/tool-use/strict-tool-use) might not match your schema. On models later than Claude 5.5, this stop reason can tell you when. Discard the response, and don’t run its tool calls. To learn more, see [Troubleshooting structured outputs](https://platform.claude.com/docs/en/build-with-claude/structured-outputs/troubleshooting#schema-enforcement-failed).

## Best practices for handling stop reasons

### Always check stop\_reason

Make it a habit to check the `stop_reason` in your response handling logic:

<CodeGroup exclude="shell">
  ```python Python
  def handle_response(response):
      match response.stop_reason:
          case "tool_use":
              return handle_tool_use(response)
          case "max_tokens":
              return handle_truncation(response)
          case "model_context_window_exceeded":
              return handle_context_limit(response)
          case "pause_turn":
              return handle_pause(response)
          case "refusal":
              return handle_refusal(response)
          case _:
              # Handle end_turn and other cases
              return next(
                  (block.text for block in response.content if block.type == "text"),
                  "",
              )
  ```

  ```typescript TypeScript
  function handleResponse(response: Anthropic.Beta.BetaMessage): string {
    switch (response.stop_reason) {
      case "tool_use":
        return handleToolUse(response);
      case "max_tokens":
        return handleTruncation(response);
      case "model_context_window_exceeded":
        return handleContextLimit(response);
      case "pause_turn":
        return handlePause(response);
      case "refusal":
        return handleRefusal(response);
      default: {
        // Handle end_turn and other cases
        const textBlock = response.content.find((block) => block.type === "text");
        return textBlock?.text ?? "";
      }
    }
  }
  ```

  ```csharp C#
  static string HandleResponse(BetaMessage response)
  {
      return response.StopReason?.Value() switch
      {
          BetaStopReason.ToolUse => HandleToolUse(response),
          BetaStopReason.MaxTokens => HandleTruncation(response),
          BetaStopReason.ModelContextWindowExceeded => HandleContextLimit(response),
          BetaStopReason.PauseTurn => HandlePause(response),
          BetaStopReason.Refusal => HandleRefusal(response),
          // Handle end_turn and other cases
          _ => response.Content.Select(b => b.Value).OfType<BetaTextBlock>().FirstOrDefault()?.Text ?? "",
      };
  }
  ```

  ```go Go
  func handleResponse(response *anthropic.BetaMessage) string {
  	switch response.StopReason {
  	case anthropic.BetaStopReasonToolUse:
  		return handleToolUse(response)
  	case anthropic.BetaStopReasonMaxTokens:
  		return handleTruncation(response)
  	case anthropic.BetaStopReasonModelContextWindowExceeded:
  		return handleContextLimit(response)
  	case anthropic.BetaStopReasonPauseTurn:
  		return handlePause(response)
  	case anthropic.BetaStopReasonRefusal:
  		return handleRefusal(response)
  	default:
  		// Handle end_turn and other cases
  		for _, block := range response.Content {
  			if textBlock, ok := block.AsAny().(anthropic.BetaTextBlock); ok {
  				return textBlock.Text
  			}
  		}
  		return ""
  	}
  }
  ```

  ```java Java
  static String handleResponse(BetaMessage response) {
      BetaStopReason reason = response.stopReason().orElse(BetaStopReason.END_TURN);
      if (reason.equals(BetaStopReason.TOOL_USE)) {
          return handleToolUse(response);
      } else if (reason.equals(BetaStopReason.MAX_TOKENS)) {
          return handleTruncation(response);
      } else if (reason.equals(BetaStopReason.MODEL_CONTEXT_WINDOW_EXCEEDED)) {
          return handleContextLimit(response);
      } else if (reason.equals(BetaStopReason.PAUSE_TURN)) {
          return handlePause(response);
      } else if (reason.equals(BetaStopReason.REFUSAL)) {
          return handleRefusal(response);
      }
      // Handle end_turn and other cases
      return response.content().stream()
          .filter(BetaContentBlock::isText)
          .findFirst()
          .map(block -> block.asText().text())
          .orElse("");
  }
  ```

  ```php PHP
  function handle_response($response): string
  {
      return match ($response->stopReason) {
          'tool_use' => handle_tool_use($response),
          'max_tokens' => handle_truncation($response),
          'model_context_window_exceeded' => handle_context_limit($response),
          'pause_turn' => handle_pause($response),
          'refusal' => handle_refusal($response),
          // Handle end_turn and other cases
          default => array_find($response->content, static fn ($block): bool => $block->type === 'text')?->text ?? '',
      };
  }
  ```

  ```ruby Ruby
  def handle_response(response)
    case response.stop_reason
    when :tool_use then handle_tool_use(response)
    when :max_tokens then handle_truncation(response)
    when :model_context_window_exceeded then handle_context_limit(response)
    when :pause_turn then handle_pause(response)
    when :refusal then handle_refusal(response)
    else
      # Handle end_turn and other cases
      response.content.find { it.type == :text }&.text
    end
  end
  ```

  ```rust Rust
  fn handle_response(response: &Message) -> String {
      match response.stop_reason {
          Some(StopReason::ToolUse) => handle_tool_use(response),
          Some(StopReason::MaxTokens) => handle_truncation(response),
          Some(StopReason::ModelContextWindowExceeded) => handle_context_limit(response),
          Some(StopReason::PauseTurn) => handle_pause(response),
          Some(StopReason::Refusal) => handle_refusal(response),
          // Handle end_turn and other cases
          _ => response.text(),
      }
  }
  ```
</CodeGroup>

These examples treat any other value as a complete response. Add a case for [`schema_enforcement_failed`](https://platform.claude.com/docs/en/build-with-claude/handling-stop-reasons#schema-enforcement-failed) if you use structured outputs or strict tools.

### Handle truncated responses gracefully

When a response is truncated because of token limits or the context window, append a notice so the reader knows the output is incomplete. To continue generating from where the response left off instead, see [Ensuring complete responses](https://platform.claude.com/docs/en/build-with-claude/handling-stop-reasons#ensuring-complete-responses).

<CodeGroup exclude="shell">
  ```python Python
  def handle_truncated_response(response):
      text = next((block.text for block in response.content if block.type == "text"), "")
      if response.stop_reason in ["max_tokens", "model_context_window_exceeded"]:
          if response.stop_reason == "max_tokens":
              note = "[Response truncated due to max_tokens limit]"
          else:
              note = "[Response truncated due to context window limit]"
          return f"{text}\n\n{note}"
      return text
  ```

  ```typescript TypeScript
  function handleTruncatedResponse(response: Anthropic.Beta.BetaMessage): string {
    const textBlock = response.content.find((block) => block.type === "text");
    const text = textBlock?.text ?? "";

    if (
      response.stop_reason === "max_tokens" ||
      response.stop_reason === "model_context_window_exceeded"
    ) {
      const note =
        response.stop_reason === "max_tokens"
          ? "[Response truncated due to max_tokens limit]"
          : "[Response truncated due to context window limit]";
      return `${text}\n\n${note}`;
    }
    return text;
  }
  ```

  ```csharp C#
  static string HandleTruncatedResponse(BetaMessage response)
  {
      var text = response.Content.Select(b => b.Value).OfType<BetaTextBlock>().FirstOrDefault()?.Text ?? "";
      var reason = response.StopReason?.Value();

      if (reason is BetaStopReason.MaxTokens or BetaStopReason.ModelContextWindowExceeded)
      {
          var note = reason == BetaStopReason.MaxTokens
              ? "[Response truncated due to max_tokens limit]"
              : "[Response truncated due to context window limit]";
          return $"{text}\n\n{note}";
      }
      return text;
  }
  ```

  ```go Go
  func handleTruncatedResponse(response *anthropic.BetaMessage) string {
  	text := ""
  	for _, block := range response.Content {
  		if textBlock, ok := block.AsAny().(anthropic.BetaTextBlock); ok {
  			text = textBlock.Text
  			break
  		}
  	}

  	if response.StopReason == anthropic.BetaStopReasonMaxTokens ||
  		response.StopReason == anthropic.BetaStopReasonModelContextWindowExceeded {
  		note := "[Response truncated due to context window limit]"
  		if response.StopReason == anthropic.BetaStopReasonMaxTokens {
  			note = "[Response truncated due to max_tokens limit]"
  		}
  		return text + "\n\n" + note
  	}
  	return text
  }
  ```

  ```java Java
  static String handleTruncatedResponse(BetaMessage response) {
      String text = response.content().stream()
          .filter(BetaContentBlock::isText)
          .findFirst()
          .map(block -> block.asText().text())
          .orElse("");
      BetaStopReason reason = response.stopReason().orElse(BetaStopReason.END_TURN);

      if (reason.equals(BetaStopReason.MAX_TOKENS)
              || reason.equals(BetaStopReason.MODEL_CONTEXT_WINDOW_EXCEEDED)) {
          String note = reason.equals(BetaStopReason.MAX_TOKENS)
              ? "[Response truncated due to max_tokens limit]"
              : "[Response truncated due to context window limit]";
          return text + "\n\n" + note;
      }
      return text;
  }
  ```

  ```php PHP
  function handle_truncated_response($response): string
  {
      $text = array_find($response->content, static fn ($block): bool => $block->type === 'text')?->text ?? '';

      if (in_array($response->stopReason, ['max_tokens', 'model_context_window_exceeded'], true)) {
          $note = $response->stopReason === 'max_tokens'
              ? '[Response truncated due to max_tokens limit]'
              : '[Response truncated due to context window limit]';
          return "{$text}\n\n{$note}";
      }
      return $text;
  }
  ```

  ```ruby Ruby
  def handle_truncated_response(response)
    text = response.content.find { it.type == :text }&.text

    if [:max_tokens, :model_context_window_exceeded].include?(response.stop_reason)
      note = if response.stop_reason == :max_tokens
        "[Response truncated due to max_tokens limit]"
      else
        "[Response truncated due to context window limit]"
      end
      return "#{text}\n\n#{note}"
    end
    text
  end
  ```

  ```rust Rust
  fn handle_truncated_response(response: &Message) -> String {
      let text = response.text();
      let limit = match response.stop_reason {
          Some(StopReason::MaxTokens) => "max_tokens",
          Some(StopReason::ModelContextWindowExceeded) => "context window",
          _ => return text,
      };
      format!("{text}\n\n[Response truncated due to {limit} limit]")
  }
  ```
</CodeGroup>

### Implement retry logic for pause\_turn

When you use [server tools](https://platform.claude.com/docs/en/agents-and-tools/tool-use/server-tools), the API might return `pause_turn` if the server-side sampling loop reaches its iteration limit (default 10). Handle this by adding the paused response to your messages unchanged and sending the request again. If the response includes a `container`, [send its ID back](https://platform.claude.com/docs/en/agents-and-tools/tool-use/code-execution-tool#container-reuse) as well. Without it, the next request starts a new container, and files from earlier in the turn are lost.

<CodeGroup exclude="shell:cURL, shell:CLI">
  <CodeGroupItem language="cURL">
    This workflow needs more logic than a single shell command. Use the [Anthropic SDK](https://platform.claude.com/docs/en/cli-sdks-libraries/overview) to run it.
  </CodeGroupItem>

  <CodeGroupItem language="CLI">
    This workflow needs more logic than a single shell command. Use the [Anthropic SDK](https://platform.claude.com/docs/en/cli-sdks-libraries/overview) to run it.
  </CodeGroupItem>

  ```python Python
  client = anthropic.Anthropic()


  def handle_server_tool_conversation(client, user_query, tools, max_requests=5):
      messages = [{"role": "user", "content": user_query}]
      container_id = None

      for _ in range(max_requests):
          response = client.messages.create(
              model="claude-opus-5-6",
              max_tokens=4096,
              messages=messages,
              tools=tools,
              container=container_id,
          )

          if response.stop_reason != "pause_turn":
              # Not paused: return the response
              return response

          # pause_turn: add the paused response as an assistant message, then continue
          messages.append({"role": "assistant", "content": response.content})

          # If the tools ran in a container, send its ID back so its files are kept
          if response.container:
              container_id = response.container.id

      # Still paused after max_requests requests: return the last response
      return response


  response = handle_server_tool_conversation(
      client,
      "Use the code execution tool to find the 1,000th prime number.",
      [{"type": "code_execution_20250825", "name": "code_execution"}],
  )
  print(response.stop_reason)
  ```

  ```typescript TypeScript
  const client = new Anthropic();

  async function handleServerToolConversation(
    client: Anthropic,
    userQuery: string,
    tools: Anthropic.ToolUnion[],
    maxRequests = 5
  ): Promise<Anthropic.Message> {
    const messages: Anthropic.MessageParam[] = [{ role: "user", content: userQuery }];
    let containerId: string | null = null;
    let response: Anthropic.Message;
    let requestCount = 0;

    do {
      response = await client.messages.create({
        model: "claude-opus-5-6",
        max_tokens: 4096,
        messages,
        tools,
        container: containerId
      });

      if (response.stop_reason !== "pause_turn") {
        // Not paused: return the response
        return response;
      }

      // pause_turn: add the paused response as an assistant message, then continue
      messages.push({ role: "assistant", content: response.content });

      // If the tools ran in a container, send its ID back so its files are kept
      if (response.container) {
        containerId = response.container.id;
      }
    } while (++requestCount < maxRequests);

    // Still paused after maxRequests requests: return the last response
    return response;
  }

  const response = await handleServerToolConversation(
    client,
    "Use the code execution tool to find the 1,000th prime number.",
    [{ type: "code_execution_20250825", name: "code_execution" }]
  );
  console.log(response.stop_reason);
  ```

  ```csharp C#
  // A server tool turn can run for minutes, longer than the SDK's default timeout,
  // which it sets from MaxTokens (about 2 minutes at 4096).
  AnthropicClient client = new() { Timeout = TimeSpan.FromMinutes(10) };

  static async Task<Message> HandleServerToolConversation(
      AnthropicClient client,
      string userQuery,
      List<ToolUnion> tools,
      int maxRequests = 5)
  {
      List<MessageParam> messages = [new UserMessageParam { Content = userQuery }];
      MessageCreateParamsContainer? container = null;
      Message response;
      var requestCount = 0;

      do
      {
          response = await client.Messages.Create(new MessageCreateParams
          {
              Model = Model.ClaudeOpus5_6,
              MaxTokens = 4096,
              Messages = messages,
              Tools = tools,
              Container = container
          });

          if (response.StopReason != StopReason.PauseTurn)
          {
              // Not paused: return the response
              return response;
          }

          // pause_turn: add the paused response as an assistant message, then continue
          // Request and response blocks are separate types: copy each block's JSON unchanged
          messages.Add(new AssistantMessageParam
          {
              Content = response.Content.Select(block => new ContentBlockParam(block.Json)).ToList()
          });

          // If the tools ran in a container, send its ID back so its files are kept
          if (response.Container is not null)
          {
              container = response.Container.ID;
          }
      } while (++requestCount < maxRequests);

      // Still paused after maxRequests requests: return the last response
      return response;
  }

  var response = await HandleServerToolConversation(
      client,
      "Use the code execution tool to find the 1,000th prime number.",
      [new CodeExecutionTool20250825()]);
  Console.WriteLine(response.StopReason?.Raw());
  ```

  ```go Go
  func handleServerToolConversation(
  	client anthropic.Client,
  	userQuery string,
  	tools []anthropic.ToolUnionParam,
  	maxRequests int,
  ) (*anthropic.Message, error) {
  	messages := []anthropic.MessageParam{
  		anthropic.NewUserMessage(anthropic.NewTextBlock(userQuery)),
  	}
  	var container anthropic.MessageCreateParamsContainerUnion
  	var response *anthropic.Message
  	var err error

  	for range maxRequests {
  		response, err = client.Messages.New(context.TODO(), anthropic.MessageNewParams{
  			Model:     anthropic.ModelClaudeOpus5_6,
  			MaxTokens: 4096,
  			Messages:  messages,
  			Tools:     tools,
  			Container: container,
  		})
  		if err != nil {
  			return nil, err
  		}

  		if response.StopReason != anthropic.StopReasonPauseTurn {
  			// Not paused: return the response
  			return response, nil
  		}

  		// pause_turn: add the paused response as an assistant message, then continue
  		messages = append(messages, response.ToParam())

  		// If the tools ran in a container, send its ID back so its files are kept
  		if response.Container.ID != "" {
  			container.OfString = anthropic.String(response.Container.ID)
  		}
  	}

  	// Still paused after maxRequests requests: return the last response
  	return response, nil
  }

  func main() {
  	client := anthropic.NewClient()

  	response, err := handleServerToolConversation(
  		client,
  		"Use the code execution tool to find the 1,000th prime number.",
  		[]anthropic.ToolUnionParam{
  			{OfCodeExecutionTool20250825: &anthropic.CodeExecutionTool20250825Param{}},
  		},
  		5,
  	)
  	if err != nil {
  		log.Fatal(err)
  	}
  	fmt.Println(response.StopReason)
  }
  ```

  ```java Java
  Message handleServerToolConversation(
      AnthropicClient client,
      String userQuery,
      List<ToolUnion> tools,
      int maxRequests
  ) {
      var params = MessageCreateParams.builder()
          .model(Model.CLAUDE_OPUS_5_6)
          .maxTokens(4096L)
          .tools(tools)
          .addUserMessage(userQuery);
      Message response = null;

      for (int request = 0; request < maxRequests; request++) {
          response = client.messages().create(params.build());

          boolean paused = response.stopReason().filter(StopReason.PAUSE_TURN::equals).isPresent();
          if (!paused) {
              // Not paused: return the response
              return response;
          }

          // pause_turn: add the paused response as an assistant message, then continue
          params.addMessage(response);

          // If the tools ran in a container, send its ID back so its files are kept
          response.container().ifPresent(container -> params.container(container.id()));
      }

      // Still paused after maxRequests requests: return the last response
      return response;
  }

  void main() {
      AnthropicClient client = AnthropicOkHttpClient.fromEnv();

      Message response = handleServerToolConversation(
          client,
          "Use the code execution tool to find the 1,000th prime number.",
          List.of(ToolUnion.ofCodeExecutionTool20250825(CodeExecutionTool20250825.builder().build())),
          5
      );
      response.stopReason().ifPresent(IO::println);
  }
  ```

  ```php PHP
  $client = new Client();

  function handle_server_tool_conversation(
      Client $client,
      string $userQuery,
      array $tools,
      int $maxRequests = 5,
  ): Message {
      $messages = [['role' => 'user', 'content' => $userQuery]];
      $containerId = null;
      $requestCount = 0;

      do {
          $response = $client->messages->create(
              maxTokens: 4096,
              messages: $messages,
              model: Model::CLAUDE_OPUS_5_6,
              tools: $tools,
              container: $containerId,
          );

          if ($response->stopReason !== StopReason::PAUSE_TURN->value) {
              // Not paused: return the response
              return $response;
          }

          // pause_turn: add the paused response as an assistant message, then continue
          $messages[] = ['role' => 'assistant', 'content' => $response->content];

          // If the tools ran in a container, send its ID back so its files are kept
          $containerId = $response->container->id ?? $containerId;
      } while (++$requestCount < $maxRequests);

      // Still paused after $maxRequests requests: return the last response
      return $response;
  }

  $response = handle_server_tool_conversation(
      $client,
      'Use the code execution tool to find the 1,000th prime number.',
      [new CodeExecutionTool20250825()],
  );
  echo $response->stopReason, PHP_EOL;
  ```

  ```ruby Ruby
  client = Anthropic::Client.new

  def handle_server_tool_conversation(client, user_query, tools, max_requests: 5)
    messages = [{ role: "user", content: user_query }]
    container_id = nil
    response = nil

    max_requests.times do
      response = client.messages.create(
        model: Anthropic::Model::CLAUDE_OPUS_5_6,
        max_tokens: 4096,
        messages:,
        tools:,
        container: container_id
      )

      # Not paused: return the response
      return response unless response.stop_reason == :pause_turn

      # pause_turn: add the paused response as an assistant message, then continue
      messages << { role: "assistant", content: response.content }

      # If the tools ran in a container, send its ID back so its files are kept
      container_id = response.container&.id || container_id
    end

    # Still paused after max_requests requests: return the last response
    response
  end

  response = handle_server_tool_conversation(
    client,
    "Use the code execution tool to find the 1,000th prime number.",
    [Anthropic::CodeExecutionTool20250825.new]
  )
  puts response.stop_reason
  ```

  ```rust Rust
  async fn handle_server_tool_conversation(
      client: &Client,
      user_query: &str,
      tools: Vec<ToolUnion>,
      max_requests: usize,
  ) -> anthropic::Result<Message> {
      let question = MessageParam::user(user_query);
      let mut params = MessageCreateParams::builder()
          .model(Model::ClaudeOpus5_6)
          .max_tokens(4096)
          .messages([question])
          .tools(tools)
          .build();
      let mut response = client.messages().create(&params).await?;

      for _ in 1..max_requests {
          if response.stop_reason != Some(StopReason::PauseTurn) {
              break;
          }

          // If the tools ran in a container, send its ID back so its files are kept
          if let Some(container) = &response.container {
              params = params.container(&container.id);
          }

          // pause_turn: add the paused response as an assistant message, then continue
          params = params.add_message(response);
          response = client.messages().create(&params).await?;
      }

      // Not paused, or still paused after max_requests requests: return the last response
      Ok(response)
  }

  #[tokio::main]
  async fn main() -> anthropic::Result<()> {
      let client = Client::from_env()?;

      let query = "Use the code execution tool to find the 1,000th prime number.";
      let tools = vec![CodeExecutionTool20250825::new().into()];
      let response = handle_server_tool_conversation(&client, query, tools, 5).await?;
      if let Some(stop_reason) = response.stop_reason {
          println!("{stop_reason}");
      }
      Ok(())
  }
  ```
</CodeGroup>

The function returns the last response, which holds only the final part of the turn. To show the whole turn or to continue the conversation, keep the paused responses as well.

If the request enables Resumable Messages, which are in beta, continue a `pause_turn` response with its resumption token. A continuation request that enables Resumable Messages and has no token can return a 400 error. For the steps, see [Server tools](https://platform.claude.com/docs/en/build-with-claude/resumption-special-cases#server-tools) in Resumable Messages with other features.

## Stop reasons versus errors

It’s important to distinguish between `stop_reason` values and actual errors:

### Stop reasons (successful responses)

* Part of the response body
* Indicate why generation stopped normally
* Response contains a message

### Errors (failed requests)

* HTTP status codes 4xx or 5xx
* Indicate request processing failures
* Response contains error details

<CodeGroup>
  ```bash cURL
  # cURL exits non-zero on HTTP errors with --fail-with-body; inspect
  # $? for errors and stop_reason for successful responses.
  curl --fail-with-body https://api.anthropic.com/v1/messages \
    -H "x-api-key: $ANTHROPIC_API_KEY" \
    -H "anthropic-version: 2026-10-21" \
    -H "content-type: application/json" \
    -d '{
      "model": "claude-opus-5-6",
      "max_tokens": 1024,
      "messages": [{"role": "user", "content": "Hello!"}]
    }'
  ```

  ```bash CLI
  # The CLI exits non-zero on API errors; stop_reason appears on success.
  ant messages create \
    --model claude-opus-5-6 \
    --max-tokens 1024 \
    --message '{role: user, content: "Hello!"}'
  ```

  ```python Python
  client = anthropic.Anthropic()

  try:
      response = client.messages.create(
          model="claude-opus-5-6",
          max_tokens=1024,
          messages=[{"role": "user", "content": "Hello!"}],
      )

      # Handle successful response with stop_reason
      if response.stop_reason == "max_tokens":
          print("Response was truncated")

  except anthropic.APIStatusError as e:
      # Handle actual errors
      match e.status_code:
          case 429:
              print("Rate limit exceeded")
          case 500:
              print("Server error")
  ```

  ```typescript TypeScript
  const client = new Anthropic();

  try {
    const response = await client.messages.create({
      model: "claude-opus-5-6",
      max_tokens: 1024,
      messages: [{ role: "user", content: "Hello!" }]
    });

    // Handle successful response with stop_reason
    if (response.stop_reason === "max_tokens") {
      console.log("Response was truncated");
    }
  } catch (err) {
    // Handle actual errors
    if (err instanceof Anthropic.APIError) {
      switch (err.status) {
        case 429:
          console.log("Rate limit exceeded");
          break;
        case 500:
          console.log("Server error");
          break;
      }
    } else {
      throw err;
    }
  }
  ```

  ```csharp C#
  AnthropicClient client = new();

  try
  {
      var response = await client.Messages.Create(new MessageCreateParams
      {
          Model = Model.ClaudeOpus5_6,
          MaxTokens = 1024,
          Messages = [new UserMessageParam { Content = "Hello!" }]
      });

      // Handle successful response with stop_reason
      if (response.StopReason == "max_tokens")
      {
          Console.WriteLine("Response was truncated");
      }
  }
  catch (AnthropicRateLimitException)
  {
      // Handle actual errors
      Console.WriteLine("Rate limit exceeded");
  }
  catch (Anthropic5xxException)
  {
      Console.WriteLine("Server error");
  }
  ```

  ```go Go
  client := anthropic.NewClient()

  response, err := client.Messages.New(context.TODO(), anthropic.MessageNewParams{
  	Model:     anthropic.ModelClaudeOpus5_6,
  	MaxTokens: 1024,
  	Messages: []anthropic.MessageParam{
  		anthropic.NewUserMessage(anthropic.NewTextBlock("Hello!")),
  	},
  })
  if err != nil {
  	// Handle actual errors
  	var apiErr *anthropic.Error
  	if errors.As(err, &apiErr) {
  		switch apiErr.StatusCode {
  		case 429:
  			fmt.Println("Rate limit exceeded")
  		case 500:
  			fmt.Println("Server error")
  		}
  	}
  	log.Fatal(err)
  }

  // Handle successful response with stop_reason
  if response.StopReason == "max_tokens" {
  	fmt.Println("Response was truncated")
  }
  ```

  ```java Java
  AnthropicClient client = AnthropicOkHttpClient.fromEnv();

  try {
      Message response = client.messages().create(
          MessageCreateParams.builder()
              .model(Model.CLAUDE_OPUS_5_6)
              .maxTokens(1024L)
              .addUserMessage("Hello!")
              .build()
      );

      // Handle successful response with stop_reason
      if (response.stopReason().map(StopReason.MAX_TOKENS::equals).orElse(false)) {
          IO.println("Response was truncated");
      }
  } catch (RateLimitException e) {
      // Handle actual errors
      IO.println("Rate limit exceeded");
  } catch (AnthropicServiceException e) {
      if (e.statusCode() == 500) {
          IO.println("Server error");
      }
  }
  ```

  ```php PHP
  $client = new Client();

  try {
      $response = $client->messages->create(
          maxTokens: 1024,
          messages: [['role' => 'user', 'content' => 'Hello!']],
          model: Model::CLAUDE_OPUS_5_6,
      );

      // Handle successful response with stop_reason
      if ($response->stopReason === 'max_tokens') {
          echo 'Response was truncated', PHP_EOL;
      }
  } catch (RateLimitException $e) {
      // Handle actual errors
      echo 'Rate limit exceeded', PHP_EOL;
  } catch (InternalServerException $e) {
      echo 'Server error', PHP_EOL;
  }
  ```

  ```ruby Ruby
  client = Anthropic::Client.new

  begin
    response = client.messages.create(
      model: Anthropic::Model::CLAUDE_OPUS_5_6,
      max_tokens: 1024,
      messages: [{ role: "user", content: "Hello!" }]
    )

    # Handle successful response with stop_reason
    if response.stop_reason == :max_tokens
      puts "Response was truncated"
    end
  rescue Anthropic::Errors::RateLimitError
    # Handle actual errors
    puts "Rate limit exceeded"
  rescue Anthropic::Errors::APIStatusError => e
    puts "Server error" if e.status == 500
  end
  ```

  ```rust Rust
  let client = Client::from_env()?;

  let question = MessageParam::user("Hello!");
  let params = MessageCreateParams::builder()
      .model(Model::ClaudeOpus5_6)
      .max_tokens(1024)
      .messages([question])
      .build();

  match client.messages().create(params).await {
      // Handle successful response with stop_reason
      Ok(response) => {
          if response.stop_reason == Some(StopReason::MaxTokens) {
              println!("Response was truncated");
          }
      }
      // Handle actual errors
      Err(CallError::Api(error)) if error.status() == 429 => println!("Rate limit exceeded"),
      Err(CallError::Api(error)) if error.status() == 500 => println!("Server error"),
      Err(error) => return Err(error.into()),
  }
  ```
</CodeGroup>

## Streaming considerations

When using streaming, `stop_reason` is:

* `null` in the initial `message_start` event
* Provided in the `message_delta` event
* Not provided in any other events

<CodeGroup>
  ```bash cURL
  # The message_delta event in the SSE stream carries stop_reason.
  curl -N https://api.anthropic.com/v1/messages \
    -H "x-api-key: $ANTHROPIC_API_KEY" \
    -H "anthropic-version: 2026-10-21" \
    -H "content-type: application/json" \
    -d '{
      "model": "claude-opus-5-6",
      "max_tokens": 1024,
      "stream": true,
      "messages": [{"role": "user", "content": "Hello!"}]
    }'
  ```

  ```bash CLI
  # stop_reason appears in the message_delta event.
  ant messages create --stream \
    --model claude-opus-5-6 \
    --max-tokens 1024 \
    --message '{role: user, content: "Hello!"}'
  ```

  ```python Python
  client = anthropic.Anthropic()

  with client.messages.stream(
      model="claude-opus-5-6",
      max_tokens=1024,
      messages=[{"role": "user", "content": "Hello!"}],
  ) as stream:
      for event in stream:
          if event.type == "message_delta":
              stop_reason = event.delta.stop_reason
              if stop_reason:
                  print(f"Stream ended with: {stop_reason}")
  ```

  ```typescript TypeScript
  const client = new Anthropic();

  const stream = client.messages.stream({
    model: "claude-opus-5-6",
    max_tokens: 1024,
    messages: [{ role: "user", content: "Hello!" }]
  });

  for await (const event of stream) {
    if (event.type === "message_delta" && event.delta.stop_reason) {
      console.log(`Stream ended with: ${event.delta.stop_reason}`);
    }
  }
  ```

  ```csharp C#
  AnthropicClient client = new();

  var parameters = new MessageCreateParams
  {
      Model = Model.ClaudeOpus5_6,
      MaxTokens = 1024,
      Messages = [new UserMessageParam { Content = "Hello!" }]
  };

  await foreach (var streamEvent in client.Messages.CreateStreaming(parameters))
  {
      switch (streamEvent.Value)
      {
          case RawMessageDeltaEvent deltaEvent when deltaEvent.Delta.StopReason is not null:
              Console.WriteLine($"Stream ended with: {deltaEvent.Delta.StopReason}");
              break;
      }
  }
  ```

  ```go Go
  client := anthropic.NewClient()

  stream := client.Messages.NewStreaming(context.TODO(), anthropic.MessageNewParams{
  	Model:     anthropic.ModelClaudeOpus5_6,
  	MaxTokens: 1024,
  	Messages: []anthropic.MessageParam{
  		anthropic.NewUserMessage(anthropic.NewTextBlock("Hello!")),
  	},
  })

  // Accumulate events into the final Message, which carries stop_reason.
  message := anthropic.Message{}
  for stream.Next() {
  	if err := message.Accumulate(stream.Current()); err != nil {
  		log.Fatal(err)
  	}
  }
  if err := stream.Err(); err != nil {
  	log.Fatal(err)
  }

  if message.StopReason != "" {
  	fmt.Printf("Stream ended with: %s\n", message.StopReason)
  }
  ```

  ```java Java
  AnthropicClient client = AnthropicOkHttpClient.fromEnv();

  MessageCreateParams params = MessageCreateParams.builder()
      .model(Model.CLAUDE_OPUS_5_6)
      .maxTokens(1024L)
      .addUserMessage("Hello!")
      .build();

  // Accumulate events into the final Message, which carries stop_reason.
  MessageAccumulator accumulator = MessageAccumulator.create();
  try (StreamResponse<RawMessageStreamEvent> streamResponse =
          client.messages().createStreaming(params)) {
      streamResponse.stream().forEach(accumulator::accumulate);
  }

  accumulator.message().stopReason().ifPresent(stopReason ->
      IO.println("Stream ended with: " + stopReason)
  );
  ```

  ```php PHP
  $client = new Client();

  $stream = $client->messages->createStream(
      maxTokens: 1024,
      messages: [['role' => 'user', 'content' => 'Hello!']],
      model: Model::CLAUDE_OPUS_5_6,
  );

  foreach ($stream as $event) {
      if ($event instanceof \Anthropic\Messages\RawMessageDeltaEvent && $event->delta->stopReason !== null) {
          echo "Stream ended with: {$event->delta->stopReason}", PHP_EOL;
      }
  }
  ```

  ```ruby Ruby
  client = Anthropic::Client.new

  stream = client.messages.stream(
    model: Anthropic::Model::CLAUDE_OPUS_5_6,
    max_tokens: 1024,
    messages: [{ role: "user", content: "Hello!" }]
  )

  stream.each do |event|
    next unless event.type == :message_delta
    stop_reason = event.delta.stop_reason
    puts "Stream ended with: #{stop_reason}" if stop_reason
  end
  ```

  ```rust Rust
  let client = Client::from_env()?;

  let question = MessageParam::user("Hello!");
  let params = MessageCreateParams::builder()
      .model(Model::ClaudeOpus5_6)
      .max_tokens(1024)
      .messages([question])
      .build();

  let mut stream = client.messages().create_stream(params).await?;
  while let Some(event) = stream.try_next().await? {
      if let MessageStreamEvent::MessageDelta(event) = event
          && let Some(stop_reason) = event.delta.stop_reason
      {
          println!("Stream ended with: {stop_reason}");
      }
  }
  ```
</CodeGroup>

## Common patterns

### Handling tool use workflows

<Tip>
  **Simpler with tool runner:** The following example shows manual tool handling. For most use cases, the [tool runner](https://platform.claude.com/docs/en/agents-and-tools/tool-use/tool-runner) automatically handles tool execution with much less code.
</Tip>

Neither the following loop nor the tool runner supports async tools. The loop ends at the first response whose `stop_reason` isn’t `tool_use`, and a tool call can still be running then. For a loop that supports them, see [Build an async tool loop](https://platform.claude.com/docs/en/agents-and-tools/tool-use/async-tool-loop).

<CodeGroup exclude="shell">
  ```python Python
  def complete_tool_workflow(client, user_query, tools):
      messages = [{"role": "user", "content": user_query}]

      while True:
          response = client.messages.create(
              model="claude-opus-5-6",
              max_tokens=1024,
              messages=messages,
              tools=tools,
          )

          if response.stop_reason == "tool_use":
              # Run tools and continue
              tool_results = execute_tools(response.content)
              messages.append({"role": "assistant", "content": response.content})
              messages.append({"role": "user", "content": tool_results})
          else:
              # Final response
              return response
  ```

  ```typescript TypeScript
  async function completeToolWorkflow(
    client: Anthropic,
    userQuery: string,
    tools: Anthropic.ToolUnion[]
  ): Promise<Anthropic.Message> {
    const messages: Anthropic.MessageParam[] = [{ role: "user", content: userQuery }];

    while (true) {
      const response = await client.messages.create({
        model: "claude-opus-5-6",
        max_tokens: 1024,
        messages,
        tools
      });

      if (response.stop_reason === "tool_use") {
        // Run tools and continue
        const toolResults = executeTools(response.content);
        messages.push({ role: "assistant", content: response.content });
        messages.push({ role: "user", content: toolResults });
      } else {
        // Final response
        return response;
      }
    }
  }
  ```

  ```csharp C#
  static async Task<Message> CompleteToolWorkflow(
      AnthropicClient client,
      string userQuery,
      List<ToolUnion> tools)
  {
      List<MessageParam> messages = [new UserMessageParam { Content = userQuery }];

      while (true)
      {
          var response = await client.Messages.Create(new MessageCreateParams
          {
              Model = Model.ClaudeOpus5_6,
              MaxTokens = 1024,
              Messages = messages,
              Tools = tools
          });

          if (response.StopReason == "tool_use")
          {
              // Run tools and continue
              var toolResults = ExecuteTools(response.Content);
              messages.Add(new AssistantMessageParam
              {
                  Content = response.Content.Select(block => new ContentBlockParam(block.Json)).ToList()
              });
              messages.Add(new UserMessageParam { Content = toolResults });
          }
          else
          {
              // Final response
              return response;
          }
      }
  }
  ```

  ```go Go
  func completeToolWorkflow(
  	client anthropic.Client,
  	userQuery string,
  	tools []anthropic.ToolUnionParam,
  ) (*anthropic.Message, error) {
  	messages := []anthropic.MessageParam{anthropic.NewUserMessage(anthropic.NewTextBlock(userQuery))}

  	for {
  		response, err := client.Messages.New(context.TODO(), anthropic.MessageNewParams{
  			Model:     anthropic.ModelClaudeOpus5_6,
  			MaxTokens: 1024,
  			Messages:  messages,
  			Tools:     tools,
  		})
  		if err != nil {
  			return nil, err
  		}

  		if response.StopReason != "tool_use" {
  			// Final response
  			return response, nil
  		}

  		// Run tools and continue
  		toolResults := executeTools(response.Content)
  		var contentParams []anthropic.ContentBlockParamUnion
  		for _, block := range response.Content {
  			contentParams = append(contentParams, block.ToParam())
  		}
  		messages = append(messages, anthropic.NewAssistantMessage(contentParams...))
  		messages = append(messages, anthropic.NewUserMessage(toolResults...))
  	}
  }
  ```

  ```java Java
  static Message completeToolWorkflow(
      AnthropicClient client,
      String userQuery,
      List<Tool> tools
  ) {
      List<MessageParam> messages = new ArrayList<>();
      messages.add(MessageParam.ofUser(userQuery));

      while (true) {
          MessageCreateParams.Builder params = MessageCreateParams.builder()
              .model(Model.CLAUDE_OPUS_5_6)
              .maxTokens(1024L)
              .messages(messages);
          tools.forEach(params::addTool);

          Message response = client.messages().create(params.build());

          if (!response.stopReason().map(StopReason.TOOL_USE::equals).orElse(false)) {
              // Final response
              return response;
          }

          // Run tools and continue
          List<ToolResultBlockParam> toolResults = executeTools(response.content());
          messages.add(response.toParam());
          messages.add(MessageParam.ofUserOfContentBlockParams(
              toolResults.stream().map(ContentBlockParam::ofToolResult).toList()));
      }
  }
  ```

  ```php PHP
  function complete_tool_workflow(Client $client, string $userQuery, array $tools)
  {
      $messages = [['role' => 'user', 'content' => $userQuery]];

      while (true) {
          $response = $client->messages->create(
              maxTokens: 1024,
              messages: $messages,
              model: 'claude-opus-5-6',
              tools: $tools,
          );

          if ($response->stopReason !== 'tool_use') {
              // Final response
              return $response;
          }

          // Run tools and continue
          $toolResults = execute_tools($response->content);
          $messages[] = ['role' => 'assistant', 'content' => $response->content];
          $messages[] = ['role' => 'user', 'content' => $toolResults];
      }
  }
  ```

  ```ruby Ruby
  def complete_tool_workflow(client, user_query, tools)
    messages = [{ role: "user", content: user_query }]

    loop do
      response = client.messages.create(
        model: "claude-opus-5-6",
        max_tokens: 1024,
        messages: messages,
        tools: tools
      )

      # Final response
      return response unless response.stop_reason == :tool_use

      # Run tools and continue
      tool_results = execute_tools(response.content)
      messages << { role: "assistant", content: response.content }
      messages << { role: "user", content: tool_results }
    end
  end
  ```

  ```rust Rust
  async fn complete_tool_workflow(
      client: &Client,
      user_query: &str,
      tools: Vec<Tool>,
  ) -> anthropic::Result<Message> {
      let question = MessageParam::user(user_query);
      let mut params = MessageCreateParams::builder()
          .model(Model::ClaudeOpus5_6)
          .max_tokens(1024)
          .messages([question])
          .tools(tools)
          .build();

      loop {
          let response = client.messages().create(&params).await?;
          if response.stop_reason != Some(StopReason::ToolUse) {
              // Final response
              return Ok(response);
          }

          // Run tools and continue
          let tool_results = execute_tools(&response);
          params = params
              .add_message(response)
              .add_message(MessageParam::user(tool_results));
      }
  }
  ```
</CodeGroup>

### Ensuring complete responses

If the request enables Resumable Messages, which are in beta, `content` leaves out the incomplete block, so these samples can lose text. Follow [Resume a turn](https://platform.claude.com/docs/en/build-with-claude/resumption#resume-a-turn) in Resumable Messages instead.

<CodeGroup exclude="shell">
  ```python Python
  def get_complete_response(client, prompt, max_attempts=3):
      messages = [{"role": "user", "content": prompt}]
      full_response = ""

      for _ in range(max_attempts):
          response = client.messages.create(
              model="claude-opus-5-6", messages=messages, max_tokens=4096
          )

          full_response += next(
              (block.text for block in response.content if block.type == "text"), ""
          )

          if response.stop_reason != "max_tokens":
              break

          # Continue from where it left off
          messages = [
              {"role": "user", "content": prompt},
              {"role": "assistant", "content": full_response},
              {"role": "user", "content": "Please continue from where you left off."},
          ]

      return full_response
  ```

  ```typescript TypeScript
  async function getCompleteResponse(
    client: Anthropic,
    prompt: string,
    maxAttempts = 3
  ): Promise<string> {
    let messages: Anthropic.MessageParam[] = [{ role: "user", content: prompt }];
    let fullResponse = "";

    for (let i = 0; i < maxAttempts; i++) {
      const response = await client.messages.create({
        model: "claude-opus-5-6",
        max_tokens: 4096,
        messages
      });

      const textBlock = response.content.find((block) => block.type === "text");
      fullResponse += textBlock?.text ?? "";

      if (response.stop_reason !== "max_tokens") {
        break;
      }

      // Continue from where it left off
      messages = [
        { role: "user", content: prompt },
        { role: "assistant", content: fullResponse },
        { role: "user", content: "Please continue from where you left off." }
      ];
    }

    return fullResponse;
  }
  ```

  ```csharp C#
  static async Task<string> GetCompleteResponse(AnthropicClient client, string prompt, int maxAttempts = 3)
  {
      List<MessageParam> messages = [new UserMessageParam { Content = prompt }];
      var fullResponse = "";

      for (var i = 0; i < maxAttempts; i++)
      {
          var response = await client.Messages.Create(new MessageCreateParams
          {
              Model = Model.ClaudeOpus5_6,
              MaxTokens = 4096,
              Messages = messages
          });

          foreach (var block in response.Content)
          {
              if (block.TryPickText(out var textBlock))
              {
                  fullResponse += textBlock.Text;
                  break;
              }
          }

          if (response.StopReason != "max_tokens")
          {
              break;
          }

          // Continue from where it left off
          messages =
          [
              new UserMessageParam { Content = prompt },
              new AssistantMessageParam { Content = fullResponse },
              new UserMessageParam { Content = "Please continue from where you left off." }
          ];
      }

      return fullResponse;
  }
  ```

  ```go Go
  func getCompleteResponse(client anthropic.Client, prompt string, maxAttempts int) (string, error) {
  	messages := []anthropic.MessageParam{anthropic.NewUserMessage(anthropic.NewTextBlock(prompt))}
  	fullResponse := ""

  	for range maxAttempts {
  		response, err := client.Messages.New(context.TODO(), anthropic.MessageNewParams{
  			Model:     anthropic.ModelClaudeOpus5_6,
  			MaxTokens: 4096,
  			Messages:  messages,
  		})
  		if err != nil {
  			return "", err
  		}

  		for _, block := range response.Content {
  			if textBlock, ok := block.AsAny().(anthropic.TextBlock); ok {
  				fullResponse += textBlock.Text
  				break
  			}
  		}

  		if response.StopReason != "max_tokens" {
  			break
  		}

  		// Continue from where it left off
  		messages = []anthropic.MessageParam{
  			anthropic.NewUserMessage(anthropic.NewTextBlock(prompt)),
  			anthropic.NewAssistantMessage(anthropic.NewTextBlock(fullResponse)),
  			anthropic.NewUserMessage(anthropic.NewTextBlock("Please continue from where you left off.")),
  		}
  	}

  	return fullResponse, nil
  }
  ```

  ```java Java
  static String getCompleteResponse(AnthropicClient client, String prompt, int maxAttempts) {
      List<MessageParam> messages = List.of(MessageParam.ofUser(prompt));
      StringBuilder fullResponse = new StringBuilder();

      for (int i = 0; i < maxAttempts; i++) {
          Message response = client.messages().create(
              MessageCreateParams.builder()
                  .model(Model.CLAUDE_OPUS_5_6)
                  .maxTokens(4096L)
                  .messages(messages)
                  .build()
          );

          response.content().stream()
              .filter(ContentBlock::isText)
              .findFirst()
              .ifPresent(block -> fullResponse.append(block.asText().text()));

          if (!response.stopReason().map(StopReason.MAX_TOKENS::equals).orElse(false)) {
              break;
          }

          // Continue from where it left off
          messages = List.of(
              MessageParam.ofUser(prompt),
              MessageParam.ofAssistant(fullResponse.toString()),
              MessageParam.ofUser("Please continue from where you left off.")
          );
      }

      return fullResponse.toString();
  }
  ```

  ```php PHP
  function get_complete_response(Client $client, string $prompt, int $maxAttempts = 3): string
  {
      $messages = [['role' => 'user', 'content' => $prompt]];
      $fullResponse = '';

      for ($i = 0; $i < $maxAttempts; $i++) {
          $response = $client->messages->create(
              maxTokens: 4096,
              messages: $messages,
              model: 'claude-opus-5-6',
          );

          $fullResponse .= array_find($response->content, static fn ($block): bool => $block->type === 'text')?->text ?? '';

          if ($response->stopReason !== 'max_tokens') {
              break;
          }

          // Continue from where it left off
          $messages = [
              ['role' => 'user', 'content' => $prompt],
              ['role' => 'assistant', 'content' => $fullResponse],
              ['role' => 'user', 'content' => 'Please continue from where you left off.'],
          ];
      }

      return $fullResponse;
  }
  ```

  ```ruby Ruby
  def get_complete_response(client, prompt, max_attempts: 3)
    messages = [{ role: "user", content: prompt }]
    full_response = +""

    max_attempts.times do
      response = client.messages.create(
        model: "claude-opus-5-6",
        max_tokens: 4096,
        messages: messages
      )

      full_response << response.content.find { it.type == :text }&.text.to_s

      break unless response.stop_reason == :max_tokens

      # Continue from where it left off
      messages = [
        { role: "user", content: prompt },
        { role: "assistant", content: full_response },
        { role: "user", content: "Please continue from where you left off." }
      ]
    end

    full_response
  end
  ```

  ```rust Rust
  async fn get_complete_response(
      client: &Client,
      prompt: &str,
      max_attempts: usize,
  ) -> anthropic::Result<String> {
      let mut messages = vec![MessageParam::user(prompt)];
      let mut full_response = String::new();

      for _ in 0..max_attempts {
          let params = MessageCreateParams::builder()
              .model(Model::ClaudeOpus5_6)
              .max_tokens(4096)
              .messages(messages)
              .build();
          let response = client.messages().create(params).await?;
          full_response += &response.text();

          if response.stop_reason != Some(StopReason::MaxTokens) {
              break;
          }

          // Continue from where it left off
          messages = vec![
              MessageParam::user(prompt),
              MessageParam::assistant(&full_response),
              MessageParam::user("Please continue from where you left off."),
          ];
      }

      Ok(full_response)
  }
  ```
</CodeGroup>

### Getting maximum tokens without knowing input size

With the `model_context_window_exceeded` stop reason, you can request the maximum possible tokens without calculating input size:

<CodeGroup exclude="shell">
  ```python Python
  def get_max_possible_tokens(client, prompt):
      """
      Get as many tokens as possible within the model's context window
      without needing to calculate input token count
      """
      response = client.beta.messages.create(
          model="claude-opus-5-6",
          messages=[{"role": "user", "content": prompt}],
          max_tokens=20000,  # Python SDK requires streaming for max_tokens above ~21k
      )

      match response.stop_reason:
          case "model_context_window_exceeded":
              # Got the maximum possible tokens given input size
              print(
                  f"Generated {response.usage.output_tokens} tokens (context limit reached)"
              )
          case "max_tokens":
              # Got exactly the requested tokens
              print(
                  f"Generated {response.usage.output_tokens} tokens (max_tokens reached)"
              )
          case _:
              # Natural completion
              print(
                  f"Generated {response.usage.output_tokens} tokens (natural completion)"
              )

      return next((block.text for block in response.content if block.type == "text"), "")
  ```

  ```typescript TypeScript
  async function getMaxPossibleTokens(client: Anthropic, prompt: string): Promise<string> {
    const response = await client.beta.messages.create({
      model: "claude-opus-5-6",
      max_tokens: 20000,
      messages: [{ role: "user", content: prompt }]
    });

    const tokens = response.usage.output_tokens;
    switch (response.stop_reason) {
      case "model_context_window_exceeded":
        // Got the maximum possible tokens given input size
        console.log(`Generated ${tokens} tokens (context limit reached)`);
        break;
      case "max_tokens":
        // Got exactly the requested tokens
        console.log(`Generated ${tokens} tokens (max_tokens reached)`);
        break;
      default:
        // Natural completion
        console.log(`Generated ${tokens} tokens (natural completion)`);
    }

    const textBlock = response.content.find((block) => block.type === "text");
    return textBlock?.text ?? "";
  }
  ```

  ```csharp C#
  using Anthropic.Models.Beta.Messages;
  using Model = Anthropic.Models.Messages.Model;

  static async Task<string> GetMaxPossibleTokens(AnthropicClient client, string prompt)
  {
      var response = await client.Beta.Messages.Create(new MessageCreateParams
      {
          Model = Model.ClaudeOpus5_6,
          MaxTokens = 20000,
          Messages = [new BetaUserMessageParam { Content = prompt }]
      });

      var tokens = response.Usage.OutputTokens;
      var reason = response.StopReason?.Value();
      if (reason == BetaStopReason.ModelContextWindowExceeded)
      {
          // Got the maximum possible tokens given input size
          Console.WriteLine($"Generated {tokens} tokens (context limit reached)");
      }
      else if (reason == BetaStopReason.MaxTokens)
      {
          // Got exactly the requested tokens
          Console.WriteLine($"Generated {tokens} tokens (max_tokens reached)");
      }
      else
      {
          // Natural completion
          Console.WriteLine($"Generated {tokens} tokens (natural completion)");
      }

      return response.Content.Select(b => b.Value).OfType<BetaTextBlock>().FirstOrDefault()?.Text ?? "";
  }
  ```

  ```go Go
  func getMaxPossibleTokens(client anthropic.Client, prompt string) (string, error) {
  	response, err := client.Beta.Messages.New(context.TODO(), anthropic.BetaMessageNewParams{
  		Model:     anthropic.ModelClaudeOpus5_6,
  		MaxTokens: 20000,
  		Messages: []anthropic.BetaMessageParam{
  			anthropic.NewBetaUserMessage(anthropic.NewBetaTextBlock(prompt)),
  		},
  	})
  	if err != nil {
  		return "", err
  	}

  	tokens := response.Usage.OutputTokens
  	switch response.StopReason {
  	case anthropic.BetaStopReasonModelContextWindowExceeded:
  		// Got the maximum possible tokens given input size
  		fmt.Printf("Generated %d tokens (context limit reached)\n", tokens)
  	case anthropic.BetaStopReasonMaxTokens:
  		// Got exactly the requested tokens
  		fmt.Printf("Generated %d tokens (max_tokens reached)\n", tokens)
  	default:
  		// Natural completion
  		fmt.Printf("Generated %d tokens (natural completion)\n", tokens)
  	}

  	for _, block := range response.Content {
  		if textBlock, ok := block.AsAny().(anthropic.BetaTextBlock); ok {
  			return textBlock.Text, nil
  		}
  	}
  	return "", nil
  }
  ```

  ```java Java
  import com.anthropic.models.beta.messages.BetaContentBlock;
  import com.anthropic.models.beta.messages.BetaMessage;
  import com.anthropic.models.beta.messages.BetaStopReason;
  import com.anthropic.models.beta.messages.MessageCreateParams;

  static String getMaxPossibleTokens(AnthropicClient client, String prompt) {
      BetaMessage response = client.beta().messages().create(
          MessageCreateParams.builder()
              .model(Model.CLAUDE_OPUS_5_6)
              .maxTokens(20000L)
              .addUserMessage(prompt)
              .build()
      );

      long tokens = response.usage().outputTokens();
      BetaStopReason reason = response.stopReason().orElse(BetaStopReason.END_TURN);
      if (reason.equals(BetaStopReason.MODEL_CONTEXT_WINDOW_EXCEEDED)) {
          // Got the maximum possible tokens given input size
          IO.println("Generated " + tokens + " tokens (context limit reached)");
      } else if (reason.equals(BetaStopReason.MAX_TOKENS)) {
          // Got exactly the requested tokens
          IO.println("Generated " + tokens + " tokens (max_tokens reached)");
      } else {
          // Natural completion
          IO.println("Generated " + tokens + " tokens (natural completion)");
      }

      return response.content().stream()
          .filter(BetaContentBlock::isText)
          .findFirst()
          .map(block -> block.asText().text())
          .orElse("");
  }
  ```

  ```php PHP
  function get_max_possible_tokens(Client $client, string $prompt): string
  {
      $response = $client->beta->messages->create(
          maxTokens: 20000,
          messages: [['role' => 'user', 'content' => $prompt]],
          model: 'claude-opus-5-6',
      );

      $tokens = $response->usage->outputTokens;
      echo match ($response->stopReason) {
          // Got the maximum possible tokens given input size
          'model_context_window_exceeded' => "Generated {$tokens} tokens (context limit reached)",
          // Got exactly the requested tokens
          'max_tokens' => "Generated {$tokens} tokens (max_tokens reached)",
          // Natural completion
          default => "Generated {$tokens} tokens (natural completion)",
      }, PHP_EOL;

      return array_find($response->content, static fn ($block): bool => $block->type === 'text')?->text ?? '';
  }
  ```

  ```ruby Ruby
  def get_max_possible_tokens(client, prompt)
    response = client.beta.messages.create(
      model: "claude-opus-5-6",
      max_tokens: 20000,
      messages: [{ role: "user", content: prompt }]
    )

    tokens = response.usage.output_tokens
    case response.stop_reason
    when :model_context_window_exceeded
      # Got the maximum possible tokens given input size
      puts "Generated #{tokens} tokens (context limit reached)"
    when :max_tokens
      # Got exactly the requested tokens
      puts "Generated #{tokens} tokens (max_tokens reached)"
    else
      # Natural completion
      puts "Generated #{tokens} tokens (natural completion)"
    end

    response.content.find { it.type == :text }.text
  end
  ```

  ```rust Rust
  use anthropic::{
      Client,
      types::{
          beta::messages::{BetaMessageParam, BetaStopReason, MessageCreateParams},
          messages::Model,
      },
  };

  /// Get as many tokens as possible within the model's context window
  /// without needing to calculate input token count
  async fn get_max_possible_tokens(client: &Client, prompt: &str) -> anthropic::Result<String> {
      let question = BetaMessageParam::user(prompt);
      let params = MessageCreateParams::builder()
          .model(Model::ClaudeOpus5_6)
          .max_tokens(20_000)
          .messages([question])
          .build();
      let response = client.beta().messages().create(params).await?;

      let outcome = match response.stop_reason {
          // Got the maximum possible tokens given input size
          Some(BetaStopReason::ModelContextWindowExceeded) => "context limit reached",
          // Got exactly the requested tokens
          Some(BetaStopReason::MaxTokens) => "max_tokens reached",
          _ => "natural completion",
      };
      let tokens = response.usage.output_tokens;
      println!("Generated {tokens} tokens ({outcome})");

      Ok(response.text())
  }
  ```
</CodeGroup>

## Next steps

<CardGroup cols={2}>
  <Card title="Refusals and fallback" icon="arrows-clockwise" href="https://platform.claude.com/docs/en/build-with-claude/refusals-and-fallback">
    Retry refused requests on a fallback model, server-side or in your client.
  </Card>

  <Card title="Tool runner (SDK)" icon="wrench" href="https://platform.claude.com/docs/en/agents-and-tools/tool-use/tool-runner">
    Let the SDK manage the `tool_use` loop, result formatting, and retries for you.
  </Card>

  <Card title="Streaming messages" icon="lightning" href="https://platform.claude.com/docs/en/build-with-claude/streaming">
    Read `stop_reason` from the `message_delta` event when streaming.
  </Card>

  <Card title="Errors" icon="info" href="https://platform.claude.com/docs/en/api/errors">
    Handle 4xx and 5xx HTTP errors, which are distinct from stop reasons.
  </Card>
</CardGroup>