---
title: Text watermark
url: https://platform.claude.com/docs/en/build-with-claude/text-watermark
description: What Anthropic's text watermark leaves unchanged, where to find the models and platforms it covers, and which sampling parameters to omit if you rely on it.
---

Text generated by supported Claude models carries Anthropic’s text watermark. [How Claude marks AI-generated content](https://support.claude.com/en/articles/16266773-how-claude-marks-ai-generated-content) lists the models and platforms it covers, and [How Claude’s text watermark works](https://www.anthropic.com/news/claude-text-watermark) gives the background.

The watermark doesn’t change the meaning, quality, or readability of the output. It adds no tokens or hidden characters and carries no information about you or your organization. You don’t need to change your requests or response handling for it. If you rely on the watermark and set `temperature`, `top_p`, or `top_k`, see [Sampling settings](https://platform.claude.com/docs/en/build-with-claude/text-watermark#sampling-settings).

## Sampling settings

**This section applies to:** Claude Opus 4.6, Claude Sonnet 4.6, Claude Opus 4.5, Claude Sonnet 4.5, Claude Haiku 4.5, Claude Opus 3 ([model access on request](https://www.anthropic.com/research/deprecation-updates-opus-3))

If you need your output to carry the watermark, omit `temperature`, `top_p`, and `top_k` from your requests. If a request sets any of them to a non-default value, the output might not carry the watermark.

Your framework or client library might set these parameters for you. If you need the watermark, check its settings and the request body it sends, and remove any of the three that it sets.