---
title: Using the Messages API
url: https://platform.claude.com/docs/en/build-with-claude/working-with-messages
description: "Request patterns for the Messages API: a basic request, multi-turn conversations, mid-conversation system messages, prefill and its alternatives, and images."
featureMetadata:
  status: stable
  zdr:
    eligibility: eligible
    note: Restrictions apply to [Covered Models](https://platform.claude.com/docs/en/manage-claude/api-and-data-retention#model-specific-data-retention-requirements). Standard API calls for generating Claude responses.
  supportedModels:
    - claude-fable-5-2
    - claude-mythos-5-2
    - claude-fable-5-1
    - claude-mythos-5-1
    - claude-fable-5
    - claude-mythos-5
    - claude-mythos-preview
    - claude-opus-5-6
    - claude-opus-5-5
    - claude-opus-5
    - claude-sonnet-5-6
    - claude-sonnet-5-5
    - claude-sonnet-5
    - claude-haiku-5-5
    - claude-haiku-4-5-20251001
    - claude-opus-4-8
    - claude-opus-4-7
    - claude-opus-4-6
    - claude-sonnet-4-6
    - claude-opus-4-5-20251101
  supportedPlatforms:
    Claude API: stable
    Amazon Bedrock: stable
    Amazon Bedrock (bedrock-runtime): stable
    Claude Platform on AWS: stable
    Claude Models on Google Cloud (Anthropic managed): stable
    Claude Models on Google Cloud (Google managed): stable
    Microsoft Foundry: stable
---

This page covers a [basic request](https://platform.claude.com/docs/en/build-with-claude/working-with-messages#basic-request-and-response), [multi-turn conversations](https://platform.claude.com/docs/en/build-with-claude/working-with-messages#multiple-conversational-turns), [mid-conversation system messages](https://platform.claude.com/docs/en/build-with-claude/working-with-messages#system-role-in-messages), [prefilling a response](https://platform.claude.com/docs/en/build-with-claude/working-with-messages#putting-words-in-claudes-mouth), [alternatives to a prefill](https://platform.claude.com/docs/en/build-with-claude/working-with-messages#alternatives-to-a-prefill), and [images in requests](https://platform.claude.com/docs/en/build-with-claude/working-with-messages#vision).

Anthropic offers two ways to build with Claude, each suited to different use cases:

|  | Messages API | Claude Managed Agents |
| ----- | ----- | ----- |
| **What it is** | Direct model prompting access | Pre-built, configurable agent harness that runs in managed infrastructure |
| **Best for** | Custom agent loops and fine-grained control | Long-running tasks and asynchronous work |

For complete API specifications, see the [Messages API reference](https://platform.claude.com/docs/en/api/messages/create). For the managed agent harness instead, see the [Claude Managed Agents overview](https://platform.claude.com/docs/en/managed-agents/overview).

## Basic request and response

<CodeGroup>
  ```bash cURL
  curl https://api.anthropic.com/v1/messages \
    -H "x-api-key: $ANTHROPIC_API_KEY" \
    -H "anthropic-version: 2026-10-21" \
    -H "content-type: application/json" \
    -d '{
      "model": "claude-opus-5-6",
      "max_tokens": 1024,
      "messages": [
        {"role": "user", "content": "Hello, Claude"}
      ]
    }'
  ```

  ```bash CLI
  ant messages create \
    --model claude-opus-5-6 \
    --max-tokens 1024 \
    --message '{role: user, content: "Hello, Claude"}'
  ```

  ```python Python
  message = anthropic.Anthropic().messages.create(
      model="claude-opus-5-6",
      max_tokens=1024,
      messages=[{"role": "user", "content": "Hello, Claude"}],
  )
  print(message)
  ```

  ```typescript TypeScript
  const anthropic = new Anthropic();

  const message = await anthropic.messages.create({
    model: "claude-opus-5-6",
    max_tokens: 1024,
    messages: [{ role: "user", content: "Hello, Claude" }]
  });
  console.log(message);
  ```

  ```csharp C#
  AnthropicClient client = new();

  var parameters = new MessageCreateParams
  {
      Model = Model.ClaudeOpus5_6,
      MaxTokens = 1024,
      Messages = [new UserMessageParam { Content = "Hello, Claude" }]
  };
  var message = await client.Messages.Create(parameters);
  Console.WriteLine(message);
  ```

  ```go Go
  client := anthropic.NewClient()

  response, err := client.Messages.New(context.TODO(), anthropic.MessageNewParams{
  	Model:     anthropic.ModelClaudeOpus5_6,
  	MaxTokens: 1024,
  	Messages: []anthropic.MessageParam{
  		anthropic.NewUserMessage(anthropic.NewTextBlock("Hello, Claude")),
  	},
  })
  if err != nil {
  	log.Fatal(err)
  }
  fmt.Println(response.RawJSON())
  ```

  ```java Java
  AnthropicClient client = AnthropicOkHttpClient.fromEnv();

  MessageCreateParams params = MessageCreateParams.builder()
      .model(Model.CLAUDE_OPUS_5_6)
      .maxTokens(1024L)
      .addUserMessage("Hello, Claude")
      .build();

  Message response = client.messages().create(params);
  System.out.println(response);
  ```

  ```php PHP
  $client = new Client();

  $message = $client->messages->create(
      maxTokens: 1024,
      messages: [['role' => 'user', 'content' => 'Hello, Claude']],
      model: Model::CLAUDE_OPUS_5_6,
  );
  echo json_encode($message, JSON_PRETTY_PRINT), PHP_EOL;
  ```

  ```ruby Ruby
  client = Anthropic::Client.new

  message = client.messages.create(
    model: Anthropic::Model::CLAUDE_OPUS_5_6,
    max_tokens: 1024,
    messages: [
      { role: "user", content: "Hello, Claude" }
    ]
  )
  puts message
  ```

  ```rust Rust
  let client = anthropic::Client::from_env()?;

  let params = MessageCreateParams::new(
      Model::ClaudeOpus5_6,
      [MessageParam::user("Hello, Claude")],
      1024, // max_tokens
  );
  let message = client.messages().create(params).await?;
  println!("{message:#?}");
  ```
</CodeGroup>

```json Output
{
  "id": "msg_01XFDUDYJgAACzvnptvVoYEL",
  "type": "message",
  "role": "assistant",
  "content": [
    {
      "type": "text",
      "text": "Hello!"
    }
  ],
  "model": "claude-opus-5-6",
  "stop_reason": "end_turn",
  "stop_sequence": null,
  "usage": {
    "input_tokens": 12,
    "output_tokens": 6
  }
}
```

Refusal responses (`stop_reason: "refusal"`) also include a `stop_details` object identifying the policy category that triggered the refusal, on every model. See [Refusal responses](https://platform.claude.com/docs/en/build-with-claude/refusals-and-fallback/reference/responses) for the field reference and [Refusals and fallback](https://platform.claude.com/docs/en/build-with-claude/refusals-and-fallback#what-to-do) for example handling code.

Omit `temperature`, `top_p`, and `top_k`, and use prompting to guide Claude instead. Starting with [API version `2026-10-21`](https://platform.claude.com/docs/en/api/migration-2026-10-21#sampling-parameters), sending any of them returns a 400 error on every model. On earlier versions, Claude 4.7 and later models and Claude Mythos Preview [can return a 400 error](https://platform.claude.com/docs/en/build-with-claude/thinking/reference/configuration#sampling-parameters).

## Multiple conversational turns

By default, the Messages API is stateless, so you send the full conversation history with each request. To continue a conversation, add the response’s `content` to `messages` as an `assistant` message. Keep it unchanged. It can hold `thinking` and `tool_use` blocks, and during tool use, those blocks must go back as they came. Then, add the next `user` message.

Earlier `assistant` messages don’t have to come from Claude. You can write them yourself, as the following example does. In a request, `content` can be a string or an array of blocks. A response has an array of blocks. The last message is a special case. See [Prefilling Claude’s response](https://platform.claude.com/docs/en/build-with-claude/working-with-messages#putting-words-in-claudes-mouth).

<CodeGroup>
  ```bash cURL
  curl https://api.anthropic.com/v1/messages \
    -H "x-api-key: $ANTHROPIC_API_KEY" \
    -H "anthropic-version: 2026-10-21" \
    -H "content-type: application/json" \
    -d '{
      "model": "claude-opus-5-6",
      "max_tokens": 1024,
      "messages": [
        {"role": "user", "content": "Hello, Claude"},
        {"role": "assistant", "content": "Hello!"},
        {"role": "user", "content": "Can you describe LLMs to me?"}
      ]
    }'
  ```

  ```bash CLI
  ant messages create \
    --model claude-opus-5-6 \
    --max-tokens 1024 \
    --message '{role: user, content: "Hello, Claude"}' \
    --message '{role: assistant, content: "Hello!"}' \
    --message '{role: user, content: "Can you describe LLMs to me?"}'
  ```

  ```python Python
  message = anthropic.Anthropic().messages.create(
      model="claude-opus-5-6",
      max_tokens=1024,
      messages=[
          {"role": "user", "content": "Hello, Claude"},
          {"role": "assistant", "content": "Hello!"},
          {"role": "user", "content": "Can you describe LLMs to me?"},
      ],
  )
  print(message)
  ```

  ```typescript TypeScript
  const anthropic = new Anthropic();

  const message = await anthropic.messages.create({
    model: "claude-opus-5-6",
    max_tokens: 1024,
    messages: [
      { role: "user", content: "Hello, Claude" },
      { role: "assistant", content: "Hello!" },
      { role: "user", content: "Can you describe LLMs to me?" }
    ]
  });
  console.log(message);
  ```

  ```csharp C#
  AnthropicClient client = new();

  var parameters = new MessageCreateParams
  {
      Model = Model.ClaudeOpus5_6,
      MaxTokens = 1024,
      Messages =
      [
          new UserMessageParam { Content = "Hello, Claude" },
          new AssistantMessageParam { Content = "Hello!" },
          new UserMessageParam { Content = "Can you describe LLMs to me?" }
      ]
  };

  var message = await client.Messages.Create(parameters);
  Console.WriteLine(message);
  ```

  ```go Go
  client := anthropic.NewClient()

  response, err := client.Messages.New(context.TODO(), anthropic.MessageNewParams{
  	Model:     anthropic.ModelClaudeOpus5_6,
  	MaxTokens: 1024,
  	Messages: []anthropic.MessageParam{
  		anthropic.NewUserMessage(anthropic.NewTextBlock("Hello, Claude")),
  		anthropic.NewAssistantMessage(anthropic.NewTextBlock("Hello!")),
  		anthropic.NewUserMessage(anthropic.NewTextBlock("Can you describe LLMs to me?")),
  	},
  })
  if err != nil {
  	log.Fatal(err)
  }
  fmt.Println(response.RawJSON())
  ```

  ```java Java
  AnthropicClient client = AnthropicOkHttpClient.fromEnv();

  MessageCreateParams params = MessageCreateParams.builder()
      .model(Model.CLAUDE_OPUS_5_6)
      .maxTokens(1024L)
      .addUserMessage("Hello, Claude")
      .addAssistantMessage("Hello!")
      .addUserMessage("Can you describe LLMs to me?")
      .build();

  Message response = client.messages().create(params);
  System.out.println(response);
  ```

  ```php PHP
  $client = new Client();

  $message = $client->messages->create(
      maxTokens: 1024,
      messages: [
          ['role' => 'user', 'content' => 'Hello, Claude'],
          ['role' => 'assistant', 'content' => 'Hello!'],
          ['role' => 'user', 'content' => 'Can you describe LLMs to me?'],
      ],
      model: Model::CLAUDE_OPUS_5_6,
  );

  echo json_encode($message, JSON_PRETTY_PRINT), PHP_EOL;
  ```

  ```ruby Ruby
  client = Anthropic::Client.new

  message = client.messages.create(
    model: Anthropic::Model::CLAUDE_OPUS_5_6,
    max_tokens: 1024,
    messages: [
      { role: "user", content: "Hello, Claude" },
      { role: "assistant", content: "Hello!" },
      { role: "user", content: "Can you describe LLMs to me?" }
    ]
  )
  puts message
  ```

  ```rust Rust
  let client = anthropic::Client::from_env()?;

  let messages = [
      MessageParam::user("Hello, Claude"),
      MessageParam::assistant("Hello!"),
      MessageParam::user("Can you describe LLMs to me?"),
  ];
  let params = MessageCreateParams::new(Model::ClaudeOpus5_6, messages, 1024);
  let message = client.messages().create(params).await?;
  println!("{message:#?}");
  ```
</CodeGroup>

```json Output
{
  "id": "msg_018gCsTGsXkYJVqYPxTgDHBU",
  "type": "message",
  "role": "assistant",
  "content": [
    {
      "type": "text",
      "text": "Sure, I'd be happy to provide..."
    }
  ],
  "model": "claude-opus-5-6",
  "stop_reason": "end_turn",
  "stop_sequence": null,
  "usage": {
    "input_tokens": 30,
    "output_tokens": 309
  }
}
```

With [message threads](https://platform.claude.com/docs/en/build-with-claude/message-threads), in beta, the API can keep the conversation so that each later request sends only the new messages. A thread is best-effort and short-lived, so your application still keeps the whole conversation. Plan for a thread to expire 5 minutes after the last response that the API stored. The API deletes every thread no more than 1 hour after its last use (see [How long a thread lasts](https://platform.claude.com/docs/en/build-with-claude/message-threads#lifetime)).

### System role in messages

Where a system instruction goes depends on when it should start to apply:

* **From the first turn:** Use the top-level `system` (ruby: `system_`; csharp, go: `System`) field.
* **Partway through a conversation:** On [supported models](https://platform.claude.com/docs/en/build-with-claude/mid-conversation-system-messages#feature-availability), add a message with `"role": "system"` right after a user turn (see the [placement rules](https://platform.claude.com/docs/en/build-with-claude/mid-conversation-system-messages#limitations)). Leave it there in later requests.

A [mid-conversation system message](https://platform.claude.com/docs/en/build-with-claude/mid-conversation-system-messages) has the same authority as the top-level field. Adding one doesn’t invalidate the [prompt cache](https://platform.claude.com/docs/en/build-with-claude/prompt-caching) for what comes before it.

## Prefilling Claude’s response

A prefill is text that you write in an `assistant` message and put last in `messages`. An `assistant` message anywhere else in `messages` isn’t a prefill. Claude continues the prefilled text, and the response holds only the continuation.

Use a prefill to set how a response starts, for example, to start it in a fixed format or to skip a preamble.

Whether the API accepts a prefill depends on the model, not on the API version:

* **Claude 4.5 and earlier models:** The API accepts a prefill unless the model is retired on the platform that you use. All requests to a retired model fail. To check a model’s status, see [Model deprecations](https://platform.claude.com/docs/en/about-claude/model-deprecations).
* **All other models:** The API returns a 400 error (see the [Prefill not supported](https://platform.claude.com/docs/en/api/errors#prefill-not-supported) section of the Claude API errors page). Use one of the [alternatives to a prefill](https://platform.claude.com/docs/en/build-with-claude/working-with-messages#alternatives-to-a-prefill) instead.

Claude Opus 4.5 is deprecated on [Anthropic-operated platforms](https://platform.claude.com/docs/en/about-claude/model-deprecations#overview). Claude Sonnet 4.5 is retired on the same platforms. For retirement dates and recommended replacements, see [Deprecation history](https://platform.claude.com/docs/en/about-claude/model-deprecations#deprecation-history) on the Model deprecations page. [Partner-operated platforms](https://platform.claude.com/docs/en/about-claude/model-deprecations#overview) set their own retirement schedules.

The recommended replacements for Claude Opus 4.5 and Claude Sonnet 4.5 don’t accept a prefill.

The following example runs on Claude Opus 4.5 and sets the format of a multiple-choice answer. The prefill, `The answer is (`, ends right before the answer’s letter so that Claude writes the letter first. Because the answer is one letter, the example also sets `max_tokens` to `1`. For a longer answer, set a higher `max_tokens`.

<CodeGroup>
  ```bash cURL
  curl https://api.anthropic.com/v1/messages \
    -H "x-api-key: $ANTHROPIC_API_KEY" \
    -H "anthropic-version: 2026-10-21" \
    -H "content-type: application/json" \
    -d '{
      "model": "claude-opus-4-5-20251101",
      "max_tokens": 1,
      "messages": [
        {"role": "user", "content": "What is Latin for ant? (A) Apoidea, (B) Rhopalocera, (C) Formicidae"},
        {"role": "assistant", "content": "The answer is ("}
      ]
    }'
  ```

  ```bash CLI
  ant messages create \
    --model claude-opus-4-5-20251101 \
    --max-tokens 1 \
    --message '{role: user, content: "What is Latin for ant? (A) Apoidea, (B) Rhopalocera, (C) Formicidae"}' \
    --message '{role: assistant, content: "The answer is ("}'
  ```

  ```python Python
  message = anthropic.Anthropic().messages.create(
      model="claude-opus-4-5-20251101",
      max_tokens=1,
      messages=[
          {
              "role": "user",
              "content": "What is Latin for ant? (A) Apoidea, (B) Rhopalocera, (C) Formicidae",
          },
          {"role": "assistant", "content": "The answer is ("},
      ],
  )
  print(message)
  ```

  ```typescript TypeScript
  const anthropic = new Anthropic();

  const message = await anthropic.messages.create({
    model: "claude-opus-4-5-20251101",
    max_tokens: 1,
    messages: [
      {
        role: "user",
        content: "What is Latin for ant? (A) Apoidea, (B) Rhopalocera, (C) Formicidae"
      },
      { role: "assistant", content: "The answer is (" }
    ]
  });
  console.log(message);
  ```

  ```csharp C#
  AnthropicClient client = new();

  var parameters = new MessageCreateParams
  {
      Model = Model.ClaudeOpus4_5_20251101,
      MaxTokens = 1,
      Messages = [
          new UserMessageParam { Content = "What is Latin for ant? (A) Apoidea, (B) Rhopalocera, (C) Formicidae" },
          new AssistantMessageParam { Content = "The answer is (" }
      ]
  };

  var message = await client.Messages.Create(parameters);
  Console.WriteLine(message);
  ```

  ```go Go
  client := anthropic.NewClient()

  message, err := client.Messages.New(context.TODO(), anthropic.MessageNewParams{
  	Model:     anthropic.ModelClaudeOpus4_5_20251101,
  	MaxTokens: 1,
  	Messages: []anthropic.MessageParam{
  		anthropic.NewUserMessage(anthropic.NewTextBlock("What is Latin for ant? (A) Apoidea, (B) Rhopalocera, (C) Formicidae")),
  		anthropic.NewAssistantMessage(anthropic.NewTextBlock("The answer is (")),
  	},
  })
  if err != nil {
  	log.Fatal(err)
  }
  fmt.Println(message.RawJSON())
  ```

  ```java Java
  AnthropicClient client = AnthropicOkHttpClient.fromEnv();

  MessageCreateParams params = MessageCreateParams.builder()
      .model(Model.CLAUDE_OPUS_4_5_20251101)
      .maxTokens(1L)
      .addUserMessage("What is Latin for ant? (A) Apoidea, (B) Rhopalocera, (C) Formicidae")
      .addAssistantMessage("The answer is (")
      .build();

  Message message = client.messages().create(params);
  IO.println(message);
  ```

  ```php PHP
  $client = new Client();

  $message = $client->messages->create(
      maxTokens: 1,
      messages: [
          ['role' => 'user', 'content' => 'What is Latin for ant? (A) Apoidea, (B) Rhopalocera, (C) Formicidae'],
          ['role' => 'assistant', 'content' => 'The answer is ('],
      ],
      model: Model::CLAUDE_OPUS_4_5_20251101,
  );
  echo json_encode($message, JSON_PRETTY_PRINT), PHP_EOL;
  ```

  ```ruby Ruby
  client = Anthropic::Client.new

  message = client.messages.create(
    model: Anthropic::Model::CLAUDE_OPUS_4_5_20251101,
    max_tokens: 1,
    messages: [
      {
        role: "user",
        content: "What is Latin for ant? (A) Apoidea, (B) Rhopalocera, (C) Formicidae"
      },
      { role: "assistant", content: "The answer is (" }
    ]
  )
  puts message
  ```

  ```rust Rust
  let client = anthropic::Client::from_env()?;

  let messages = [
      MessageParam::user("What is Latin for ant? (A) Apoidea, (B) Rhopalocera, (C) Formicidae"),
      MessageParam::assistant("The answer is ("),
  ];
  let params = MessageCreateParams::new(Model::ClaudeOpus4_5_20251101, messages, 1);
  let message = client.messages().create(params).await?;
  println!("{message:#?}");
  ```
</CodeGroup>

```json Output
{
  "id": "msg_01Q8Faay6S7QPTvEUUQARt7h",
  "type": "message",
  "role": "assistant",
  "content": [
    {
      "type": "text",
      "text": "C"
    }
  ],
  "model": "claude-opus-4-5-20251101",
  "stop_reason": "max_tokens",
  "stop_sequence": null,
  "usage": {
    "input_tokens": 42,
    "output_tokens": 1
  }
}
```

Note two fields in this response:

* **`text`:** The value is `C`. It holds only the continuation, not the prefill.
* **`stop_reason`:** The value is `max_tokens` because the example ends the response after one token.

To get the full text, `The answer is (C`, join the prefill and the `text` value in your code.

On Claude 4.5 and earlier models, these limits apply to a prefill:

* **Whitespace:** If the prefill ends with whitespace, the API returns a 400 error.
* **Structured outputs:** If the request also sets `output_config.format`, the API returns a 400 error (see the [Feature compatibility](https://platform.claude.com/docs/en/build-with-claude/structured-outputs#feature-compatibility) section of the Structured outputs page).
* **[Extended thinking](https://platform.claude.com/docs/en/build-with-claude/extended-thinking):** If the request also sets `thinking.type` to `enabled`, the prefill causes no error. The API treats thinking as off, so the response has no `thinking` block.

The `message` in each 400 error says what caused it.

### Alternatives to a prefill

In place of a prefill, end `messages` with a `user` message. Then, choose an approach by what you want from the response:

* **JSON that follows a schema:** Use [structured outputs](https://platform.claude.com/docs/en/build-with-claude/structured-outputs), which make the response follow the schema. With an `enum` in the schema, they also limit a value to fixed options, apart from [capitalization on Claude 5.5 and earlier models](https://platform.claude.com/docs/en/build-with-claude/structured-outputs/earlier-models#enum-value-casing).
* **Another output format:** Describe the format in the system prompt, which is the request’s [`system` field](https://platform.claude.com/docs/en/api/messages/create#create.system).
* **No preamble:** Ask in the system prompt for a direct answer.
* **A continuation, fewer refusals, or a consistent role:** See the [Migrating away from prefilled responses](https://platform.claude.com/docs/en/build-with-claude/prompt-engineering/claude-prompting-best-practices#migrating-away-from-prefilled-responses) section of the Prompting best practices page.

Unlike a prefill, a system prompt instruction doesn’t guarantee how the response starts, so check the response’s text in your code.

The following example asks the prefill example’s multiple-choice question with no `assistant` message. To keep any explanation out of the reply, the system prompt tells Claude to work out the answer in its [thinking](https://platform.claude.com/docs/en/build-with-claude/thinking) and give only the letter. Thinking tokens count toward `max_tokens` (java, php: `maxTokens`; csharp, go: `MaxTokens`), so the example sets that limit to `1024`, not `1`.

<CodeGroup>
  ```bash cURL
  curl https://api.anthropic.com/v1/messages \
    -H "x-api-key: $ANTHROPIC_API_KEY" \
    -H "anthropic-version: 2026-10-21" \
    -H "content-type: application/json" \
    -d '{
      "model": "claude-opus-5-6",
      "max_tokens": 1024,
      "system": "Answer with only the letter of the correct option. Work it out in your thinking first. The reply is plain text with no Markdown and holds nothing but the answer.",
      "messages": [
        {"role": "user", "content": "What is Latin for ant? (A) Apoidea, (B) Rhopalocera, (C) Formicidae"}
      ]
    }'
  ```

  ```bash CLI
  ant messages create \
    --model claude-opus-5-6 \
    --max-tokens 1024 \
    --system "Answer with only the letter of the correct option. Work it out in your thinking first. The reply is plain text with no Markdown and holds nothing but the answer." \
    --message '{role: user, content: "What is Latin for ant? (A) Apoidea, (B) Rhopalocera, (C) Formicidae"}'
  ```

  ```python Python
  message = anthropic.Anthropic().messages.create(
      model="claude-opus-5-6",
      max_tokens=1024,
      system="Answer with only the letter of the correct option. Work it out in your thinking first. The reply is plain text with no Markdown and holds nothing but the answer.",
      messages=[
          {
              "role": "user",
              "content": "What is Latin for ant? (A) Apoidea, (B) Rhopalocera, (C) Formicidae",
          }
      ],
  )
  answer = next(
      (block.text.strip() for block in message.content if block.type == "text"), None
  )
  if answer not in ("A", "B", "C"):
      raise ValueError(f"Unexpected answer: {answer}")
  print(answer)
  ```

  ```typescript TypeScript
  const anthropic = new Anthropic();

  const message = await anthropic.messages.create({
    model: "claude-opus-5-6",
    max_tokens: 1024,
    system:
      "Answer with only the letter of the correct option. Work it out in your thinking first. The reply is plain text with no Markdown and holds nothing but the answer.",
    messages: [
      {
        role: "user",
        content: "What is Latin for ant? (A) Apoidea, (B) Rhopalocera, (C) Formicidae"
      }
    ]
  });
  const answer = message.content.find((block) => block.type === "text")?.text.trim();
  if (answer === undefined || !["A", "B", "C"].includes(answer)) {
    throw new Error(`Unexpected answer: ${answer}`);
  }
  console.log(answer);
  ```

  ```csharp C#
  AnthropicClient client = new();

  var parameters = new MessageCreateParams
  {
      Model = Model.ClaudeOpus5_6,
      MaxTokens = 1024,
      System = "Answer with only the letter of the correct option. Work it out in your thinking first. The reply is plain text with no Markdown and holds nothing but the answer.",
      Messages = [
          new UserMessageParam { Content = "What is Latin for ant? (A) Apoidea, (B) Rhopalocera, (C) Formicidae" }
      ]
  };

  var message = await client.Messages.Create(parameters);
  string? answer = null;
  foreach (var block in message.Content)
  {
      if (block.TryPickText(out var textBlock))
      {
          answer = textBlock.Text.Trim();
          break;
      }
  }
  if (answer is not ("A" or "B" or "C"))
  {
      throw new InvalidOperationException($"Unexpected answer: {answer}");
  }
  Console.WriteLine(answer);
  ```

  ```go Go
  client := anthropic.NewClient()

  message, err := client.Messages.New(context.TODO(), anthropic.MessageNewParams{
  	Model:     anthropic.ModelClaudeOpus5_6,
  	MaxTokens: 1024,
  	System: []anthropic.TextBlockParam{
  		{Text: "Answer with only the letter of the correct option. Work it out in your thinking first. The reply is plain text with no Markdown and holds nothing but the answer."},
  	},
  	Messages: []anthropic.MessageParam{
  		anthropic.NewUserMessage(anthropic.NewTextBlock("What is Latin for ant? (A) Apoidea, (B) Rhopalocera, (C) Formicidae")),
  	},
  })
  if err != nil {
  	log.Fatal(err)
  }
  var answer string
  for _, block := range message.Content {
  	if textBlock, ok := block.AsAny().(anthropic.TextBlock); ok {
  		answer = strings.TrimSpace(textBlock.Text)
  		break
  	}
  }
  if !slices.Contains([]string{"A", "B", "C"}, answer) {
  	log.Fatalf("unexpected answer: %q", answer)
  }
  fmt.Println(answer)
  ```

  ```java Java
  AnthropicClient client = AnthropicOkHttpClient.fromEnv();

  MessageCreateParams params = MessageCreateParams.builder()
      .model(Model.CLAUDE_OPUS_5_6)
      .maxTokens(1024L)
      .system("Answer with only the letter of the correct option. Work it out in your thinking first. The reply is plain text with no Markdown and holds nothing but the answer.")
      .addUserMessage("What is Latin for ant? (A) Apoidea, (B) Rhopalocera, (C) Formicidae")
      .build();

  Message message = client.messages().create(params);
  String answer = message.content().stream()
      .flatMap(block -> block.text().stream())
      .map(textBlock -> textBlock.text().strip())
      .findFirst()
      .orElse("");
  if (!List.of("A", "B", "C").contains(answer)) {
      throw new IllegalStateException("Unexpected answer: " + answer);
  }
  IO.println(answer);
  ```

  ```php PHP
  $client = new Client();

  $message = $client->messages->create(
      maxTokens: 1024,
      messages: [
          ['role' => 'user', 'content' => 'What is Latin for ant? (A) Apoidea, (B) Rhopalocera, (C) Formicidae'],
      ],
      model: Model::CLAUDE_OPUS_5_6,
      system: 'Answer with only the letter of the correct option. Work it out in your thinking first. The reply is plain text with no Markdown and holds nothing but the answer.',
  );
  $answer = null;
  foreach ($message->content as $block) {
      if ($block instanceof \Anthropic\Messages\TextBlock) {
          $answer = trim($block->text);
          break;
      }
  }
  if (!in_array($answer, ['A', 'B', 'C'], true)) {
      throw new \UnexpectedValueException("Unexpected answer: {$answer}");
  }
  echo $answer, PHP_EOL;
  ```

  ```ruby Ruby
  client = Anthropic::Client.new

  message = client.messages.create(
    model: Anthropic::Model::CLAUDE_OPUS_5_6,
    max_tokens: 1024,
    system_: "Answer with only the letter of the correct option. Work it out in your thinking first. The reply is plain text with no Markdown and holds nothing but the answer.",
    messages: [
      {
        role: "user",
        content: "What is Latin for ant? (A) Apoidea, (B) Rhopalocera, (C) Formicidae"
      }
    ]
  )
  text_block = message.content.find { |block| block.is_a?(Anthropic::Models::TextBlock) }
  answer = text_block&.text&.strip
  raise "Unexpected answer: #{answer.inspect}" unless %w[A B C].include?(answer)
  puts answer
  ```

  ```rust Rust
  #[tokio::main]
  async fn main() -> anyhow::Result<()> {
      let client = anthropic::Client::from_env()?;

      let question =
          MessageParam::user("What is Latin for ant? (A) Apoidea, (B) Rhopalocera, (C) Formicidae");
      let system = "Answer with only the letter of the correct option. Work it out in your thinking \
          first. The reply is plain text with no Markdown and holds nothing but the answer.";
      let params = MessageCreateParams::builder()
          .model(Model::ClaudeOpus5_6)
          .max_tokens(1024)
          .messages([question])
          .system(system)
          .build();
      let message = client.messages().create(params).await?;

      match message.text().trim() {
          answer @ ("A" | "B" | "C") => println!("{answer}"),
          answer => anyhow::bail!("Unexpected answer: {answer}"),
      }
      Ok(())
  }
  ```
</CodeGroup>

The API returns a response like the following. With the SDK, the example prints only the answer, `C`.

```json Output
{
  "id": "msg_01HCDu5LRGeP2o7s2xGmxyx8",
  "type": "message",
  "role": "assistant",
  "content": [
    {
      "type": "thinking",
      "thinking": "",
      "signature": "EosnCkYICxIMMb3LzNrMu..."
    },
    {
      "type": "text",
      "text": "C"
    }
  ],
  "model": "claude-opus-5-6",
  "stop_reason": "end_turn",
  "stop_sequence": null,
  "usage": {
    "input_tokens": 95,
    "output_tokens": 31
  }
}
```

The `thinking` field is empty because the request doesn’t [ask for a summary of the thinking](https://platform.claude.com/docs/en/build-with-claude/thinking/reference/configuration#display-values). Thinking is still billed as output, so this response counts 31 output tokens for a one-letter answer. To use fewer, set a lower [effort](https://platform.claude.com/docs/en/build-with-claude/effort) level.

On a question this simple, Claude might skip thinking and return only the `text` block. Find that block by its `type`, not by its position. Then, trim the text’s whitespace and check that it’s `A`, `B`, or `C`.

What to do when the check fails depends on the response’s `stop_reason`:

* **`max_tokens`:** The response might have no `text` block. Raise `max_tokens` and send the request again.
* **`refusal`:** Claude declined to respond. To retry on another model, see [Refusals and fallback](https://platform.claude.com/docs/en/build-with-claude/refusals-and-fallback).
* **Any other value:** Send the request again or report the failure.

The example’s model has thinking on by default. To use thinking on a Claude 4.6 or later model that has it [off by default](https://platform.claude.com/docs/en/build-with-claude/thinking/reference/configuration#thinking-types-by-model), send `thinking: {"type": "adaptive"}`.

## Vision

Claude can read both text and images in requests. You can supply images using the `base64`, `url`, or `file` source types. The `file` source type references an image uploaded through the [Files API](https://platform.claude.com/docs/en/build-with-claude/files). Supported media types are `image/jpeg`, `image/png`, `image/gif`, and `image/webp`. See the [Vision](https://platform.claude.com/docs/en/build-with-claude/vision) guide for more details.

The following example makes two separate requests with the same image, the first as `base64` and the second as a `url`. In your own code, send only one.

<CodeGroup>
  ```bash cURL
  # Option 1: base64-encoded image
  IMAGE_BASE64=$(curl "https://platform.claude.com/docs/images/vision-example.jpg" | base64 | tr -d '\n')

  curl https://api.anthropic.com/v1/messages \
    -H "x-api-key: $ANTHROPIC_API_KEY" \
    -H "anthropic-version: 2026-10-21" \
    -H "content-type: application/json" \
    -d @- <<EOF
  {
    "model": "claude-opus-5-6",
    "max_tokens": 1024,
    "messages": [
      {"role": "user", "content": [
        {"type": "image", "source": {
          "type": "base64",
          "media_type": "image/jpeg",
          "data": "$IMAGE_BASE64"
        }},
        {"type": "text", "text": "What is in the above image?"}
      ]}
    ]
  }
  EOF

  # Option 2: URL-referenced image
  curl https://api.anthropic.com/v1/messages \
    -H "x-api-key: $ANTHROPIC_API_KEY" \
    -H "anthropic-version: 2026-10-21" \
    -H "content-type: application/json" \
    -d '{
      "model": "claude-opus-5-6",
      "max_tokens": 1024,
      "messages": [
        {"role": "user", "content": [
          {"type": "image", "source": {
            "type": "url",
            "url": "https://platform.claude.com/docs/images/vision-example.jpg"
          }},
          {"type": "text", "text": "What is in the above image?"}
        ]}
      ]
    }'
  ```

  ```bash CLI
  # Option 1: base64-encoded image (CLI auto-encodes binary @file refs)
  curl -s "https://platform.claude.com/docs/images/vision-example.jpg" \
    -o ./vision-example.jpg

  ant messages create <<'YAML'
  model: claude-opus-5-6
  max_tokens: 1024
  messages:
    - role: user
      content:
        - type: image
          source:
            type: base64
            media_type: image/jpeg
            data: "@./vision-example.jpg"
        - type: text
          text: What is in the above image?
  YAML

  # Option 2: URL-referenced image
  ant messages create <<'YAML'
  model: claude-opus-5-6
  max_tokens: 1024
  messages:
    - role: user
      content:
        - type: image
          source:
            type: url
            url: https://platform.claude.com/docs/images/vision-example.jpg
        - type: text
          text: What is in the above image?
  YAML
  ```

  ```python Python
  import base64
  import httpx2

  # Option 1: base64-encoded image
  image_url = "https://platform.claude.com/docs/images/vision-example.jpg"
  image_media_type = "image/jpeg"
  image_data = base64.standard_b64encode(httpx2.get(image_url).content).decode("utf-8")

  message = anthropic.Anthropic().messages.create(
      model="claude-opus-5-6",
      max_tokens=1024,
      messages=[
          {
              "role": "user",
              "content": [
                  {
                      "type": "image",
                      "source": {
                          "type": "base64",
                          "media_type": image_media_type,
                          "data": image_data,
                      },
                  },
                  {"type": "text", "text": "What is in the above image?"},
              ],
          }
      ],
  )
  print(message)

  # Option 2: URL-referenced image
  message_from_url = anthropic.Anthropic().messages.create(
      model="claude-opus-5-6",
      max_tokens=1024,
      messages=[
          {
              "role": "user",
              "content": [
                  {
                      "type": "image",
                      "source": {
                          "type": "url",
                          "url": "https://platform.claude.com/docs/images/vision-example.jpg",
                      },
                  },
                  {"type": "text", "text": "What is in the above image?"},
              ],
          }
      ],
  )
  print(message_from_url)
  ```

  ```typescript TypeScript
  const anthropic = new Anthropic();

  // Option 1: base64-encoded image
  const imageUrl = "https://platform.claude.com/docs/images/vision-example.jpg";
  const imageMediaType = "image/jpeg";
  const imageArrayBuffer = await (await fetch(imageUrl)).arrayBuffer();
  const imageData = Buffer.from(imageArrayBuffer).toString("base64");

  const message = await anthropic.messages.create({
    model: "claude-opus-5-6",
    max_tokens: 1024,
    messages: [
      {
        role: "user",
        content: [
          {
            type: "image",
            source: {
              type: "base64",
              media_type: imageMediaType,
              data: imageData
            }
          },
          {
            type: "text",
            text: "What is in the above image?"
          }
        ]
      }
    ]
  });
  console.log(message);

  // Option 2: URL-referenced image
  const messageFromUrl = await anthropic.messages.create({
    model: "claude-opus-5-6",
    max_tokens: 1024,
    messages: [
      {
        role: "user",
        content: [
          {
            type: "image",
            source: {
              type: "url",
              url: "https://platform.claude.com/docs/images/vision-example.jpg"
            }
          },
          {
            type: "text",
            text: "What is in the above image?"
          }
        ]
      }
    ]
  });
  console.log(messageFromUrl);
  ```

  ```csharp C#
  using System.Collections.Generic;
  using System.Net.Http;
  using Anthropic;
  using Anthropic.Models.Messages;

  AnthropicClient client = new();

  // Option 1: base64-encoded image
  string imageUrl = "https://platform.claude.com/docs/images/vision-example.jpg";

  using HttpClient httpClient = new();
  byte[] imageBytes = await httpClient.GetByteArrayAsync(imageUrl);
  string imageData = Convert.ToBase64String(imageBytes);

  var parameters = new MessageCreateParams
  {
      Model = Model.ClaudeOpus5_6,
      MaxTokens = 1024,
      Messages =
      [
          new UserMessageParam
          {
              Content = new List<ContentBlockParam>
              {
                  new ContentBlockParam(new ImageBlockParam(
                      new ImageBlockParamSource(new Base64ImageSource()
                      {
                          Data = imageData,
                          MediaType = MediaType.ImageJpeg,
                      })
                  )),
                  new ContentBlockParam(new TextBlockParam("What is in the above image?")),
              },
          }
      ]
  };

  var message = await client.Messages.Create(parameters);
  Console.WriteLine(message);

  // Option 2: URL-referenced image
  var parametersFromUrl = new MessageCreateParams
  {
      Model = Model.ClaudeOpus5_6,
      MaxTokens = 1024,
      Messages =
      [
          new UserMessageParam
          {
              Content = new List<ContentBlockParam>
              {
                  new ContentBlockParam(new ImageBlockParam(
                      new ImageBlockParamSource(new UrlImageSource()
                      {
                          Url = "https://platform.claude.com/docs/images/vision-example.jpg",
                      })
                  )),
                  new ContentBlockParam(new TextBlockParam("What is in the above image?")),
              },
          }
      ]
  };

  var messageFromUrl = await client.Messages.Create(parametersFromUrl);
  Console.WriteLine(messageFromUrl);
  ```

  ```go Go
  client := anthropic.NewClient()

  // Option 1: base64-encoded image
  imageURL := "https://platform.claude.com/docs/images/vision-example.jpg"

  req, err := http.NewRequest("GET", imageURL, nil)
  if err != nil {
  	log.Fatal(err)
  }
  req.Header.Set("User-Agent", "AnthropicDocsBot/1.0")

  resp, err := http.DefaultClient.Do(req)
  if err != nil {
  	log.Fatal(err)
  }
  defer resp.Body.Close()

  imageBytes, err := io.ReadAll(resp.Body)
  if err != nil {
  	log.Fatal(err)
  }
  imageData := base64.StdEncoding.EncodeToString(imageBytes)

  message, err := client.Messages.New(context.TODO(), anthropic.MessageNewParams{
  	Model:     anthropic.ModelClaudeOpus5_6,
  	MaxTokens: 1024,
  	Messages: []anthropic.MessageParam{
  		anthropic.NewUserMessage(
  			anthropic.NewImageBlockBase64("image/jpeg", imageData),
  			anthropic.NewTextBlock("What is in the above image?"),
  		),
  	},
  })
  if err != nil {
  	log.Fatal(err)
  }
  fmt.Println(message.RawJSON())

  // Option 2: URL-referenced image
  messageFromURL, err := client.Messages.New(context.TODO(), anthropic.MessageNewParams{
  	Model:     anthropic.ModelClaudeOpus5_6,
  	MaxTokens: 1024,
  	Messages: []anthropic.MessageParam{
  		anthropic.NewUserMessage(
  			anthropic.NewImageBlock(anthropic.URLImageSourceParam{
  				URL: "https://platform.claude.com/docs/images/vision-example.jpg",
  			}),
  			anthropic.NewTextBlock("What is in the above image?"),
  		),
  	},
  })
  if err != nil {
  	log.Fatal(err)
  }
  fmt.Println(messageFromURL.RawJSON())
  ```

  ```java Java
  AnthropicClient client = AnthropicOkHttpClient.fromEnv();

  // Option 1: base64-encoded image
  String imageUrl = "https://platform.claude.com/docs/images/vision-example.jpg";

  HttpClient httpClient = HttpClient.newHttpClient();
  HttpRequest request = HttpRequest.newBuilder()
      .uri(URI.create(imageUrl))
      .build();
  HttpResponse<byte[]> response = httpClient.send(request, HttpResponse.BodyHandlers.ofByteArray());
  String imageData = Base64.getEncoder().encodeToString(response.body());

  List<ContentBlockParam> base64Content = List.of(
      ContentBlockParam.ofImage(
          ImageBlockParam.builder()
              .source(Base64ImageSource.builder()
                  .data(imageData)
                  .mediaType(Base64ImageSource.MediaType.IMAGE_JPEG)
                  .build())
              .build()),
      ContentBlockParam.ofText(
          TextBlockParam.builder()
              .text("What is in the above image?")
              .build())
  );

  Message message = client.messages().create(
      MessageCreateParams.builder()
          .model(Model.CLAUDE_OPUS_5_6)
          .maxTokens(1024L)
          .addUserMessageOfContentBlockParams(base64Content)
          .build());
  System.out.println(message);

  // Option 2: URL-referenced image
  List<ContentBlockParam> urlContent = List.of(
      ContentBlockParam.ofImage(
          ImageBlockParam.builder()
              .source(UrlImageSource.builder()
                  .url("https://platform.claude.com/docs/images/vision-example.jpg")
                  .build())
              .build()),
      ContentBlockParam.ofText(
          TextBlockParam.builder()
              .text("What is in the above image?")
              .build())
  );

  Message messageFromUrl = client.messages().create(
      MessageCreateParams.builder()
          .model(Model.CLAUDE_OPUS_5_6)
          .maxTokens(1024L)
          .addUserMessageOfContentBlockParams(urlContent)
          .build());
  System.out.println(messageFromUrl);
  ```

  ```php PHP
  $client = new Client();

  // Option 1: base64-encoded image
  $image_url = 'https://platform.claude.com/docs/images/vision-example.jpg';
  $image_media_type = 'image/jpeg';
  $image_data = base64_encode(file_get_contents($image_url));

  $message = $client->messages->create(
      maxTokens: 1024,
      messages: [
          [
              'role' => 'user',
              'content' => [
                  [
                      'type' => 'image',
                      'source' => [
                          'type' => 'base64',
                          'media_type' => $image_media_type,
                          'data' => $image_data,
                      ],
                  ],
                  [
                      'type' => 'text',
                      'text' => 'What is in the above image?',
                  ],
              ],
          ],
      ],
      model: 'claude-opus-5-6',
  );
  echo $message;

  // Option 2: URL-referenced image
  $message_from_url = $client->messages->create(
      maxTokens: 1024,
      messages: [
          [
              'role' => 'user',
              'content' => [
                  [
                      'type' => 'image',
                      'source' => [
                          'type' => 'url',
                          'url' => 'https://platform.claude.com/docs/images/vision-example.jpg',
                      ],
                  ],
                  [
                      'type' => 'text',
                      'text' => 'What is in the above image?',
                  ],
              ],
          ],
      ],
      model: 'claude-opus-5-6',
  );
  echo $message_from_url;
  ```

  ```ruby Ruby
  require "base64"
  require "net/http"

  client = Anthropic::Client.new

  # Option 1: base64-encoded image
  image_url = "https://platform.claude.com/docs/images/vision-example.jpg"
  image_media_type = "image/jpeg"
  image_data = Base64.strict_encode64(Net::HTTP.get(URI(image_url)))

  message = client.messages.create(
    model: "claude-opus-5-6",
    max_tokens: 1024,
    messages: [
      {
        role: "user",
        content: [
          {
            type: "image",
            source: {
              type: "base64",
              media_type: image_media_type,
              data: image_data
            }
          },
          {
            type: "text",
            text: "What is in the above image?"
          }
        ]
      }
    ]
  )
  puts message

  # Option 2: URL-referenced image
  message_from_url = client.messages.create(
    model: "claude-opus-5-6",
    max_tokens: 1024,
    messages: [
      {
        role: "user",
        content: [
          {
            type: "image",
            source: {
              type: "url",
              url: "https://platform.claude.com/docs/images/vision-example.jpg"
            }
          },
          {
            type: "text",
            text: "What is in the above image?"
          }
        ]
      }
    ]
  )
  puts message_from_url
  ```

  ```rust Rust
  #[tokio::main]
  async fn main() -> anyhow::Result<()> {
      use anthropic::types::messages::{
          Base64ImageSourceMediaType, ContentBlockParam, ImageBlockParam, MessageCreateParams,
          MessageParam, Model,
      };

      let client = anthropic::Client::from_env()?;
      let image_url = "https://platform.claude.com/docs/images/vision-example.jpg";

      // Option 1: base64-encoded image
      let image_data = reqwest::get(image_url).await?.bytes().await?;
      let question = MessageParam::user([
          ImageBlockParam::from_bytes(image_data, Base64ImageSourceMediaType::Jpeg).into(),
          ContentBlockParam::text("What is in the above image?"),
      ]);
      let params = MessageCreateParams::new(Model::ClaudeOpus5_6, [question], 1024);
      let message = client.messages().create(params).await?;
      println!("{message:#?}");

      // Option 2: URL-referenced image
      let question = MessageParam::user([
          ImageBlockParam::from_url(image_url).into(),
          ContentBlockParam::text("What is in the above image?"),
      ]);
      let params = MessageCreateParams::new(Model::ClaudeOpus5_6, [question], 1024);
      let message_from_url = client.messages().create(params).await?;
      println!("{message_from_url:#?}");
      Ok(())
  }
  ```
</CodeGroup>

```json Output
{
  "id": "msg_011CdKmWtV3oFx1C5yUbf5CY",
  "type": "message",
  "role": "assistant",
  "content": [
    {
      "type": "text",
      "text": "This image is a beautiful minimalist/flat-design illustration of a sunset landscape. Here's what it contains:\n\n**Sky & Sun:**\n- A warm gradient sky transitioning from golden-yellow at the top to deep orange toward the horizon\n- A large pale yellow sun positioned in the upper-right area\n\n**Birds:**\n- Three small silhouetted birds flying in the upper-left portion of the sky, depicted as simple \"M\" or \"v\" shapes\n\n**Mountains:**\n- Multiple layered mountain peaks in purple and maroon tones\n- The mountains overlap to create depth, with varying shades of dusty purple and deep burgundy\n\n**Water:**\n- A dark purple body of water at the bottom of the image\n- A reflection of the sun shown as horizontal cream/peach colored lines in the center-bottom area\n\nThe overall style is clean, geometric, and uses a warm sunset color palette (oranges, yellows, purples, and maroons), giving it a peaceful, serene aesthetic typical of modern vector/flat design artwork."
    }
  ],
  "model": "claude-opus-5-6",
  "stop_reason": "end_turn",
  "stop_sequence": null,
  "usage": {
    "input_tokens": 1030,
    "output_tokens": 350
  }
}
```

## Next steps

<CardGroup cols={2}>
  <Card title="Stop reasons and fallback" icon="list" href="https://platform.claude.com/docs/en/build-with-claude/handling-stop-reasons">
    Handle each `stop_reason` value and decide what to do when a response ends.
  </Card>

  <Card title="Tool use with Claude" icon="wrench" href="https://platform.claude.com/docs/en/agents-and-tools/tool-use/overview">
    Give Claude tools to call external services and APIs from within the Messages API.
  </Card>

  <Card title="Computer use tool" icon="computer" href="https://platform.claude.com/docs/en/agents-and-tools/tool-use/computer-use-tool">
    Control desktop computer environments with the Messages API.
  </Card>

  <Card title="Browser use tool" icon="browser" href="https://platform.claude.com/docs/en/agents-and-tools/tool-use/browser-use-tool">
    Let Claude navigate, read, and interact with webpages in a browser you run.
  </Card>

  <Card title="Structured outputs" icon="code-brackets" href="https://platform.claude.com/docs/en/build-with-claude/structured-outputs">
    Get guaranteed, schema-validated JSON output from Claude.
  </Card>

  <Card title="Task budgets" icon="gauge" href="https://platform.claude.com/docs/en/build-with-claude/task-budgets">
    Set an advisory token budget across a full agentic loop with `output_config.task_budget`.
  </Card>
</CardGroup>

## Availability

The Messages API is available on every model and eligible for zero data retention and HIPAA readiness.

### API support

#### Claude API, [Amazon Bedrock](https://platform.claude.com/docs/en/build-with-claude/claude-in-amazon-bedrock), [Amazon Bedrock (bedrock-runtime)](https://platform.claude.com/docs/en/build-with-claude/claude-on-amazon-bedrock-legacy), [Claude Platform on AWS](https://platform.claude.com/docs/en/build-with-claude/claude-platform-on-aws), [Claude Models on Google Cloud (Anthropic managed)](https://platform.claude.com/docs/en/build-with-claude/claude-models-on-google-cloud/anthropic-managed), [Claude Models on Google Cloud (Google managed)](https://platform.claude.com/docs/en/build-with-claude/claude-models-on-google-cloud/google-managed), [Microsoft Foundry](https://platform.claude.com/docs/en/build-with-claude/claude-in-microsoft-foundry)

| Status | Models |
| ----- | ----- |
| Available | [All models](https://platform.claude.com/docs/en/models/overview) |

### Data handling

[Data handling overview](https://platform.claude.com/docs/en/manage-claude/api-and-data-retention#feature-eligibility)

| Item | Zero data retention | HIPAA |
| ----- | ----- | ----- |
| Status | Eligible (restrictions apply to [Covered Models](https://platform.claude.com/docs/en/manage-claude/api-and-data-retention#model-specific-data-retention-requirements)) | Eligible |
| Details | Standard API calls for generating Claude responses. | — |

Applicable endpoints:

* `/v1/messages`
