---
title: Refusals and fallback
url: https://platform.claude.com/docs/en/build-with-claude/refusals-and-fallback
description: What a declined request looks like, and how to get an answer from another model.
featureMetadata:
  supportedModels:
    - claude-fable-5-2
    - claude-mythos-5-2
    - claude-fable-5-1
    - claude-mythos-5-1
    - claude-fable-5
    - claude-mythos-5
    - claude-opus-5-6
    - claude-opus-5-5
    - claude-opus-5
    - claude-sonnet-5-6
    - claude-sonnet-5-5
    - claude-haiku-5-5
  supportedPlatforms:
    Claude API: stable
    Amazon Bedrock: stable
    Amazon Bedrock (bedrock-runtime): stable
    Claude Platform on AWS: stable
    Claude Models on Google Cloud (Anthropic managed): stable
    Claude Models on Google Cloud (Google managed): stable
    Microsoft Foundry: stable
---

Let Claude help you with this page

Add to my project:

```text
/claude-api add refusal handling and fallback to this project, as https://platform.claude.com/docs/en/build-with-claude/refusals-and-fallback describes
```

Explain it:

```text
Read https://platform.claude.com/docs/en/build-with-claude/refusals-and-fallback and explain how refusals and fallback would affect my app
```

Safety classifiers are checks that run on requests and responses. When one declines a request, the response is a refusal: a normal response with no answer or only part of one. Your app needs to detect the refusal and can usually get an answer by falling back to another model.

## When refusals and fallback affect you

Refusals and fallback matter when you:

* Get a successful response with no answer or an answer that stops partway
* Send work in security, life sciences, machine learning, or math, where benign requests can be declined
* Ask Claude to write out its reasoning in the response
* Want users to get an answer when the first model declines

## What refusals and fallback do

A refusal ends the response before any output or partway through it. The HTTP status is still 200, so error handlers and automatic retries don’t catch it. When the request falls under a named policy area, such as cyber harm, the response says which.

Fallback sends the same request to another model. Each model has its own safeguards, so another one can usually answer. The answer then comes from that model, which might be less capable.

## What you’ll see

A refusal has `stop_reason` set to `refusal`, and `stop_details` explains it. The `category` and `explanation` fields can be `null`.

```json Response wrap
{
  "id": "msg_01XFDUDYJgAACzvnptvVoYEL",
  "type": "message",
  "role": "assistant",
  "model": "claude-opus-5-5",
  "content": [],
  "stop_reason": "refusal",
  "stop_sequence": null,
  "stop_details": {
    "type": "refusal",
    "category": "cyber",
    "explanation": "This request was declined because it could enable cyber harm."
  },
  "usage": { "input_tokens": 412, "output_tokens": 0 }
}
```

## What to do

Check `stop_reason` before you read the content. On a refusal, discard any partial output and show the explanation or a message of your own.

<CodeGroup>
  ```bash cURL
  curl https://api.anthropic.com/v1/messages \
    -H "Authorization: Bearer $(ant auth print-credentials --access-token)" \
    -H "anthropic-version: 2026-10-21" \
    -H "content-type: application/json" \
    -d '{
      "model": "claude-opus-5-6",
      "max_tokens": 1024,
      "messages": [
        {"role": "user", "content": "How do I prevent buffer overflows in C?"}
      ]
    }'
  ```

  ```bash CLI
  ant messages create \
    --model claude-opus-5-6 \
    --max-tokens 1024 \
    --message '{role: user, content: "How do I prevent buffer overflows in C?"}'
  ```

  ```python Python
  client = anthropic.Anthropic()

  response = client.messages.create(
      model="claude-opus-5-6",
      max_tokens=1024,
      messages=[
          {
              "role": "user",
              "content": "How do I prevent buffer overflows in C?",
          }
      ],
  )

  if response.stop_reason == "refusal":
      details = response.stop_details
      explanation = details.explanation if details else None
      print(explanation or "This request was declined.")
  else:
      for block in response.content:
          if block.type == "text":
              print(block.text)
  ```

  ```typescript TypeScript
  const client = new Anthropic();

  const response = await client.messages.create({
    model: "claude-opus-5-6",
    max_tokens: 1024,
    messages: [{ role: "user", content: "How do I prevent buffer overflows in C?" }]
  });

  if (response.stop_reason === "refusal") {
    console.log(response.stop_details?.explanation ?? "This request was declined.");
  } else {
    for (const block of response.content) {
      if (block.type === "text") {
        console.log(block.text);
      }
    }
  }
  ```

  ```csharp C#
  AnthropicClient client = new();

  var response = await client.Messages.Create(
      new()
      {
          Model = Model.ClaudeOpus5_6,
          MaxTokens = 1024,
          Messages =
          [
              new UserMessageParam
              {
                  Content = "How do I prevent buffer overflows in C?",
              },
          ],
      }
  );

  if (response.StopReason == StopReason.Refusal)
  {
      Console.WriteLine(
          response.StopDetails?.Explanation ?? "This request was declined.");
  }
  else
  {
      foreach (var block in response.Content)
      {
          if (block.TryPickText(out var text))
              Console.WriteLine(text.Text);
      }
  }
  ```

  ```go Go
  client := anthropic.NewClient()

  params := anthropic.MessageNewParams{
  	Model:     anthropic.ModelClaudeOpus5_6,
  	MaxTokens: 1024,
  	Messages: []anthropic.MessageParam{
  		anthropic.NewUserMessage(
  			anthropic.NewTextBlock("How do I prevent buffer overflows in C?"),
  		),
  	},
  }
  response, err := client.Messages.New(context.Background(), params)
  if err != nil {
  	log.Fatal(err)
  }

  if response.StopReason == anthropic.StopReasonRefusal {
  	fmt.Println(cmp.Or(
  		response.StopDetails.Explanation,
  		"This request was declined.",
  	))
  	return
  }
  for _, block := range response.Content {
  	if text, ok := block.AsAny().(anthropic.TextBlock); ok {
  		fmt.Println(text.Text)
  	}
  }
  ```

  ```java Java
  AnthropicClient client = AnthropicOkHttpClient.fromEnv();

  Message response = client.messages().create(MessageCreateParams.builder()
      .model(Model.CLAUDE_OPUS_5_6)
      .maxTokens(1024)
      .addUserMessage("How do I prevent buffer overflows in C?")
      .build());

  if (response.stopReason().filter(StopReason.REFUSAL::equals).isPresent()) {
      IO.println(response.stopDetails()
          .flatMap(RefusalStopDetails::explanation)
          .orElse("This request was declined."));
  } else {
      response.content().forEach(block ->
          block.text().ifPresent(text -> IO.println(text.text())));
  }
  ```

  ```php PHP
  $client = new Client();

  $response = $client->messages->create(
      model: Model::CLAUDE_OPUS_5_6,
      maxTokens: 1024,
      messages: [
          [
              'role' => 'user',
              'content' => 'How do I prevent buffer overflows in C?',
          ],
      ],
  );

  if ($response->stopReason === 'refusal') {
      echo $response->stopDetails?->explanation ?: 'This request was declined.',
          PHP_EOL;
  } else {
      foreach ($response->content as $block) {
          if ($block instanceof \Anthropic\Messages\TextBlock) {
              echo $block->text, PHP_EOL;
          }
      }
  }
  ```

  ```ruby Ruby
  client = Anthropic::Client.new

  response = client.messages.create(
    model: Anthropic::Model::CLAUDE_OPUS_5_6,
    max_tokens: 1024,
    messages: [
      {role: "user", content: "How do I prevent buffer overflows in C?"}
    ]
  )

  if response.stop_reason == :refusal
    puts response.stop_details&.explanation || "This request was declined."
  else
    response.content.each do |block|
      puts block.text if block.is_a?(Anthropic::Models::TextBlock)
    end
  end
  ```

  ```rust Rust
  let client = Client::from_env()?;

  let params = MessageCreateParams::builder()
      .model(Model::ClaudeOpus5_6)
      .max_tokens(1024)
      .messages([MessageParam::user(
          "How do I prevent buffer overflows in C?",
      )])
      .build();
  let response = client.messages().create(params).await?;

  if response.stop_reason == Some(StopReason::Refusal) {
      let explanation = if let Some(StopDetails::Refusal(details)) = &response.stop_details {
          details.explanation.as_deref()
      } else {
          None
      };
      println!("{}", explanation.unwrap_or("This request was declined."));
  } else {
      println!("{}", response.text());
  }
  ```
</CodeGroup>

Then, pick how to retry on another model. The same model usually declines the same request again.<sup>[1](https://platform.claude.com/docs/en/build-with-claude/refusals-and-fallback#user-content-fn-haiku)</sup>

| Approach | Use when | Trade-off |
| ----- | ----- | ----- |
| [Server-side fallback](https://platform.claude.com/docs/en/build-with-claude/refusals-and-fallback/server-side-fallback) | You want the API to retry inside one request | It’s in beta, and you can name only permitted models |
| [Client-side fallback](https://platform.claude.com/docs/en/build-with-claude/refusals-and-fallback/client-side-fallback) | You use the SDK and want one setting on the client | It’s in beta, and each retry is another request |
| [Your own retry](https://platform.claude.com/docs/en/build-with-claude/refusals-and-fallback/examples/retrying-a-refused-request-on-another-model) | You need custom logic | You write it, and you redeem [fallback credit](https://platform.claude.com/docs/en/build-with-claude/fallback-credit) to avoid paying for a second cache write |

A refusal with the category `reasoning_extraction` needs a different prompt, not a different model. [Reasoning extraction](https://platform.claude.com/docs/en/build-with-claude/refusals-and-fallback/reference/categories#reasoning-extraction) lists what to ask for instead. When you stream, also handle [streaming refusals](https://platform.claude.com/docs/en/test-and-evaluate/strengthen-guardrails/handle-streaming-refusals), which can come after text is on screen.

With [Resumable Messages](https://platform.claude.com/docs/en/build-with-claude/resumption) turned on, a refusal leaves the interrupted block out of `content` and can return a token to [resume on another model](https://platform.claude.com/docs/en/build-with-claude/resumption-refusals#retry-on-another-model). That token replaces the fallback credit token.

## Managed Agents

In Managed Agents, a refusal ends the agent’s turn, and the session goes idle. Treat the turn as refused when the idle event’s `stop_reason` or `stop_details` has the type `refusal`. [Refusal responses](https://platform.claude.com/docs/en/build-with-claude/refusals-and-fallback/reference/responses#managed-agents) has the rules.

## Best practices

* **Count refusals separately:** Error rates don’t include them. Log each refusal and each response that a fallback model served, then alert on the gap between the two counts.
* **Cover every request path:** Retry handlers, background workers, subagents, and model calls inside your tools each need their own fallback.
* **Set fallback on the request:** A shared flag or cached setting can drift and leave a request uncovered, with no error.

## Considerations

* **Cost:** A refusal partway through is billed. [Refusals and fallback pricing](https://platform.claude.com/docs/en/build-with-claude/refusals-and-fallback/pricing) lists the categories that are also billed before any output.
* **Rate limits:** A refused request counts against your [rate limits](https://platform.claude.com/docs/en/api/rate-limits), whether or not it’s billed.
* **Earlier reasoning:** A fallback model usually can’t read the first model’s [thinking](https://platform.claude.com/docs/en/build-with-claude/thinking). [Fallback models](https://platform.claude.com/docs/en/build-with-claude/refusals-and-fallback/reference/fallback-models#thinking-blocks) says what to send.
* **Other declines:** An answer that declines in ordinary text doesn’t trigger fallback. [Kinds of decline](https://platform.claude.com/docs/en/build-with-claude/refusals-and-fallback/reference/responses#kinds-of-decline) compares them.
* **AI research:** A refusal with the category `frontier_llm` means that the request might involve work that could speed up frontier AI development. Adjacent AI research work can also trigger this category. [Refusal categories](https://platform.claude.com/docs/en/build-with-claude/refusals-and-fallback/reference/categories) says how to handle it.
* **Math research:** Claude Opus 5.6 and Claude Sonnet 5.6 can refuse research in math and theoretical computer science. [Math research refusals](https://platform.claude.com/docs/en/build-with-claude/refusals-and-fallback/reference/categories#math-research-refusals) has the areas.
* **Schemas:** A request with a schema can get a refusal with no fallback attempt. [Structured outputs and strict tool use](https://platform.claude.com/docs/en/build-with-claude/refusals-and-fallback/server-side-fallback/responses#structured-outputs-and-strict-tool-use) lists the cases.

## More on refusals and fallback

<CardGroup cols={2}>
  <Card title="Refusals and fallback pricing" icon="coins" href="https://platform.claude.com/docs/en/build-with-claude/refusals-and-fallback/pricing">
    Which refusals are billed, and what a retry on another model adds.
  </Card>

  <Card title="Refusals and fallback troubleshooting" icon="tool" href="https://platform.claude.com/docs/en/build-with-claude/refusals-and-fallback/troubleshooting">
    Fixes for empty responses, repeated refusals, and refusals that no fallback retried.
  </Card>
</CardGroup>

## Reference

<CardGroup cols={2}>
  <Card title="Refusal responses" icon="file" href="https://platform.claude.com/docs/en/build-with-claude/refusals-and-fallback/reference/responses">
    The fields of a refusal, when it arrives, and how it shows in batches, threads, compaction, and Managed Agents.
  </Card>

  <Card title="Refusal categories" icon="file" href="https://platform.claude.com/docs/en/build-with-claude/refusals-and-fallback/reference/categories">
    What each value of the refusal category covers, which models return it, and how to handle it.
  </Card>

  <Card title="Fallback models" icon="file" href="https://platform.claude.com/docs/en/build-with-claude/refusals-and-fallback/reference/fallback-models">
    Which models can take over a refused request, and what to change in the request when they do.
  </Card>

  <Card title="Fallback with fast mode" icon="file" href="https://platform.claude.com/docs/en/build-with-claude/refusals-and-fallback/reference/fast-mode">
    Which speed a fallback attempt runs at, and what to set for each way of falling back.
  </Card>
</CardGroup>

## Examples

<CardGroup cols={2}>
  <Card title="Retrying a refused request on another model" icon="arrows-clockwise" href="https://platform.claude.com/docs/en/build-with-claude/refusals-and-fallback/examples/retrying-a-refused-request-on-another-model">
    Detect a refusal in your own code, send the request to a second model, and keep the conversation there.
  </Card>
</CardGroup>

## Learn more

<CardGroup cols={2}>
  <Card title="Classifier fallback and billing for Claude Fable 5" icon="book" href="https://platform.claude.com/cookbook/fable-5-fallback-billing-guide">
    Detect a refused request and fall back to another model, on the server or in the SDK.
  </Card>
</CardGroup>

## Related topics

<CardGroup cols={2}>
  <Card title="Stop reasons and fallback" icon="list" href="https://platform.claude.com/docs/en/build-with-claude/handling-stop-reasons">
    Find out why a Messages API response ended, and what your code does next.
  </Card>
</CardGroup>

## Footnotes

1. On Claude Haiku 5.5, only client-side fallback and your own retry work, and a refusal has no fallback credit. For what each model allows, see [Permitted fallback models](https://platform.claude.com/docs/en/build-with-claude/refusals-and-fallback/reference/fallback-models#permitted-fallback-models). [↩](https://platform.claude.com/docs/en/build-with-claude/refusals-and-fallback#user-content-fnref-haiku)

## Availability

Classifier refusals are available or in beta on select models, depending on the API.

### API support

* **[Messages API](https://platform.claude.com/docs/en/build-with-claude/working-with-messages)**: Always on.
* **[Managed Agents](https://platform.claude.com/docs/en/managed-agents/overview)**: Always on.

#### Claude API

| API | Status | Models |
| ----- | ----- | ----- |
| [Messages API](https://platform.claude.com/docs/en/build-with-claude/working-with-messages) | Available | [Claude Fable 5.2](https://platform.claude.com/docs/en/models/fable-5-2/overview), [Claude Mythos 5.2](https://platform.claude.com/docs/en/models/mythos-5-2/overview), [Claude Fable 5.1](https://platform.claude.com/docs/en/models/fable-5-1/overview), [Claude Mythos 5.1](https://platform.claude.com/docs/en/models/mythos-5-1/overview), [Claude Fable 5](https://platform.claude.com/docs/en/models/fable-5/overview), [Claude Mythos 5](https://platform.claude.com/docs/en/models/mythos-5/overview), [Claude Opus 5.6](https://platform.claude.com/docs/en/models/opus-5-6/overview), [Claude Opus 5.5](https://platform.claude.com/docs/en/models/opus-5-5/overview), [Claude Opus 5](https://platform.claude.com/docs/en/models/opus-5/overview), [Claude Sonnet 5.6](https://platform.claude.com/docs/en/models/sonnet-5-6/overview), [Claude Sonnet 5.5](https://platform.claude.com/docs/en/models/sonnet-5-5/overview), [Claude Haiku 5.5](https://platform.claude.com/docs/en/models/haiku-5-5/overview) |
| [Managed Agents](https://platform.claude.com/docs/en/managed-agents/overview) | Beta | Claude Fable 5.2, Claude Fable 5.1, Claude Fable 5, Claude Opus 5.6, Claude Opus 5.5, Claude Opus 5, Claude Sonnet 5.6, Claude Sonnet 5.5, Claude Haiku 5.5 |

#### [Amazon Bedrock](https://platform.claude.com/docs/en/build-with-claude/claude-in-amazon-bedrock)

| API | Status | Models |
| ----- | ----- | ----- |
| [Messages API](https://platform.claude.com/docs/en/build-with-claude/working-with-messages) | Available | Claude Fable 5.1, Claude Mythos 5.1, Claude Fable 5, Claude Mythos 5, Claude Opus 5.5, Claude Opus 5, Claude Sonnet 5.5, Claude Haiku 5.5 |

#### [Amazon Bedrock (bedrock-runtime)](https://platform.claude.com/docs/en/build-with-claude/claude-on-amazon-bedrock-legacy)

| API | Status | Models |
| ----- | ----- | ----- |
| [Messages API](https://platform.claude.com/docs/en/build-with-claude/working-with-messages) | Available | Claude Fable 5.2, Claude Mythos 5.2, Claude Fable 5.1, Claude Mythos 5.1, Claude Fable 5, Claude Opus 5.6, Claude Opus 5.5, Claude Opus 5, Claude Sonnet 5.6, Claude Sonnet 5.5, Claude Haiku 5.5 |

#### [Claude Platform on AWS](https://platform.claude.com/docs/en/build-with-claude/claude-platform-on-aws)

| API | Status | Models |
| ----- | ----- | ----- |
| [Messages API](https://platform.claude.com/docs/en/build-with-claude/working-with-messages) | Available | Claude Fable 5.2, Claude Fable 5.1, Claude Fable 5, Claude Opus 5.6, Claude Opus 5.5, Claude Opus 5, Claude Sonnet 5.6, Claude Sonnet 5.5, Claude Haiku 5.5 |
| [Managed Agents](https://platform.claude.com/docs/en/managed-agents/overview) | Beta | Claude Fable 5.2, Claude Fable 5.1, Claude Fable 5, Claude Opus 5.6, Claude Opus 5.5, Claude Opus 5, Claude Sonnet 5.6, Claude Sonnet 5.5, Claude Haiku 5.5 |

#### [Claude Models on Google Cloud (Anthropic managed)](https://platform.claude.com/docs/en/build-with-claude/claude-models-on-google-cloud/anthropic-managed), [Claude Models on Google Cloud (Google managed)](https://platform.claude.com/docs/en/build-with-claude/claude-models-on-google-cloud/google-managed), [Microsoft Foundry (hosted on Anthropic)](https://platform.claude.com/docs/en/build-with-claude/claude-in-microsoft-foundry)

| API | Status | Models |
| ----- | ----- | ----- |
| [Messages API](https://platform.claude.com/docs/en/build-with-claude/working-with-messages) | Available | Claude Fable 5.2, Claude Mythos 5.2, Claude Fable 5.1, Claude Mythos 5.1, Claude Fable 5, Claude Mythos 5, Claude Opus 5.6, Claude Opus 5.5, Claude Opus 5, Claude Sonnet 5.6, Claude Sonnet 5.5, Claude Haiku 5.5 |

#### [Microsoft Foundry (hosted on Azure)](https://platform.claude.com/docs/en/build-with-claude/claude-in-microsoft-foundry)

| API | Status | Models |
| ----- | ----- | ----- |
| [Messages API](https://platform.claude.com/docs/en/build-with-claude/working-with-messages) | Available | Claude Opus 5.5, Claude Opus 5, Claude Sonnet 5.6, Claude Sonnet 5.5, Claude Haiku 5.5 |