---
title: Fallback credit
url: https://platform.claude.com/docs/en/build-with-claude/fallback-credit
description: Retry a refused request on another model without paying to cache the conversation twice.
featureMetadata:
  status: beta
  betaHeader: fallback-credit-2026-07-01
  supportedModels:
    - claude-fable-5-2
    - claude-mythos-5-2
    - claude-fable-5-1
    - claude-mythos-5-1
    - claude-fable-5
    - claude-opus-5-6
    - claude-opus-5-5
    - claude-opus-5
    - claude-sonnet-5-6
    - claude-sonnet-5-5
  supportedPlatforms:
    Claude API: beta
    Amazon Bedrock:
      availability: beta
      note: On Claude Models on Google Cloud (Google managed) and Amazon Bedrock, the token is bound to your caller identity (there are no workspaces).
    Amazon Bedrock (bedrock-runtime):
      availability: beta
      note: On Claude Models on Google Cloud (Google managed) and Amazon Bedrock, the token is bound to your caller identity (there are no workspaces).
    Claude Platform on AWS: beta
    Claude Models on Google Cloud (Anthropic managed): beta
    Claude Models on Google Cloud (Google managed):
      availability: beta
      note: On Claude Models on Google Cloud (Google managed) and Amazon Bedrock, the token is bound to your caller identity (there are no workspaces).
    Microsoft Foundry: beta
---

> **Fallback credit is in beta:** Send the `fallback-credit-2026-07-01` beta on the first request and on the retry.

Let Claude Code add this to your project

```text
/claude-api redeem fallback credit in this project's refusal retries, as https://platform.claude.com/docs/en/build-with-claude/fallback-credit describes
```

Fallback credit lowers the cost of retrying a refused request on another model. The refusal returns a token, and a retry that sends it is billed as if the conversation had been on that model from the start. The token can also let the second model finish a partial answer.

## When to use fallback credit

Use fallback credit when you:

* Write your own retry after a refusal
* Cache long conversations or system prompts
* Want the second model to continue an answer instead of starting over

Use [server-side fallback](https://platform.claude.com/docs/en/build-with-claude/refusals-and-fallback/server-side-fallback) or [client-side fallback](https://platform.claude.com/docs/en/build-with-claude/refusals-and-fallback/client-side-fallback) when you don’t need custom logic. Both apply the credit for you. [Retry on another model](https://platform.claude.com/docs/en/build-with-claude/resumption-refusals#retry-on-another-model) when your requests use Resumable Messages. The resumption token gives the same credit.

Fallback credit is available only on the Messages API. With Managed Agents, handle the refused turn as [Refusals and fallback](https://platform.claude.com/docs/en/build-with-claude/refusals-and-fallback#managed-agents) describes.

## What fallback credit does

Each model has its own prompt cache. A retry on another model writes the conversation to that model’s cache, and writes cost more than reads. With the token, the part that the first model read from its cache is billed at the read price.

Suppose 100,000 tokens were cached, and the fallback model’s input price is $5 USD per million tokens. Caching them again costs $0.625 USD without the token and $0.05 USD with it. The refusal and the retry’s other tokens are billed as usual.

See [Availability](https://platform.claude.com/docs/en/build-with-claude/fallback-credit#feature-availability) for the supported models.

## Basic usage

Send the beta on both requests. On a [refusal that you want to retry](https://platform.claude.com/docs/en/build-with-claude/refusals-and-fallback/reference/categories#handling-by-category), send the same request to a [permitted fallback model](https://platform.claude.com/docs/en/build-with-claude/refusals-and-fallback/reference/fallback-models#permitted-fallback-models) within 5 minutes. Include the token from `stop_details`. [Some refusals have no token](https://platform.claude.com/docs/en/build-with-claude/fallback-credit/redemption#when-a-refusal-has-a-token). A retry without one can run and bill server tools again.

<CodeGroup exclude="shell">
  <CodeGroupItem language="cURL">
    This example needs more logic than a single shell command. Use the [Anthropic SDK](https://platform.claude.com/docs/en/cli-sdks-libraries/overview) to run it.
  </CodeGroupItem>

  <CodeGroupItem language="CLI">
    This example needs more logic than a single shell command. Use the [Anthropic SDK](https://platform.claude.com/docs/en/cli-sdks-libraries/overview) to run it.
  </CodeGroupItem>

  ```python Python
  client = anthropic.Anthropic()
  messages: list[BetaMessageParam] = [
      {"role": "user", "content": "How do I prevent buffer overflows in C?"}
  ]


  def send(
      model: str, messages: list[BetaMessageParam], token: str | None = None
  ) -> BetaMessage:
      return client.beta.messages.create(
          model=model,
          max_tokens=1024,
          cache_control={"type": "ephemeral"},
          messages=messages,
          fallback_credit_token=token or anthropic.omit,
          betas=["fallback-credit-2026-07-01"],
      )


  response = send("claude-opus-5-5", messages)
  details = response.stop_details
  if details and details.type == "refusal":
      token = details.fallback_credit_token
      response = send("claude-opus-4-8", messages, token)
  print(response.model)
  ```

  ```typescript TypeScript
  const client = new Anthropic();
  const request: Anthropic.Beta.MessageCreateParamsNonStreaming = {
    model: "claude-opus-5-5",
    max_tokens: 1024,
    cache_control: { type: "ephemeral" },
    messages: [{ role: "user", content: "How do I prevent buffer overflows in C?" }],
    betas: ["fallback-credit-2026-07-01"]
  };

  let response = await client.beta.messages.create(request);
  const details = response.stop_details;
  if (details?.type === "refusal") {
    response = await client.beta.messages.create({
      ...request,
      model: "claude-opus-4-8",
      fallback_credit_token: details.fallback_credit_token ?? undefined
    });
  }
  console.log(response.model);
  ```

  ```csharp C#
  AnthropicClient client = new();
  MessageCreateParams request = new()
  {
      Model = Model.ClaudeOpus5_5,
      MaxTokens = 1024,
      CacheControl = new BetaCacheControlEphemeral(),
      Messages =
      [
          new BetaUserMessageParam
          {
              Content = "How do I prevent buffer overflows in C?",
          },
      ],
      Betas = [AnthropicBeta.FallbackCredit2026_07_01],
  };

  var response = await client.Beta.Messages.Create(request);
  if (response.StopDetails is { } stop && stop.TryPickRefusal(out var details))
  {
      var retry = request with { Model = Model.ClaudeOpus4_8 };
      if (details.FallbackCreditToken is string token)
          retry = retry with { FallbackCreditToken = token };
      response = await client.Beta.Messages.Create(retry);
  }
  Console.WriteLine(response.Model.Raw());
  ```

  ```go Go
  ctx := context.Background()
  client := anthropic.NewClient()
  request := anthropic.BetaMessageNewParams{
  	Model:        anthropic.ModelClaudeOpus5_5,
  	MaxTokens:    1024,
  	CacheControl: anthropic.NewBetaCacheControlEphemeralParam(),
  	Messages: []anthropic.BetaMessageParam{
  		anthropic.NewBetaUserMessage(
  			anthropic.NewBetaTextBlock(
  				"How do I prevent buffer overflows in C?",
  			),
  		),
  	},
  	Betas: []anthropic.AnthropicBeta{
  		anthropic.AnthropicBetaFallbackCredit2026_07_01,
  	},
  }

  response, err := client.Beta.Messages.New(ctx, request)
  if err != nil {
  	log.Fatal(err)
  }
  if response.StopReason == anthropic.BetaStopReasonRefusal {
  	details := response.StopDetails
  	retry := request
  	retry.Model = anthropic.ModelClaudeOpus4_8
  	if token := details.FallbackCreditToken; token != "" {
  		retry.FallbackCreditToken.OfString = anthropic.String(token)
  	}
  	if response, err = client.Beta.Messages.New(ctx, retry); err != nil {
  		log.Fatal(err)
  	}
  }
  fmt.Println(response.Model)
  ```

  ```java Java
  AnthropicClient client = AnthropicOkHttpClient.fromEnv();
  MessageCreateParams request = MessageCreateParams.builder()
      .model(Model.CLAUDE_OPUS_5_5)
      .maxTokens(1024)
      .cacheControl(BetaCacheControlEphemeral.builder().build())
      .addUserMessage("How do I prevent buffer overflows in C?")
      .addBeta(AnthropicBeta.FALLBACK_CREDIT_2026_07_01)
      .build();

  BetaMessage response = client.beta().messages().create(request);
  if (response.stopDetails().flatMap(BetaStopDetails::refusal).orElse(null)
          instanceof BetaRefusalStopDetails details) {
      MessageCreateParams.Builder retry = request.toBuilder()
          .model(Model.CLAUDE_OPUS_4_8);
      details.fallbackCreditToken().ifPresent(retry::fallbackCreditToken);
      response = client.beta().messages().create(retry.build());
  }
  IO.println(response.model().asString());
  ```

  ```php PHP
  $client = new Client();
  $request = [
      'model' => Model::CLAUDE_OPUS_5_5,
      'maxTokens' => 1024,
      'cacheControl' => ['type' => 'ephemeral'],
      'messages' => [
          [
              'role' => 'user',
              'content' => 'How do I prevent buffer overflows in C?',
          ],
      ],
      'betas' => [AnthropicBeta::FALLBACK_CREDIT_2026_07_01],
  ];

  $response = $client->beta->messages->create(...$request);
  $details = $response->stopDetails;
  if ($details instanceof \Anthropic\Beta\Messages\BetaRefusalStopDetails) {
      $retry = [
          ...$request,
          'model' => Model::CLAUDE_OPUS_4_8,
          'fallbackCreditToken' => $details->fallbackCreditToken,
      ];
      $response = $client->beta->messages->create(...$retry);
  }
  echo $response->model, PHP_EOL;
  ```

  ```ruby Ruby
  client = Anthropic::Client.new
  request = {
    model: Anthropic::Model::CLAUDE_OPUS_5_5,
    max_tokens: 1024,
    cache_control: {type: :ephemeral},
    messages: [
      {role: "user", content: "How do I prevent buffer overflows in C?"}
    ],
    betas: [Anthropic::AnthropicBeta::FALLBACK_CREDIT_2026_07_01]
  }

  response = client.beta.messages.create(**request)
  details = response.stop_details
  if details.is_a?(Anthropic::Beta::BetaRefusalStopDetails)
    retry_request = request.merge(
      model: Anthropic::Model::CLAUDE_OPUS_4_8,
      fallback_credit_token: details.fallback_credit_token
    ).compact
    response = client.beta.messages.create(**retry_request)
  end
  puts response.model
  ```

  ```rust Rust
  let client = Client::from_env()?;
  let messages = client.beta().messages();
  let question = BetaMessageParam::user("How do I prevent buffer overflows in C?");
  let request = MessageCreateParams::builder()
      .model(Model::ClaudeOpus5_5)
      .max_tokens(1024)
      .messages([question])
      .cache_control(BetaCacheControlEphemeral::new())
      .add_beta(AnthropicBeta::FallbackCredit2026_07_01)
      .build();

  let mut response = messages.create(&request).await?;
  if let Some(BetaStopDetails::Refusal(details)) = &response.stop_details {
      let mut retry = request.model(Model::ClaudeOpus4_8);
      if let Some(token) = &details.fallback_credit_token {
          retry = retry.fallback_credit_token(token);
      }
      response = messages.create(retry).await?;
  }
  println!("{}", response.model);
  ```
</CodeGroup>

## Continue a partial response

When `fallback_has_prefill_claim` is `true`, add the refused `content` as one assistant message at the end. The fallback model continues from there, and server tools that already ran don’t run again. Leave out tool calls that have no result, then trim the trailing whitespace.

<CodeGroup exclude="shell">
  ```python Python
  client = anthropic.Anthropic()
  messages: list[BetaMessageParam] = [
      {"role": "user", "content": "How do I prevent buffer overflows in C?"}
  ]


  def send(
      model: str, messages: list[BetaMessageParam], token: str | None = None
  ) -> BetaMessage:
      return client.beta.messages.create(
          model=model,
          max_tokens=1024,
          cache_control={"type": "ephemeral"},
          messages=messages,
          fallback_credit_token=token or anthropic.omit,
          betas=["fallback-credit-2026-07-01"],
      )


  def continuation(content: list[BetaContentBlock]) -> BetaMessageParam:
      blocks = [block for block in content if block.type != "tool_use"]
      if blocks and blocks[-1].type == "text":
          blocks[-1] = blocks[-1].model_copy(update={"text": blocks[-1].text.rstrip()})
      return {"role": "assistant", "content": blocks}


  response = send("claude-opus-5-5", messages)
  details = response.stop_details
  if details and details.type == "refusal":
      token = details.fallback_credit_token
      if details.fallback_has_prefill_claim:
          messages = [*messages, continuation(response.content)]
      response = send("claude-opus-4-8", messages, token)
  print(response.model)
  ```

  ```typescript TypeScript
  const client = new Anthropic();
  const request: Anthropic.Beta.MessageCreateParamsNonStreaming = {
    model: "claude-opus-5-5",
    max_tokens: 1024,
    cache_control: { type: "ephemeral" },
    messages: [{ role: "user", content: "How do I prevent buffer overflows in C?" }],
    betas: ["fallback-credit-2026-07-01"]
  };

  function continuation(
    content: Anthropic.Beta.BetaContentBlock[]
  ): Anthropic.Beta.BetaMessageParam {
    const blocks = content.filter((block) => block.type !== "tool_use");
    const last = blocks.at(-1);
    if (last?.type === "text") {
      blocks[blocks.length - 1] = { ...last, text: last.text.trimEnd() };
    }
    return { role: "assistant", content: blocks };
  }

  let response = await client.beta.messages.create(request);
  const details = response.stop_details;
  if (details?.type === "refusal") {
    response = await client.beta.messages.create({
      ...request,
      model: "claude-opus-4-8",
      fallback_credit_token: details.fallback_credit_token ?? undefined,
      messages: details.fallback_has_prefill_claim
        ? [...request.messages, continuation(response.content)]
        : request.messages
    });
  }
  console.log(response.model);
  ```

  ```csharp C#
  AnthropicClient client = new();
  MessageCreateParams request = new()
  {
      Model = Model.ClaudeOpus5_5,
      MaxTokens = 1024,
      CacheControl = new BetaCacheControlEphemeral(),
      Messages =
      [
          new BetaUserMessageParam
          {
              Content = "How do I prevent buffer overflows in C?",
          },
      ],
      Betas = [AnthropicBeta.FallbackCredit2026_07_01],
  };

  static BetaMessageParam Continuation(BetaMessage refused)
  {
      var blocks = JsonArray.Create(refused.RawData["content"])!;
      blocks.RemoveAll(block => (string?)block?["type"] == "tool_use");
      if (blocks is [.., JsonObject last] && (string?)last["type"] == "text")
          last["text"] = ((string)last["text"]!).TrimEnd();
      return new BetaAssistantMessageParam
      {
          Content = new BetaMessageContentParam(
              JsonSerializer.SerializeToElement(blocks)),
      };
  }

  var response = await client.Beta.Messages.Create(request);
  if (response.StopDetails is { } stop && stop.TryPickRefusal(out var details))
  {
      var retry = request with { Model = Model.ClaudeOpus4_8 };
      if (details.FallbackCreditToken is string token)
          retry = retry with { FallbackCreditToken = token };
      if (details.FallbackHasPrefillClaim is true)
          retry = retry with
          {
              Messages = [.. request.Messages, Continuation(response)],
          };
      response = await client.Beta.Messages.Create(retry);
  }
  Console.WriteLine(response.Model.Raw());
  ```

  ```go Go
  func continuation(refused *anthropic.BetaMessage) anthropic.BetaMessageParam {
  	turn := refused.ToParam()
  	blocks := slices.DeleteFunc(turn.OfAssistant.Content,
  		func(block anthropic.BetaContentBlockParamUnion) bool {
  			return block.OfToolUse != nil
  		})
  	if len(blocks) > 0 {
  		if text := blocks[len(blocks)-1].OfText; text != nil {
  			text.Text = strings.TrimRightFunc(text.Text, unicode.IsSpace)
  		}
  	}
  	turn.OfAssistant.Content = blocks
  	return turn
  }

  func main() {
  	ctx := context.Background()
  	client := anthropic.NewClient()
  	request := anthropic.BetaMessageNewParams{
  		Model:        anthropic.ModelClaudeOpus5_5,
  		MaxTokens:    1024,
  		CacheControl: anthropic.NewBetaCacheControlEphemeralParam(),
  		Messages: []anthropic.BetaMessageParam{
  			anthropic.NewBetaUserMessage(
  				anthropic.NewBetaTextBlock(
  					"How do I prevent buffer overflows in C?",
  				),
  			),
  		},
  		Betas: []anthropic.AnthropicBeta{
  			anthropic.AnthropicBetaFallbackCredit2026_07_01,
  		},
  	}

  	response, err := client.Beta.Messages.New(ctx, request)
  	if err != nil {
  		log.Fatal(err)
  	}
  	if response.StopReason == anthropic.BetaStopReasonRefusal {
  		details := response.StopDetails
  		retry := request
  		retry.Model = anthropic.ModelClaudeOpus4_8
  		if token := details.FallbackCreditToken; token != "" {
  			retry.FallbackCreditToken.OfString = anthropic.String(token)
  		}
  		if details.FallbackHasPrefillClaim {
  			retry.Messages = append(
  				slices.Clone(request.Messages),
  				continuation(response),
  			)
  		}
  		if response, err = client.Beta.Messages.New(ctx, retry); err != nil {
  			log.Fatal(err)
  		}
  	}
  	fmt.Println(response.Model)
  }
  ```

  ```java Java
  List<BetaContentBlockParam> continuation(BetaMessage refused) {
      List<BetaContentBlockParam> blocks = new ArrayList<>(
          refused.content().stream()
              .filter(block -> !block.isToolUse())
              .map(BetaContentBlock::toParam)
              .toList());
      if (!blocks.isEmpty() && blocks.getLast().isText()) {
          var last = blocks.removeLast().asText();
          blocks.add(BetaContentBlockParam.ofText(
              last.toBuilder().text(last.text().stripTrailing()).build()));
      }
      return blocks;
  }

  void main() {
      AnthropicClient client = AnthropicOkHttpClient.fromEnv();
      MessageCreateParams request = MessageCreateParams.builder()
          .model(Model.CLAUDE_OPUS_5_5)
          .maxTokens(1024)
          .cacheControl(BetaCacheControlEphemeral.builder().build())
          .addUserMessage("How do I prevent buffer overflows in C?")
          .addBeta(AnthropicBeta.FALLBACK_CREDIT_2026_07_01)
          .build();

      BetaMessage response = client.beta().messages().create(request);
      if (response.stopDetails().flatMap(BetaStopDetails::refusal).orElse(null)
              instanceof BetaRefusalStopDetails details) {
          MessageCreateParams.Builder retry = request.toBuilder()
              .model(Model.CLAUDE_OPUS_4_8);
          details.fallbackCreditToken().ifPresent(retry::fallbackCreditToken);
          if (details.fallbackHasPrefillClaim().orElse(false)) {
              retry.addAssistantMessageOfContentBlockParams(
                  continuation(response));
          }
          response = client.beta().messages().create(retry.build());
      }
      IO.println(response.model().asString());
  }
  ```

  ```php PHP
  $client = new Client();
  $request = [
      'model' => Model::CLAUDE_OPUS_5_5,
      'maxTokens' => 1024,
      'cacheControl' => ['type' => 'ephemeral'],
      'messages' => [
          [
              'role' => 'user',
              'content' => 'How do I prevent buffer overflows in C?',
          ],
      ],
      'betas' => [AnthropicBeta::FALLBACK_CREDIT_2026_07_01],
  ];
  $continuation = function (BetaMessage $refused): BetaAssistantMessageParam {
      $blocks = array_values(array_filter(
          $refused->content,
          fn ($block) => !$block instanceof \Anthropic\Beta\Messages\BetaToolUseBlock,
      ));
      $last = end($blocks);
      if ($last instanceof \Anthropic\Beta\Messages\BetaTextBlock) {
          $blocks[count($blocks) - 1] = $last->withText(rtrim($last->text));
      }

      return BetaAssistantMessageParam::fromArray(['content' => $blocks]);
  };

  $response = $client->beta->messages->create(...$request);
  $details = $response->stopDetails;
  if ($details instanceof \Anthropic\Beta\Messages\BetaRefusalStopDetails) {
      $retry = [
          ...$request,
          'model' => Model::CLAUDE_OPUS_4_8,
          'fallbackCreditToken' => $details->fallbackCreditToken,
      ];
      if ($details->fallbackHasPrefillClaim) {
          $retry['messages'][] = $continuation($response);
      }
      $response = $client->beta->messages->create(...$retry);
  }
  echo $response->model, PHP_EOL;
  ```

  ```ruby Ruby
  client = Anthropic::Client.new
  request = {
    model: Anthropic::Model::CLAUDE_OPUS_5_5,
    max_tokens: 1024,
    cache_control: {type: :ephemeral},
    messages: [
      {role: "user", content: "How do I prevent buffer overflows in C?"}
    ],
    betas: [Anthropic::AnthropicBeta::FALLBACK_CREDIT_2026_07_01]
  }

  def continuation(content)
    blocks = content.map(&:to_h).reject { |block| block[:type] == :tool_use }
    last = blocks.last
    if last && last[:type] == :text
      blocks[-1] = last.merge(text: last[:text].rstrip)
    end
    {role: "assistant", content: blocks}
  end

  response = client.beta.messages.create(**request)
  details = response.stop_details
  if details.is_a?(Anthropic::Beta::BetaRefusalStopDetails)
    retry_request = request.merge(
      model: Anthropic::Model::CLAUDE_OPUS_4_8,
      fallback_credit_token: details.fallback_credit_token
    ).compact
    if details.fallback_has_prefill_claim
      retry_request[:messages] += [continuation(response.content)]
    end
    response = client.beta.messages.create(**retry_request)
  end
  puts response.model
  ```

  ```rust Rust
  fn continuation(refused: &BetaMessage) -> BetaMessage {
      let mut turn = refused.clone();
      turn.content
          .retain(|block| !matches!(block, BetaContentBlock::ToolUse(_)));
      if let Some(BetaContentBlock::Text(block)) = turn.content.last_mut() {
          block.text.truncate(block.text.trim_end().len());
      }
      turn
  }

  #[tokio::main]
  async fn main() -> anthropic::Result<()> {
      let client = Client::from_env()?;
      let messages = client.beta().messages();
      let question = BetaMessageParam::user("How do I prevent buffer overflows in C?");
      let request = MessageCreateParams::builder()
          .model(Model::ClaudeOpus5_5)
          .max_tokens(1024)
          .messages([question])
          .cache_control(BetaCacheControlEphemeral::new())
          .add_beta(AnthropicBeta::FallbackCredit2026_07_01)
          .build();

      let mut response = messages.create(&request).await?;
      if let Some(BetaStopDetails::Refusal(details)) = &response.stop_details {
          let mut retry = request.model(Model::ClaudeOpus4_8);
          if let Some(token) = &details.fallback_credit_token {
              retry = retry.fallback_credit_token(token);
          }
          if details.fallback_has_prefill_claim == Some(true) {
              retry = retry.add_message(continuation(&response));
          }
          response = messages.create(retry).await?;
      }
      println!("{}", response.model);
      Ok(())
  }
  ```
</CodeGroup>

## Check that the credit applied

Read `usage.fallback_credit` on the retry. When it’s `redeemed`, the credited tokens have moved from `cache_creation_input_tokens` to `cache_read_input_tokens`.

```json Response
{
  "usage": {
    "input_tokens": 32,
    "cache_creation_input_tokens": 0,
    "cache_read_input_tokens": 100000,
    "output_tokens": 264,
    "fallback_credit": { "status": { "type": "redeemed" } }
  }
}
```

## Serve the retry when the token fails

A token that fails returns a 400 error by default. To get the answer at the normal price instead, send `{"token": token, "mode": "best_effort"}` in place of the string. [Redemption modes](https://platform.claude.com/docs/en/build-with-claude/fallback-credit/redemption#redemption-modes) compares the two. To handle the error in your own code, follow [Recovering from a rejected fallback credit retry](https://platform.claude.com/docs/en/build-with-claude/refusals-and-fallback/examples/recovering-from-a-rejected-fallback-credit-retry).

## Considerations

* **Matching request:** The retry must repeat the prompt, tools, and thinking blocks exactly. [Fields that must match](https://platform.claude.com/docs/en/build-with-claude/fallback-credit/redemption#fields-that-must-match) lists what can change.
* **Server tools:** If server tools have run and `fallback_has_prefill_claim` is `true`, the token works only when you [continue the response](https://platform.claude.com/docs/en/build-with-claude/fallback-credit#continue-a-partial-response). Any retry that doesn’t continue the response can run and bill those tools again.
* **Cost:** The credit covers only what was read from the cache. [Fallback credit pricing](https://platform.claude.com/docs/en/build-with-claude/fallback-credit/pricing) has the details.
* **Conflicts:** The retry can’t set `fallbacks`, and [batch processing](https://platform.claude.com/docs/en/build-with-claude/batch-processing) neither returns nor redeems tokens.
* **Resumable Messages:** A request that turns on `resumption` can’t send `fallback_credit_token`, and its refusals return `null` in `fallback_credit_token` and `fallback_has_prefill_claim`.

## More on fallback credit

<CardGroup cols={2}>
  <Card title="Fallback credit pricing" icon="coins" href="https://platform.claude.com/docs/en/build-with-claude/fallback-credit/pricing">
    What the credit takes off a retry’s bill, and where the response shows it.
  </Card>

  <Card title="Fallback credit troubleshooting" icon="tool" href="https://platform.claude.com/docs/en/build-with-claude/fallback-credit/troubleshooting">
    Fixes for a missing token, a credit that didn’t apply, and each error that a retry can return.
  </Card>
</CardGroup>

## Reference

<CardGroup cols={2}>
  <Card title="Fallback credit redemption" icon="file" href="https://platform.claude.com/docs/en/build-with-claude/fallback-credit/redemption">
    When a refusal has a credit token, what a retry must match, and how each mode and platform handles it.
  </Card>
</CardGroup>

## Examples

<CardGroup cols={2}>
  <Card title="Recovering from a rejected fallback credit retry" icon="scales" href="https://platform.claude.com/docs/en/build-with-claude/refusals-and-fallback/examples/recovering-from-a-rejected-fallback-credit-retry">
    Step down through simpler retries when the API rejects a credit token, without running server tools twice.
  </Card>
</CardGroup>

## Related topics

<CardGroup cols={2}>
  <Card title="Prompt caching" icon="bolt" href="https://platform.claude.com/docs/en/build-with-claude/prompt-caching">
    Reuse the start of a prompt across requests, so that repeated content costs less and responses start sooner.
  </Card>
</CardGroup>

## Availability

Fallback credit is in beta on select models.

### API support

* **[Messages API](https://platform.claude.com/docs/en/build-with-claude/working-with-messages)**: Needed only when you write the retry yourself: send the `fallback-credit-2026-07-01` beta header and put the refusal’s `fallback_credit_token` on the retry.
* **[Managed Agents](https://platform.claude.com/docs/en/managed-agents/overview)**: Not available.

#### Claude API, [Claude Models on Google Cloud (Anthropic managed)](https://platform.claude.com/docs/en/build-with-claude/claude-models-on-google-cloud/anthropic-managed), [Microsoft Foundry (hosted on Anthropic)](https://platform.claude.com/docs/en/build-with-claude/claude-in-microsoft-foundry)

| API | Status | Models |
| ----- | ----- | ----- |
| [Messages API](https://platform.claude.com/docs/en/build-with-claude/working-with-messages) | Beta | [Claude Fable 5.2](https://platform.claude.com/docs/en/models/fable-5-2/overview), [Claude Mythos 5.2](https://platform.claude.com/docs/en/models/mythos-5-2/overview), [Claude Fable 5.1](https://platform.claude.com/docs/en/models/fable-5-1/overview), [Claude Mythos 5.1](https://platform.claude.com/docs/en/models/mythos-5-1/overview), [Claude Fable 5](https://platform.claude.com/docs/en/models/fable-5/overview), [Claude Opus 5.6](https://platform.claude.com/docs/en/models/opus-5-6/overview), [Claude Opus 5.5](https://platform.claude.com/docs/en/models/opus-5-5/overview), [Claude Opus 5](https://platform.claude.com/docs/en/models/opus-5/overview), [Claude Sonnet 5.6](https://platform.claude.com/docs/en/models/sonnet-5-6/overview), [Claude Sonnet 5.5](https://platform.claude.com/docs/en/models/sonnet-5-5/overview) |

#### [Amazon Bedrock](https://platform.claude.com/docs/en/build-with-claude/claude-in-amazon-bedrock)

| API | Status | Models |
| ----- | ----- | ----- |
| [Messages API](https://platform.claude.com/docs/en/build-with-claude/working-with-messages) | Beta<sup>1</sup> | Claude Fable 5.1, Claude Mythos 5.1, Claude Fable 5, Claude Opus 5.5, Claude Opus 5, Claude Sonnet 5.5 |

1. On Claude Models on Google Cloud (Google managed) and Amazon Bedrock, the token is bound to your caller identity (there are no workspaces).

#### [Amazon Bedrock (bedrock-runtime)](https://platform.claude.com/docs/en/build-with-claude/claude-on-amazon-bedrock-legacy)

| API | Status | Models |
| ----- | ----- | ----- |
| [Messages API](https://platform.claude.com/docs/en/build-with-claude/working-with-messages) | Beta<sup>1</sup> | Claude Fable 5.2, Claude Opus 5.6, Claude Sonnet 5.6 |

1. On Claude Models on Google Cloud (Google managed) and Amazon Bedrock, the token is bound to your caller identity (there are no workspaces).

#### [Claude Platform on AWS](https://platform.claude.com/docs/en/build-with-claude/claude-platform-on-aws)

| API | Status | Models |
| ----- | ----- | ----- |
| [Messages API](https://platform.claude.com/docs/en/build-with-claude/working-with-messages) | Beta | Claude Fable 5.2, Claude Fable 5.1, Claude Fable 5, Claude Opus 5.6, Claude Opus 5.5, Claude Opus 5, Claude Sonnet 5.6, Claude Sonnet 5.5 |

#### [Claude Models on Google Cloud (Google managed)](https://platform.claude.com/docs/en/build-with-claude/claude-models-on-google-cloud/google-managed)

| API | Status | Models |
| ----- | ----- | ----- |
| [Messages API](https://platform.claude.com/docs/en/build-with-claude/working-with-messages) | Beta<sup>1</sup> | Claude Fable 5.2, Claude Mythos 5.2, Claude Fable 5.1, Claude Mythos 5.1, Claude Fable 5, Claude Opus 5.6, Claude Opus 5.5, Claude Opus 5, Claude Sonnet 5.6, Claude Sonnet 5.5 |

1. On Claude Models on Google Cloud (Google managed) and Amazon Bedrock, the token is bound to your caller identity (there are no workspaces).

#### [Microsoft Foundry (hosted on Azure)](https://platform.claude.com/docs/en/build-with-claude/claude-in-microsoft-foundry)

| API | Status | Models |
| ----- | ----- | ----- |
| [Messages API](https://platform.claude.com/docs/en/build-with-claude/working-with-messages) | Beta | Claude Opus 5.5, Claude Opus 5, Claude Sonnet 5.6, Claude Sonnet 5.5 |

### Required beta headers

[Beta headers overview](https://platform.claude.com/docs/en/api/beta-headers)

Beta headers allow you to access experimental features and new model capabilities before they become part of the standard API.

| Header | Cloud platforms |
| ----- | ----- |
| `fallback-credit-2026-07-01` or `server-side-fallback-2026-07-01` or `fallback-credit-2026-06-01` or `server-side-fallback-2026-06-01` | Claude API, Claude Platform on AWS, Claude Models on Google Cloud (Anthropic managed), [Microsoft Foundry](https://platform.claude.com/docs/en/build-with-claude/claude-in-microsoft-foundry) |
| `fallback-credit-2026-07-01` or `fallback-credit-2026-06-01` | Amazon Bedrock, Amazon Bedrock (bedrock-runtime), Claude Models on Google Cloud (Google managed) |