---
title: Refusals and fallback with Resumable Messages
url: https://platform.claude.com/docs/en/build-with-claude/resumption-refusals
description: Look up how another model takes over a refused turn when the request enables Resumable Messages.
featureMetadata:
  status: beta
  betaHeader: resumption-2026-10-08
  supportedModels:
    - claude-fable-5-2
    - claude-mythos-5-2
    - claude-fable-5-1
    - claude-mythos-5-1
    - claude-fable-5
    - claude-mythos-5
    - claude-opus-5-6
    - claude-opus-5-5
    - claude-opus-5
    - claude-sonnet-5-6
    - claude-sonnet-5-5
    - claude-sonnet-5
    - claude-haiku-5-5
    - claude-opus-4-8
  supportedPlatforms:
    Claude API: beta
    Amazon Bedrock:
      availability: beta
      note: Not available in AWS GovCloud.
    Amazon Bedrock (bedrock-runtime):
      availability: beta
      note: Through InvokeModel only (not Converse). Not available in AWS GovCloud.
    Claude Platform on AWS: beta
    Claude Models on Google Cloud (Anthropic managed): beta
    Claude Models on Google Cloud (Google managed): beta
    Microsoft Foundry: beta
---

Suppose Claude writes half of a long report and then refuses to continue.

When Claude refuses a request that enables [Resumable Messages](https://platform.claude.com/docs/en/build-with-claude/resumption), another model might be able to take over the turn. The resumption token replaces the [fallback credit](https://platform.claude.com/docs/en/build-with-claude/fallback-credit) token and gives the same credit.

Follow this page at a `refusal` stop or when the request uses server-side fallback. Where this page and [Refusals and fallback](https://platform.claude.com/docs/en/build-with-claude/refusals-and-fallback) differ, follow this page.

Resumable Messages are in beta. This is a beta feature, provided under your agreement with Anthropic, such as the [Commercial Terms of Service](https://www.anthropic.com/legal/commercial-terms), and the Beta Services section of the [Service Specific Terms](https://www.anthropic.com/legal/service-specific-terms).

## Retry on another model

Don’t run tool calls from a refused response. `stop_details.resumption` says whether another model can take over the turn:

```json stop_details of a refusal
{
  "type": "refusal",
  "category": "cyber",
  "explanation": "This request was declined because it could enable cyber harm.",
  "resumption": { "type": "available_on_other_model", "token": "Er0BCkYIBxgC..." }
}
```

If the type is `available_on_other_model`, send the request again within 5 minutes with these changes:

1. Set `resumption.token` to the token.
2. Set `model` to a [model that a fallback credit retry allows](https://platform.claude.com/docs/en/build-with-claude/refusals-and-fallback/reference/fallback-models#permitted-fallback-models), and leave `fallbacks` out.
3. Choose what `messages` holds:

| `messages` | What the other model does |
| ----- | ----- |
| Ends in all the complete blocks of the turn, including those of the refused response | Takes over the turn. The response opens with a `fallback` block. Add the response’s `content` to the same `assistant` message, and follow [Fallback blocks](https://platform.claude.com/docs/en/build-with-claude/resumption-refusals#fallback-blocks). |
| Has none of them, or no block completed | Starts again, and server tools can run again. Discard those blocks, and send `container` as the first request of the turn did. |

These rules apply to both choices:

* The other model never sees the incomplete block, so remove it from your display.
* Apart from `resumption`, the request can also change the fields that a fallback credit retry can change. The “Can change” and “Can be removed, not added” rows of [Fields that must match](https://platform.claude.com/docs/en/build-with-claude/fallback-credit/redemption#fields-that-must-match) list them.
* On a message thread, send the full conversation in a new create request or without `thread`.

For the token’s limits and errors, see [Token lifetime, scope, and size](https://platform.claude.com/docs/en/build-with-claude/resumption-requests#token-lifetime-scope-and-size), [Message Batches](https://platform.claude.com/docs/en/build-with-claude/resumption-special-cases#message-batches), and [Resumable Messages errors](https://platform.claude.com/docs/en/build-with-claude/resumption-troubleshooting#errors).

If the type is `unavailable`, follow the first case that applies.

* If the category is `general_harms` or `reasoning_extraction`, the refusal never has a token. [Refusal categories](https://platform.claude.com/docs/en/build-with-claude/refusals-and-fallback/reference/categories#handling-by-category) says how to handle each.
* If the refused request [resumes a turn](https://platform.claude.com/docs/en/build-with-claude/resumption#resume-a-turn) paused at `max_tokens` or the [server timeout](https://platform.claude.com/docs/en/build-with-claude/resumption-requests#server-timeout), the refusal never has a token. Start the turn again.
* Otherwise, [continue without a token](https://platform.claude.com/docs/en/build-with-claude/resumption-troubleshooting#the-response-has-no-token).

Without a token, starting again on another model gets no fallback credit.

## Server-side fallback

When a request uses [server-side fallback](https://platform.claude.com/docs/en/build-with-claude/refusals-and-fallback/server-side-fallback) and enables Resumable Messages, these rules apply:

* The complete blocks of the model that refused stay in `content`. An incomplete block doesn’t, so remove it from your display.
* In a stream, leave out any block that closes with `incomplete: true`. The `fallback` block then takes that block’s `index`.
* A refusal inside a tool call can fall back.
* To resume a paused turn, keep `model` and `fallbacks` the same. The model that paused continues the turn, even if it’s the fallback model.
* A resuming request doesn’t fall back. If Claude refuses it, start the turn again. If the turn paused at `pause_turn`, you might be able to [retry on another model](https://platform.claude.com/docs/en/build-with-claude/resumption-refusals#retry-on-another-model) instead.
* A message thread doesn’t store a response from the fallback model. If that response pauses, resume with its token and the full conversation, as [Thread errors](https://platform.claude.com/docs/en/build-with-claude/resumption-special-cases#thread-errors) describes. When the turn ends, follow [Use fallbacks with a thread](https://platform.claude.com/docs/en/build-with-claude/message-threads#fallbacks).

After a fallback, follow [Fallback blocks](https://platform.claude.com/docs/en/build-with-claude/resumption-refusals#fallback-blocks).

## Fallback blocks

The other model sees text from the refused output only if a tool result comes after that text. It starts any other text again after the `fallback` block. Remove the earlier copy from your display, but not from `messages`.

Send every complete block back as you received it, and keep the `resumption-2026-10-08` beta header on later requests. The API skips each tool call with no result that comes before a `fallback` block in the same `assistant` message. Don’t run a skipped call.

## More on Resumable Messages

<CardGroup cols={3}>
  <Card title="Resumable Messages" icon="book" href="https://platform.claude.com/docs/en/build-with-claude/resumption">
    Decide whether to use Resumable Messages, and resume a turn.
  </Card>

  <Card title="Resumable Messages pricing" icon="coins" href="https://platform.claude.com/docs/en/build-with-claude/resumption-pricing">
    See how the requests of a turn are billed.
  </Card>

  <Card title="Resumable Messages troubleshooting" icon="tool" href="https://platform.claude.com/docs/en/build-with-claude/resumption-troubleshooting">
    Continue a turn that has no token, or fix a request that fails.
  </Card>
</CardGroup>

## More reference

<CardGroup cols={3}>
  <Card title="Resumable Messages requests and limits" icon="settings" href="https://platform.claude.com/docs/en/build-with-claude/resumption-requests">
    Fields that can change, token lifetime and size, and stops with no token.
  </Card>

  <Card title="Resumable Messages responses and streams" icon="code" href="https://platform.claude.com/docs/en/build-with-claude/resumption-responses">
    Response fields, stop reasons, and stream events.
  </Card>

  <Card title="Resumable Messages with other features" icon="link" href="https://platform.claude.com/docs/en/build-with-claude/resumption-special-cases">
    Rules for the SDK, tools, message threads, and the Message Batches API.
  </Card>
</CardGroup>