---
title: Resumable Messages
url: https://platform.claude.com/docs/en/build-with-claude/resumption
description: Continue a long response from where it stopped, with a resumption token.
featureMetadata:
  status: beta
  betaHeader: resumption-2026-10-08
  supportedModels:
    - claude-fable-5-2
    - claude-mythos-5-2
    - claude-fable-5-1
    - claude-mythos-5-1
    - claude-fable-5
    - claude-mythos-5
    - claude-opus-5-6
    - claude-opus-5-5
    - claude-opus-5
    - claude-sonnet-5-6
    - claude-sonnet-5-5
    - claude-sonnet-5
    - claude-haiku-5-5
    - claude-opus-4-8
  supportedPlatforms:
    Claude API: beta
    Amazon Bedrock:
      availability: beta
      note: Not available in AWS GovCloud.
    Amazon Bedrock (bedrock-runtime):
      availability: beta
      note: Through InvokeModel only (not Converse). Not available in AWS GovCloud.
    Claude Platform on AWS: beta
    Claude Models on Google Cloud (Anthropic managed): beta
    Claude Models on Google Cloud (Google managed): beta
    Microsoft Foundry: beta
---

Suppose you ask Claude for a 20,000-word guide, and the response reaches its length limit in the middle of a sentence. You want the rest of that guide, not a new one. Resumable Messages let one assistant turn span several requests. A long response can pause and finish in a later request, so Claude continues its work instead of starting again.

Resumable Messages are in beta. This is a beta feature, provided under your agreement with Anthropic, such as the [Commercial Terms of Service](https://www.anthropic.com/legal/commercial-terms), and the Beta Services section of the [Service Specific Terms](https://www.anthropic.com/legal/service-specific-terms).

## When to use Resumable Messages

Use Resumable Messages when you:

* Need more output in a turn than one request allows
* Need more time for a turn than one request allows
* Have long responses that stop in the middle of a sentence or a tool call

Resumable Messages are intended for long responses, and a short response might not get a resumption token. In that case, follow [The response has no token](https://platform.claude.com/docs/en/build-with-claude/resumption-troubleshooting#the-response-has-no-token) in Resumable Messages troubleshooting.

## How Resumable Messages work

When a response stops at `max_tokens`, at the [server timeout](https://platform.claude.com/docs/en/build-with-claude/resumption-requests#server-timeout), or with `pause_turn`, the API can pause the turn and return a resumption token. The client can send the complete blocks back with the token, and Claude continues from where it stopped.

![A turn pauses with a resumption token, and a second request continues it from where it stopped.](https://platform.claude.com/docs/images/resumable-messages-flow.svg)

A sequence between your application and the Claude API, in this order. 1. Your application sends a request that enables Resumable Messages: the anthropic-beta header resumption-2026-10-08, a user message, and resumption of type enabled. 2. The API pauses the turn and returns a resumption token. In this example, content holds a complete thinking block, and incomplete\_content holds an incomplete\_text item that you don't send back. The stop\_reason is max\_tokens. The field stop\_details.resumption has the type available and the token, which stands for the incomplete block. 3. Your application sends the same request with the complete blocks in an assistant message and the token in resumption. 4. Claude continues from where it stopped, and the text block arrives whole, with the output from before the pause and the new output. The stop\_reason end\_turn means that the turn is finished. If the turn pauses again, your application adds the new blocks and sends the new token, repeating steps 3 and 4. The result is one assistant turn from two requests: the thinking block from response 1 and the text block from response 2.

The API replays incomplete blocks when you resume, so you don’t send them back. A resuming request can pause too: a turn can take several resuming requests when the output is large compared to `max_tokens` or the server timeout.

## Resume automatically

The SDK can resume for you. Pass `BetaAutoResumeMiddleware` (typescript: `betaAutoResumeMiddleware()`; csharp: `BetaAutoResumeHandler`; go: `betaresumption.WithResumes()`; java: `BetaAutoResumeInterceptor`; rust: `beta_max_resumes()`) when you create the client, with a limit on the resuming requests of each turn. For requests through `client.beta.messages` (csharp, go: `client.Beta.Messages`; java, rust: `client.beta().messages()`; php: `$client->beta->messages`), the SDK enables Resumable Messages, sends the beta header, and returns the output of all the requests as one response. Its stream doesn’t repeat the output from before a pause. The API bills each of those requests. The points to check in [Resume a turn](https://platform.claude.com/docs/en/build-with-claude/resumption#resume-a-turn) apply too, and [SDK helpers](https://platform.claude.com/docs/en/build-with-claude/resumption-special-cases#sdk-helpers) lists the rules.

<CodeGroup exclude="shell:cURL, shell:CLI">
  ```python Python
  from anthropic import Anthropic, BetaAutoResumeMiddleware

  client = Anthropic(middleware=[BetaAutoResumeMiddleware(max_resumes=3)])

  with client.beta.messages.stream(
      model="claude-opus-5-6",
      max_tokens=32768,
      messages=[{"role": "user", "content": "Write a 20,000-word guide to SQL indexes."}],
  ) as stream:
      response = stream.get_final_message()

  print(response.stop_details)
  ```

  ```typescript TypeScript
  import { betaAutoResumeMiddleware } from "@anthropic-ai/sdk";

  const client = new Anthropic({
    middleware: [betaAutoResumeMiddleware({ maxResumes: 3 })]
  });

  const stream = client.beta.messages.stream({
    model: "claude-opus-5-6",
    max_tokens: 32768,
    messages: [{ role: "user", content: "Write a 20,000-word guide to SQL indexes." }]
  });

  const response = await stream.finalMessage();
  console.log(response.stop_details);
  ```

  ```csharp C#
  using Anthropic.Helpers;
  using Anthropic.Models.Beta.Messages;
  using Model = Anthropic.Models.Messages.Model;

  AnthropicClient client = new() { Handlers = [new BetaAutoResumeHandler(maxResumes: 3)] };

  var stream = client.Beta.Messages.CreateStreaming(
      new MessageCreateParams
      {
          Model = Model.ClaudeOpus5_6,
          MaxTokens = 32768,
          Messages =
          [
              new BetaUserMessageParam { Content = "Write a 20,000-word guide to SQL indexes." },
          ],
      }
  );

  var response = await stream.Aggregate();
  Console.WriteLine(response.StopDetails);
  ```

  ```go Go
  import (
  	// ...
  	"github.com/anthropics/anthropic-sdk-go/v2/lib/betaresumption"
  )

  func main() {
  	client := anthropic.NewClient(betaresumption.WithResumes(3))
  	ctx := context.Background()

  	stream := client.Beta.Messages.NewStreaming(ctx, anthropic.BetaMessageNewParams{
  		Model:     anthropic.ModelClaudeOpus5_6,
  		MaxTokens: 32768,
  		Messages: []anthropic.BetaMessageParam{
  			anthropic.NewBetaUserMessage(anthropic.NewBetaTextBlock("Write a 20,000-word guide to SQL indexes.")),
  		},
  	})

  	response := anthropic.BetaMessage{}
  	for stream.Next() {
  		if err := response.Accumulate(stream.Current()); err != nil {
  			log.Fatal(err)
  		}
  	}
  	if err := stream.Err(); err != nil {
  		log.Fatal(err)
  	}

  	fmt.Println(response.StopDetails.RawJSON())
  }
  ```

  ```java Java
  import com.anthropic.helpers.BetaAutoResumeInterceptor;
  import com.anthropic.helpers.BetaMessageAccumulator;
  import com.anthropic.models.beta.messages.MessageCreateParams;

  void main() {
      var client = AnthropicOkHttpClient.builder()
          .fromEnv()
          .addInterceptor(BetaAutoResumeInterceptor.builder().maxResumes(3).build())
          .build();

      var request = MessageCreateParams.builder()
          .model(Model.CLAUDE_OPUS_5_6)
          .maxTokens(32768)
          .addUserMessage("Write a 20,000-word guide to SQL indexes.")
          .build();

      var accumulator = BetaMessageAccumulator.create();
      try (var stream = client.beta().messages().createStreaming(request)) {
          stream.stream().forEach(accumulator::accumulate);
      }

      accumulator.message().stopDetails().ifPresent(IO::println);
  }
  ```

  ```php PHP
  use Anthropic\Lib\Middleware\BetaAutoResumeMiddleware;
  use Anthropic\Lib\Streaming\MessageAccumulator;

  $client = new Client(
      requestOptions: ['middleware' => [new BetaAutoResumeMiddleware(maxResumes: 3)]],
  );

  $stream = $client->beta->messages->createStream(
      maxTokens: 32768,
      messages: [['role' => 'user', 'content' => 'Write a 20,000-word guide to SQL indexes.']],
      model: Model::CLAUDE_OPUS_5_6,
  );

  $accumulator = MessageAccumulator::forBetaMessages();
  foreach ($stream as $event) {
      $accumulator->accumulate($event);
  }

  echo json_encode($accumulator->message()->stopDetails), PHP_EOL;
  ```

  ```ruby Ruby
  client = Anthropic::Client.new(
    middleware: [Anthropic::BetaAutoResumeMiddleware.new(max_resumes: 3)]
  )

  response = client.beta.messages.stream(
    model: Anthropic::Model::CLAUDE_OPUS_5_6,
    max_tokens: 32768,
    messages: [{ role: "user", content: "Write a 20,000-word guide to SQL indexes." }]
  ).accumulated_message

  puts response.stop_details
  ```

  ```rust Rust
  use anthropic::types::beta::messages::{BetaMessageParam, MessageCreateParams};
  use anthropic::types::messages::Model;

  let client = anthropic::ClientBuilder::from_env()
      .beta_max_resumes(3)
      .build()?;

  let question = BetaMessageParam::user("Write a 20,000-word guide to SQL indexes.");
  let params = MessageCreateParams::builder()
      .model(Model::ClaudeOpus5_6)
      .max_tokens(32_768)
      .add_message(question)
      .build();

  let call = client.beta().messages().create_stream(params);
  let response = call.accumulate().await?.final_message().await?;
  println!("{:?}", response.stop_details);
  ```
</CodeGroup>

The response can be unfinished if the turn reaches your limit or gets no token. Check it as [Handle the last response](https://platform.claude.com/docs/en/build-with-claude/resumption#handle-the-last-response) describes.

## Resume a turn

Without automatic resuming, send a request that enables Resumable Messages, then send back the token of each paused response until the turn ends. Check these points first, even if the SDK resumes for you:

* **Credentials:** On the Claude API, sign in with the CLI, as [Interactive sign-in](https://platform.claude.com/docs/en/cli-sdks-libraries/cli/authentication#interactive-login) describes. The requests on this page [take their access token from that sign-in](https://platform.claude.com/docs/en/cli-sdks-libraries/cli/scripting#authenticate-curl-requests-with-cli-credentials). [Authentication](https://platform.claude.com/docs/en/manage-claude/authentication) lists other credentials.
* **Cloud platforms:** On a cloud platform, use that platform’s credentials, and read [Cloud platforms](https://platform.claude.com/docs/en/build-with-claude/resumption-requests#cloud-platforms) first. Some of its rules prevent a lost token or a higher cost.
* **SDK:** The SDK can [resume automatically](https://platform.claude.com/docs/en/build-with-claude/resumption#resume-automatically). If you use the SDK, read [SDK helpers](https://platform.claude.com/docs/en/build-with-claude/resumption-special-cases#sdk-helpers) first.
* **Client timeout:** If your client limits the time of a whole request, set that timeout to the [server timeout](https://platform.claude.com/docs/en/build-with-claude/resumption-requests#server-timeout) or higher, so that it waits for the response.

### Send the first request

Send the `resumption-2026-10-08` [beta header](https://platform.claude.com/docs/en/api/beta-headers) and `"resumption": {"type": "enabled"}`, with no token. Stream each request, as you do other [long requests](https://platform.claude.com/docs/en/api/errors#long-requests). Build each response from its [stream events](https://platform.claude.com/docs/en/build-with-claude/resumption-responses#stream-events), and leave a block out of `content` if it closes with `incomplete: true`. With the SDK, read the [final message](https://platform.claude.com/docs/en/build-with-claude/streaming#get-the-final-message-without-handling-events) instead. It has the same fields as a response without streaming.

<CodeGroup>
  ```bash cURL
  # The API returns the stream events. The token is in the message_delta event.
  curl https://api.anthropic.com/v1/messages \
    -H "Authorization: Bearer $(ant auth print-credentials --access-token)" \
    -H "anthropic-version: 2026-10-21" \
    -H "anthropic-beta: resumption-2026-10-08" \
    -H "content-type: application/json" \
    -d '{
      "model": "claude-opus-5-6",
      "max_tokens": 32768,
      "stream": true,
      "messages": [
        {"role": "user", "content": "Write a 20,000-word guide to SQL indexes."}
      ],
      "resumption": {"type": "enabled"}
    }'
  ```

  ```bash CLI
  # The CLI prints the stream events. The token is in the message_delta event.
  ant beta:messages create \
    --beta resumption-2026-10-08 \
    --stream \
    --model claude-opus-5-6 \
    --max-tokens 32768 \
    --message '{role: user, content: "Write a 20,000-word guide to SQL indexes."}' \
    --resumption '{type: enabled}'
  ```

  ```python Python
  client = anthropic.Anthropic()

  with client.beta.messages.stream(
      model="claude-opus-5-6",
      max_tokens=32768,
      messages=[{"role": "user", "content": "Write a 20,000-word guide to SQL indexes."}],
      resumption={"type": "enabled"},
      betas=["resumption-2026-10-08"],
  ) as stream:
      response = stream.get_final_message()

  print(response.stop_details)
  ```

  ```typescript TypeScript
  const client = new Anthropic();

  const stream = client.beta.messages.stream({
    model: "claude-opus-5-6",
    max_tokens: 32768,
    messages: [{ role: "user", content: "Write a 20,000-word guide to SQL indexes." }],
    resumption: { type: "enabled" },
    betas: ["resumption-2026-10-08"]
  });

  const response = await stream.finalMessage();
  console.log(response.stop_details);
  ```

  ```csharp C#
  using Anthropic.Models.Beta;
  using Anthropic.Models.Beta.Messages;
  using Model = Anthropic.Models.Messages.Model;

  AnthropicClient client = new();

  var stream = client.Beta.Messages.CreateStreaming(
      new MessageCreateParams
      {
          Model = Model.ClaudeOpus5_6,
          MaxTokens = 32768,
          Messages =
          [
              new BetaUserMessageParam { Content = "Write a 20,000-word guide to SQL indexes." },
          ],
          Resumption = new BetaResumptionEnabled(),
          Betas = [AnthropicBeta.Resumption2026_10_08],
      }
  );

  var response = await stream.Aggregate();
  Console.WriteLine(response.StopDetails);
  ```

  ```go Go
  client := anthropic.NewClient()
  ctx := context.Background()

  stream := client.Beta.Messages.NewStreaming(ctx, anthropic.BetaMessageNewParams{
  	Model:     anthropic.ModelClaudeOpus5_6,
  	MaxTokens: 32768,
  	Messages: []anthropic.BetaMessageParam{
  		anthropic.NewBetaUserMessage(anthropic.NewBetaTextBlock("Write a 20,000-word guide to SQL indexes.")),
  	},
  	Resumption: anthropic.BetaResumptionParamUnion{
  		OfEnabled: &anthropic.BetaResumptionEnabledParam{},
  	},
  	Betas: []anthropic.AnthropicBeta{anthropic.AnthropicBetaResumption2026_10_08},
  })

  response := anthropic.BetaMessage{}
  for stream.Next() {
  	if err := response.Accumulate(stream.Current()); err != nil {
  		log.Fatal(err)
  	}
  }
  if err := stream.Err(); err != nil {
  	log.Fatal(err)
  }

  fmt.Println(response.StopDetails.RawJSON())
  ```

  ```java Java
  import com.anthropic.helpers.BetaMessageAccumulator;
  import com.anthropic.models.beta.AnthropicBeta;
  import com.anthropic.models.beta.messages.BetaResumptionEnabled;
  import com.anthropic.models.beta.messages.MessageCreateParams;

  void main() {
      var client = AnthropicOkHttpClient.fromEnv();

      var request = MessageCreateParams.builder()
          .model(Model.CLAUDE_OPUS_5_6)
          .maxTokens(32768)
          .addUserMessage("Write a 20,000-word guide to SQL indexes.")
          .resumption(BetaResumptionEnabled.builder().build())
          .addBeta(AnthropicBeta.RESUMPTION_2026_10_08)
          .build();

      var accumulator = BetaMessageAccumulator.create();
      try (var stream = client.beta().messages().createStreaming(request)) {
          stream.stream().forEach(accumulator::accumulate);
      }

      accumulator.message().stopDetails().ifPresent(IO::println);
  }
  ```

  ```php PHP
  use Anthropic\Beta\AnthropicBeta;
  use Anthropic\Beta\Messages\BetaResumptionEnabled;
  use Anthropic\Lib\Streaming\MessageAccumulator;

  $client = new Client();

  $stream = $client->beta->messages->createStream(
      maxTokens: 32768,
      messages: [['role' => 'user', 'content' => 'Write a 20,000-word guide to SQL indexes.']],
      model: Model::CLAUDE_OPUS_5_6,
      resumption: BetaResumptionEnabled::with(),
      betas: [AnthropicBeta::RESUMPTION_2026_10_08],
  );

  $accumulator = MessageAccumulator::forBetaMessages();
  foreach ($stream as $event) {
      $accumulator->accumulate($event);
  }

  echo json_encode($accumulator->message()->stopDetails), PHP_EOL;
  ```

  ```ruby Ruby
  client = Anthropic::Client.new

  response = client.beta.messages.stream(
    model: Anthropic::Model::CLAUDE_OPUS_5_6,
    max_tokens: 32768,
    messages: [{ role: "user", content: "Write a 20,000-word guide to SQL indexes." }],
    resumption: { type: :enabled },
    betas: [Anthropic::AnthropicBeta::RESUMPTION_2026_10_08]
  ).accumulated_message

  puts response.stop_details
  ```

  ```rust Rust
  use anthropic::types::beta::AnthropicBeta;
  use anthropic::types::beta::messages::{
      BetaMessageParam, BetaResumptionParam, MessageCreateParams,
  };
  use anthropic::types::messages::Model;

  let client = anthropic::Client::from_env()?;

  let question = BetaMessageParam::user("Write a 20,000-word guide to SQL indexes.");
  let params = MessageCreateParams::builder()
      .model(Model::ClaudeOpus5_6)
      .max_tokens(32_768)
      .add_message(question)
      .resumption(BetaResumptionParam::enabled())
      .add_beta(AnthropicBeta::Resumption2026_10_08)
      .build();

  let call = client.beta().messages().create_stream(params);
  let response = call.accumulate().await?.final_message().await?;
  println!("{:?}", response.stop_details);
  ```
</CodeGroup>

In this example, the response completes a [`thinking` block](https://platform.claude.com/docs/en/build-with-claude/thinking), then reaches `max_tokens` inside a `text` block. Without streaming, the response looks like this:

```json Paused response
{
  "id": "msg_01XFDUDYJgAACzvnptvVoYEL",
  "type": "message",
  "role": "assistant",
  "content": [{ "type": "thinking", "thinking": "", "signature": "EqQBCgIYAhIM..." }],
  "incomplete_content": [{ "type": "incomplete_text", "text": "An ind", "citations": null }],
  "stop_reason": "max_tokens",
  "stop_details": {
    "type": "max_tokens",
    "resumption": { "type": "available", "token": "Er0BCkYIBxgC..." }
  }
}
```

`content` holds the complete blocks, and `stop_details.resumption` holds the token. `incomplete_content` is for information only, so don’t send its items back in `messages`. [Response fields](https://platform.claude.com/docs/en/build-with-claude/resumption-responses#response-fields) describes each field.

### Send the token back

The API bills each request that it serves, retries included, so [set a budget for the turn](https://platform.claude.com/docs/en/build-with-claude/resumption-pricing#controlling-spend). While `stop_details.resumption` has the type `available`, repeat these steps:

1. Add the response’s `content` to one `assistant` message at the end of `messages`. Use the same message for every response of the turn. If no block of the paused turn is complete, leave `messages` as it is. Send a complete `tool_use` block back without a `tool_result`, as [Client tools](https://platform.claude.com/docs/en/build-with-claude/resumption-special-cases#client-tools) describes.
2. Set `resumption.token` to the token of that response. If a response returned a `container`, [send the container ID](https://platform.claude.com/docs/en/build-with-claude/resumption-special-cases#server-tools) too.
3. Send the request again. Change only the [fields that can change](https://platform.claude.com/docs/en/build-with-claude/resumption-requests#fields-that-can-change).

If the request fails, see [Resumable Messages troubleshooting](https://platform.claude.com/docs/en/build-with-claude/resumption-troubleshooting). A retry can run server tools again.

This example resumes the turn once. To resume again, add the new blocks to the same `assistant` message and use the new token. Where the example shows blocks and a token, use those of your paused response:

<CodeGroup>
  ```bash cURL
  # The API returns the stream events. The token is in the message_delta event.
  curl https://api.anthropic.com/v1/messages \
    -H "Authorization: Bearer $(ant auth print-credentials --access-token)" \
    -H "anthropic-version: 2026-10-21" \
    -H "anthropic-beta: resumption-2026-10-08" \
    -H "content-type: application/json" \
    -d '{
      "model": "claude-opus-5-6",
      "max_tokens": 32768,
      "stream": true,
      "messages": [
        {"role": "user", "content": "Write a 20,000-word guide to SQL indexes."},
        {
          "role": "assistant",
          "content": [
            {"type": "thinking", "thinking": "", "signature": "EqQBCgIYAhIM..."}
          ]
        }
      ],
      "resumption": {"type": "enabled", "token": "Er0BCkYIBxgC..."}
    }'
  ```

  ```bash CLI
  # The CLI prints the stream events. The token is in the message_delta event.
  ant beta:messages create --beta resumption-2026-10-08 --stream <<'YAML'
  model: claude-opus-5-6
  max_tokens: 32768
  messages:
    - role: user
      content: Write a 20,000-word guide to SQL indexes.
    - role: assistant
      content:
        - type: thinking
          thinking: ""
          signature: EqQBCgIYAhIM...
  resumption:
    type: enabled
    token: Er0BCkYIBxgC...
  YAML
  ```

  ```python Python
  from anthropic.types.beta import BetaMessageParam

  client = anthropic.Anthropic()

  messages: list[BetaMessageParam] = [
      {"role": "user", "content": "Write a 20,000-word guide to SQL indexes."}
  ]

  with client.beta.messages.stream(
      model="claude-opus-5-6",
      max_tokens=32768,
      messages=messages,
      resumption={"type": "enabled"},
      betas=["resumption-2026-10-08"],
  ) as stream:
      paused = stream.get_final_message()

  resumption = None
  if details := paused.stop_details:
      match details.type:
          case "max_tokens" | "server_timeout" | "pause_turn":
              resumption = details.resumption

  if resumption and resumption.type == "available":
      # Add the complete blocks, if any
      if paused.content:
          messages.append({"role": "assistant", "content": paused.content})

      # Send the same request with the token
      with client.beta.messages.stream(
          model="claude-opus-5-6",
          max_tokens=32768,
          messages=messages,
          resumption={"type": "enabled", "token": resumption.token},
          betas=["resumption-2026-10-08"],
      ) as stream:
          resumed = stream.get_final_message()
      print(resumed.stop_details)
  ```

  ```typescript TypeScript
  const client = new Anthropic();

  const request: Anthropic.Beta.MessageCreateParams = {
    model: "claude-opus-5-6",
    max_tokens: 32768,
    messages: [{ role: "user", content: "Write a 20,000-word guide to SQL indexes." }],
    resumption: { type: "enabled" },
    betas: ["resumption-2026-10-08"]
  };

  const paused = await client.beta.messages.stream(request).finalMessage();

  let token: string | undefined;
  switch (paused.stop_details?.type) {
    case "max_tokens":
    case "server_timeout":
    case "pause_turn":
      if (paused.stop_details.resumption?.type === "available") {
        token = paused.stop_details.resumption.token;
      }
  }

  if (token) {
    // Add the complete blocks, if any
    if (paused.content.length > 0) {
      request.messages.push({ role: "assistant", content: paused.content });
    }

    // Send the same request with the token
    const resumed = await client.beta.messages
      .stream({ ...request, resumption: { type: "enabled", token } })
      .finalMessage();
    console.log(resumed.stop_details);
  }
  ```

  ```csharp C#
  using Anthropic.Models.Beta;
  using Anthropic.Models.Beta.Messages;
  using Model = Anthropic.Models.Messages.Model;

  AnthropicClient client = new();

  var request = new MessageCreateParams
  {
      Model = Model.ClaudeOpus5_6,
      MaxTokens = 32768,
      Messages =
      [
          new BetaUserMessageParam { Content = "Write a 20,000-word guide to SQL indexes." },
      ],
      Resumption = new BetaResumptionEnabled(),
      Betas = [AnthropicBeta.Resumption2026_10_08],
  };

  var paused = await client.Beta.Messages.CreateStreaming(request).Aggregate();

  var resumption = paused.StopDetails?.Value switch
  {
      BetaMaxTokensStopDetails details => details.Resumption,
      BetaServerTimeoutStopDetails details => details.Resumption,
      BetaPauseStopDetails details => details.Resumption,
      _ => null,
  };

  if (resumption?.Value is BetaResumptionAvailable available)
  {
      // Add the complete blocks, if any
      List<BetaMessageParam> messages = [.. request.Messages];
      if (paused.Content.Count > 0)
      {
          messages.Add(
              new BetaAssistantMessageParam
              {
                  Content = paused.Content
                      .Select(block => new BetaContentBlockParam(block.Json))
                      .ToList(),
              }
          );
      }

      // Send the same request with the token
      var stream = client.Beta.Messages.CreateStreaming(
          request with
          {
              Messages = messages,
              Resumption = new BetaResumptionEnabled { Token = available.Token },
          }
      );
      var resumed = await stream.Aggregate();
      Console.WriteLine(resumed.StopDetails);
  }
  ```

  ```go Go
  func streamMessage(ctx context.Context, client anthropic.Client, request anthropic.BetaMessageNewParams) anthropic.BetaMessage {
  	stream := client.Beta.Messages.NewStreaming(ctx, request)
  	message := anthropic.BetaMessage{}
  	for stream.Next() {
  		if err := message.Accumulate(stream.Current()); err != nil {
  			log.Fatal(err)
  		}
  	}
  	if err := stream.Err(); err != nil {
  		log.Fatal(err)
  	}
  	return message
  }

  func main() {
  	client := anthropic.NewClient()
  	ctx := context.Background()

  	request := anthropic.BetaMessageNewParams{
  		Model:     anthropic.ModelClaudeOpus5_6,
  		MaxTokens: 32768,
  		Messages: []anthropic.BetaMessageParam{
  			anthropic.NewBetaUserMessage(anthropic.NewBetaTextBlock("Write a 20,000-word guide to SQL indexes.")),
  		},
  		Resumption: anthropic.BetaResumptionParamUnion{
  			OfEnabled: &anthropic.BetaResumptionEnabledParam{},
  		},
  		Betas: []anthropic.AnthropicBeta{anthropic.AnthropicBetaResumption2026_10_08},
  	}

  	paused := streamMessage(ctx, client, request)

  	var resumption anthropic.BetaStopDetailsResumptionUnion
  	switch details := paused.StopDetails.AsAny().(type) {
  	case anthropic.BetaMaxTokensStopDetails:
  		resumption = details.Resumption
  	case anthropic.BetaServerTimeoutStopDetails:
  		resumption = details.Resumption
  	case anthropic.BetaPauseStopDetails:
  		resumption = details.Resumption
  	}

  	if available, ok := resumption.AsAny().(anthropic.BetaResumptionAvailable); ok {
  		// Add the complete blocks, if any
  		if len(paused.Content) > 0 {
  			request.Messages = append(request.Messages, paused.ToParam())
  		}

  		// Send the same request with the token
  		request.Resumption.OfEnabled.Token = anthropic.String(available.Token)
  		resumed := streamMessage(ctx, client, request)
  		fmt.Println(resumed.StopDetails.RawJSON())
  	}
  }
  ```

  ```java Java
  import com.anthropic.client.AnthropicClient;
  import com.anthropic.helpers.BetaMessageAccumulator;
  import com.anthropic.models.beta.AnthropicBeta;
  import com.anthropic.models.beta.messages.BetaMessage;
  import com.anthropic.models.beta.messages.BetaResumptionEnabled;
  import com.anthropic.models.beta.messages.BetaStopDetailsResumption;
  import com.anthropic.models.beta.messages.MessageCreateParams;

  BetaMessage streamMessage(AnthropicClient client, MessageCreateParams request) {
      var accumulator = BetaMessageAccumulator.create();
      try (var stream = client.beta().messages().createStreaming(request)) {
          stream.stream().forEach(accumulator::accumulate);
      }
      return accumulator.message();
  }

  void main() {
      var client = AnthropicOkHttpClient.fromEnv();

      var request = MessageCreateParams.builder()
          .model(Model.CLAUDE_OPUS_5_6)
          .maxTokens(32768)
          .addUserMessage("Write a 20,000-word guide to SQL indexes.")
          .resumption(BetaResumptionEnabled.builder().build())
          .addBeta(AnthropicBeta.RESUMPTION_2026_10_08)
          .build();

      var paused = streamMessage(client, request);

      paused.stopDetails()
          .map(details -> switch (details.type().value()) {
              case MAX_TOKENS -> details.asMaxTokens().resumption();
              case SERVER_TIMEOUT -> details.asServerTimeout().resumption();
              case PAUSE_TURN -> details.asPauseTurn().resumption();
              default -> null;
          })
          .flatMap(BetaStopDetailsResumption::available)
          .ifPresent(available -> {
              // Add the complete blocks, if any
              var resumingRequest = request.toBuilder();
              if (!paused.content().isEmpty()) {
                  resumingRequest.addMessage(paused);
              }

              // Send the same request with the token
              resumingRequest.resumption(BetaResumptionEnabled.builder()
                  .token(available.token())
                  .build());
              var resumed = streamMessage(client, resumingRequest.build());
              resumed.stopDetails().ifPresent(IO::println);
          });
  }
  ```

  ```php PHP
  use Anthropic\Beta\AnthropicBeta;
  use Anthropic\Beta\Messages\BetaMaxTokensStopDetails;
  use Anthropic\Beta\Messages\BetaMessage;
  use Anthropic\Beta\Messages\BetaPauseStopDetails;
  use Anthropic\Beta\Messages\BetaResumptionAvailable;
  use Anthropic\Beta\Messages\BetaResumptionEnabled;
  use Anthropic\Beta\Messages\BetaServerTimeoutStopDetails;
  use Anthropic\Lib\Streaming\MessageAccumulator;

  function finalMessage(iterable $stream): BetaMessage
  {
      $accumulator = MessageAccumulator::forBetaMessages();
      foreach ($stream as $event) {
          $accumulator->accumulate($event);
      }

      return $accumulator->message();
  }

  $client = new Client();

  $messages = [['role' => 'user', 'content' => 'Write a 20,000-word guide to SQL indexes.']];

  $paused = finalMessage($client->beta->messages->createStream(
      maxTokens: 32768,
      messages: $messages,
      model: Model::CLAUDE_OPUS_5_6,
      resumption: BetaResumptionEnabled::with(),
      betas: [AnthropicBeta::RESUMPTION_2026_10_08],
  ));

  $details = $paused->stopDetails;
  $resumption = match (true) {
      $details instanceof BetaMaxTokensStopDetails,
      $details instanceof BetaServerTimeoutStopDetails,
      $details instanceof BetaPauseStopDetails => $details->resumption ?? null,
      default => null,
  };

  if ($resumption instanceof BetaResumptionAvailable) {
      // Add the complete blocks, if any
      if ($paused->content !== []) {
          $messages[] = ['role' => 'assistant', 'content' => $paused->content];
      }

      // Send the same request with the token
      $resumed = finalMessage($client->beta->messages->createStream(
          maxTokens: 32768,
          messages: $messages,
          model: Model::CLAUDE_OPUS_5_6,
          resumption: BetaResumptionEnabled::with(token: $resumption->token),
          betas: [AnthropicBeta::RESUMPTION_2026_10_08],
      ));
      echo json_encode($resumed->stopDetails), PHP_EOL;
  }
  ```

  ```ruby Ruby
  client = Anthropic::Client.new

  request = {
    model: Anthropic::Model::CLAUDE_OPUS_5_6,
    max_tokens: 32768,
    messages: [{ role: "user", content: "Write a 20,000-word guide to SQL indexes." }],
    resumption: { type: :enabled },
    betas: [Anthropic::AnthropicBeta::RESUMPTION_2026_10_08]
  }

  paused = client.beta.messages.stream(**request).accumulated_message

  resumption =
    case (details = paused.stop_details)
    when Anthropic::Beta::BetaMaxTokensStopDetails,
         Anthropic::Beta::BetaServerTimeoutStopDetails,
         Anthropic::Beta::BetaPauseStopDetails
      details.resumption
    end

  if resumption.is_a?(Anthropic::Beta::BetaResumptionAvailable)
    # Add the complete blocks, if any
    unless paused.content.empty?
      request[:messages] << { role: "assistant", content: paused.content }
    end

    # Send the same request with the token
    resumed = client.beta.messages.stream(
      **request,
      resumption: { type: :enabled, token: resumption.token }
    ).accumulated_message
    puts resumed.stop_details
  end
  ```

  ```rust Rust
  use anthropic::types::beta::AnthropicBeta;
  use anthropic::types::beta::messages::{
      BetaMessageParam, BetaResumptionEnabled, BetaResumptionParam, BetaStopDetails,
      BetaStopDetailsResumption, MessageCreateParams,
  };
  use anthropic::types::messages::Model;

  let client = anthropic::Client::from_env()?;

  let question = BetaMessageParam::user("Write a 20,000-word guide to SQL indexes.");
  let mut params = MessageCreateParams::builder()
      .model(Model::ClaudeOpus5_6)
      .max_tokens(32_768)
      .add_message(question)
      .resumption(BetaResumptionParam::enabled())
      .add_beta(AnthropicBeta::Resumption2026_10_08)
      .build();

  let call = client.beta().messages().create_stream(&params);
  let paused = call.accumulate().await?.final_message().await?;

  let resumption = match &paused.stop_details {
      Some(BetaStopDetails::MaxTokens(details)) => Some(&details.resumption),
      Some(BetaStopDetails::ServerTimeout(details)) => Some(&details.resumption),
      Some(BetaStopDetails::PauseTurn(details)) => Some(&details.resumption),
      _ => None,
  };

  if let Some(BetaStopDetailsResumption::Available(available)) = resumption {
      // Add the complete blocks, if any
      if !paused.content.is_empty() {
          params = params.add_message(paused.clone());
      }

      // Send the same request with the token
      let params = params.resumption(BetaResumptionEnabled::new().token(&available.token));
      let call = client.beta().messages().create_stream(params);
      let resumed = call.accumulate().await?.final_message().await?;
      println!("{:?}", resumed.stop_details);
  }
  ```
</CodeGroup>

When a block completes, it arrives in `content` with all of its output from every request. You never join two parts of a block.

## Handle the last response

Stop when `stop_details` has no `available` token. At a stop such as `end_turn` or `tool_use`, it has no `resumption` field at all.

Then, check `stop_reason`. At `tool_use`, `refusal`, `model_context_window_exceeded`, `max_tokens`, `server_timeout`, or `pause_turn`, follow [Stop reasons](https://platform.claude.com/docs/en/build-with-claude/resumption-responses#stop-reasons). Don’t run the tool calls of a refused response.

With a value such as `end_turn`, the turn ends. Add this response’s `content` to the same `assistant` message, and send the next `user` message with no token. In the rare case of [`schema_enforcement_failed`](https://platform.claude.com/docs/en/build-with-claude/structured-outputs/troubleshooting#schema-enforcement-failed), discard the response instead, and don’t run its tool calls.

If the response stops inside a block, `content` leaves that block out and can be empty. Unless the stop is a `refusal`, you can show that output. Read it from [`incomplete_content`](https://platform.claude.com/docs/en/build-with-claude/resumption-responses#response-fields), or from the [stream events](https://platform.claude.com/docs/en/build-with-claude/resumption-responses#stream-events) of the block.

## Show a resumed stream

In your display only, skip output that you already showed. The stream of a resuming request sends the incomplete block again from its start and marks that output with `replayed: true`. Build the block itself from every delta, as [Stream events](https://platform.claude.com/docs/en/build-with-claude/resumption-responses#stream-events) shows.

## Best practices

* **Set a limit for the turn:** A turn can pause many times, so stop at [your own limit](https://platform.claude.com/docs/en/build-with-claude/resumption-pricing#controlling-spend).
* **Keep what a later request needs:** To resume later, keep the request, the complete blocks, the latest `container` ID if there is one, and the last token, which [expires after 24 hours](https://platform.claude.com/docs/en/build-with-claude/resumption-requests#token-lifetime-scope-and-size). Keep any incomplete text too, in case you have to [continue without a token](https://platform.claude.com/docs/en/build-with-claude/resumption-troubleshooting#the-response-has-no-token).
* **Pause sooner when you need to:** Shorten the [server timeout](https://platform.claude.com/docs/en/build-with-claude/resumption-requests#server-timeout) if a request can’t run for 60 minutes.

## Considerations

* **Cost:** Each resuming request counts the earlier output as input, as [Resumable Messages pricing](https://platform.claude.com/docs/en/build-with-claude/resumption-pricing) describes.
* **Stops with no token:** Some requests, such as those with a strict tool or an output format, [pause at fewer points](https://platform.claude.com/docs/en/build-with-claude/resumption-requests#stops-with-no-token).
* **Other features:** [Resumable Messages with other features](https://platform.claude.com/docs/en/build-with-claude/resumption-special-cases) has the rules for tools, message threads, and the Message Batches API. [Refusals and fallback with Resumable Messages](https://platform.claude.com/docs/en/build-with-claude/resumption-refusals) has the rules for a refusal and for server-side fallback.

## More on Resumable Messages

<CardGroup cols={2}>
  <Card title="Resumable Messages pricing" icon="coins" href="https://platform.claude.com/docs/en/build-with-claude/resumption-pricing">
    See how the requests of a turn are billed.
  </Card>

  <Card title="Resumable Messages troubleshooting" icon="tool" href="https://platform.claude.com/docs/en/build-with-claude/resumption-troubleshooting">
    Continue a turn that has no token, or fix a request that fails.
  </Card>
</CardGroup>

## Reference

<CardGroup cols={2}>
  <Card title="Resumable Messages requests and limits" icon="settings" href="https://platform.claude.com/docs/en/build-with-claude/resumption-requests">
    Fields that can change, token lifetime and size, and stops with no token.
  </Card>

  <Card title="Resumable Messages responses and streams" icon="code" href="https://platform.claude.com/docs/en/build-with-claude/resumption-responses">
    Response fields, stop reasons, and stream events.
  </Card>

  <Card title="Resumable Messages with other features" icon="link" href="https://platform.claude.com/docs/en/build-with-claude/resumption-special-cases">
    Rules for the SDK, tools, message threads, and the Message Batches API.
  </Card>

  <Card title="Refusals and fallback with Resumable Messages" icon="shield" href="https://platform.claude.com/docs/en/build-with-claude/resumption-refusals">
    How another model takes over a refused turn.
  </Card>
</CardGroup>

## Related topics

<CardGroup cols={2}>
  <Card title="Streaming messages" icon="lightning" href="https://platform.claude.com/docs/en/build-with-claude/streaming">
    Read every event type of a stream.
  </Card>

  <Card title="Handling stop reasons" icon="list" href="https://platform.claude.com/docs/en/build-with-claude/handling-stop-reasons">
    Handle each reason that a response stops.
  </Card>
</CardGroup>

## Availability

Resumable Messages are in beta on select models.

### API support

On the Claude API, Claude Opus 4.8 and Claude 5 and later models support Resumable Messages. Earlier models accept the request, but they [can pause only directly after a server tool call or result](https://platform.claude.com/docs/en/build-with-claude/resumption-requests#stops-with-no-token). A cloud platform might support fewer models.

#### Claude API, [Claude Models on Google Cloud (Anthropic managed)](https://platform.claude.com/docs/en/build-with-claude/claude-models-on-google-cloud/anthropic-managed), [Claude Models on Google Cloud (Google managed)](https://platform.claude.com/docs/en/build-with-claude/claude-models-on-google-cloud/google-managed), [Microsoft Foundry (hosted on Anthropic)](https://platform.claude.com/docs/en/build-with-claude/claude-in-microsoft-foundry)

| API | Status | Models |
| ----- | ----- | ----- |
| [Messages API](https://platform.claude.com/docs/en/build-with-claude/working-with-messages) | Beta | [Claude Fable 5.2](https://platform.claude.com/docs/en/models/fable-5-2/overview), [Claude Mythos 5.2](https://platform.claude.com/docs/en/models/mythos-5-2/overview), [Claude Fable 5.1](https://platform.claude.com/docs/en/models/fable-5-1/overview), [Claude Mythos 5.1](https://platform.claude.com/docs/en/models/mythos-5-1/overview), [Claude Fable 5](https://platform.claude.com/docs/en/models/fable-5/overview), [Claude Mythos 5](https://platform.claude.com/docs/en/models/mythos-5/overview), [Claude Opus 5.6](https://platform.claude.com/docs/en/models/opus-5-6/overview), [Claude Opus 5.5](https://platform.claude.com/docs/en/models/opus-5-5/overview), [Claude Opus 5](https://platform.claude.com/docs/en/models/opus-5/overview), [Claude Opus 4.8](https://platform.claude.com/docs/en/models/opus-4-8/overview), [Claude Sonnet 5.6](https://platform.claude.com/docs/en/models/sonnet-5-6/overview), [Claude Sonnet 5.5](https://platform.claude.com/docs/en/models/sonnet-5-5/overview), [Claude Sonnet 5](https://platform.claude.com/docs/en/models/sonnet-5/overview), [Claude Haiku 5.5](https://platform.claude.com/docs/en/models/haiku-5-5/overview) |

#### [Amazon Bedrock](https://platform.claude.com/docs/en/build-with-claude/claude-in-amazon-bedrock)

| API | Status | Models |
| ----- | ----- | ----- |
| [Messages API](https://platform.claude.com/docs/en/build-with-claude/working-with-messages) | Beta<sup>1</sup> | Claude Fable 5.1, Claude Mythos 5.1, Claude Fable 5, Claude Mythos 5, Claude Opus 5.5, Claude Opus 5, Claude Opus 4.8, Claude Sonnet 5.5, Claude Sonnet 5, Claude Haiku 5.5 |

1. Not available in AWS GovCloud.

#### [Amazon Bedrock (bedrock-runtime)](https://platform.claude.com/docs/en/build-with-claude/claude-on-amazon-bedrock-legacy)

| API | Status | Models |
| ----- | ----- | ----- |
| [Messages API](https://platform.claude.com/docs/en/build-with-claude/working-with-messages) | Beta<sup>1</sup> | Claude Fable 5.2, Claude Mythos 5.2, Claude Fable 5.1, Claude Mythos 5.1, Claude Fable 5, Claude Opus 5.5, Claude Opus 5, Claude Opus 4.8, Claude Sonnet 5.5, Claude Sonnet 5, Claude Haiku 5.5 |

1. Through InvokeModel only (not Converse). Not available in AWS GovCloud.

#### [Claude Platform on AWS](https://platform.claude.com/docs/en/build-with-claude/claude-platform-on-aws)

| API | Status | Models |
| ----- | ----- | ----- |
| [Messages API](https://platform.claude.com/docs/en/build-with-claude/working-with-messages) | Beta | Claude Fable 5.2, Claude Fable 5.1, Claude Fable 5, Claude Opus 5.6, Claude Opus 5.5, Claude Opus 5, Claude Opus 4.8, Claude Sonnet 5.6, Claude Sonnet 5.5, Claude Sonnet 5, Claude Haiku 5.5 |

#### [Microsoft Foundry (hosted on Azure)](https://platform.claude.com/docs/en/build-with-claude/claude-in-microsoft-foundry)

| API | Status | Models |
| ----- | ----- | ----- |
| [Messages API](https://platform.claude.com/docs/en/build-with-claude/working-with-messages) | Beta | Claude Opus 5.5, Claude Opus 5, Claude Opus 4.8, Claude Sonnet 5.6, Claude Sonnet 5.5, Claude Sonnet 5, Claude Haiku 5.5 |

### Required beta headers

[Beta headers overview](https://platform.claude.com/docs/en/api/beta-headers)

Beta headers allow you to access experimental features and new model capabilities before they become part of the standard API.

* `resumption-2026-10-08`

### Data handling

Resumable Messages are eligible for [zero data retention (ZDR)](https://platform.claude.com/docs/en/manage-claude/api-and-data-retention). A model’s own [data retention requirements](https://platform.claude.com/docs/en/manage-claude/api-and-data-retention#model-specific-data-retention-requirements) still apply. Under ZDR, a pause adds no retention, because you hold the token. The token is opaque, and its holder can’t read the output in it. Message threads and Message Batches aren’t eligible for ZDR, with or without Resumable Messages.