---
title: Resumable Messages pricing
url: https://platform.claude.com/docs/en/build-with-claude/resumption-pricing
description: See how the API bills the requests of a resumed turn, and how to limit what a turn costs.
featureMetadata:
  status: beta
  betaHeader: resumption-2026-10-08
  supportedModels:
    - claude-fable-5-2
    - claude-mythos-5-2
    - claude-fable-5-1
    - claude-mythos-5-1
    - claude-fable-5
    - claude-mythos-5
    - claude-opus-5-6
    - claude-opus-5-5
    - claude-opus-5
    - claude-sonnet-5-6
    - claude-sonnet-5-5
    - claude-sonnet-5
    - claude-haiku-5-5
    - claude-opus-4-8
  supportedPlatforms:
    Claude API: beta
    Amazon Bedrock:
      availability: beta
      note: Not available in AWS GovCloud.
    Amazon Bedrock (bedrock-runtime):
      availability: beta
      note: Through InvokeModel only (not Converse). Not available in AWS GovCloud.
    Claude Platform on AWS: beta
    Claude Models on Google Cloud (Anthropic managed): beta
    Claude Models on Google Cloud (Google managed): beta
    Microsoft Foundry: beta
---

## Rates

With [Resumable Messages](https://platform.claude.com/docs/en/build-with-claude/resumption), the API bills each request of the turn that it serves, retries included. [Model pricing](https://platform.claude.com/docs/en/about-claude/pricing#model-pricing) lists the rates of each model. For a cloud platform, see [Cloud platform pricing](https://platform.claude.com/docs/en/about-claude/pricing#cloud-platform-pricing).

Resumable Messages are in beta. This is a beta feature, provided under your agreement with Anthropic, such as the [Commercial Terms of Service](https://www.anthropic.com/legal/commercial-terms), and the Beta Services section of the [Service Specific Terms](https://www.anthropic.com/legal/service-specific-terms).

## How usage is counted

* **Output:** No output counts toward `output_tokens` twice. If another model [starts refused text again](https://platform.claude.com/docs/en/build-with-claude/resumption-refusals#fallback-blocks), you pay for the output of both models.
* **Input:** On a resuming request, the earlier output that the model sees is billed as input. The incomplete block counts toward `input_tokens`.
* **Prompt caching:** With [prompt caching](https://platform.claude.com/docs/en/build-with-claude/prompt-caching), complete blocks up to a cache breakpoint count as cache writes or cache reads. A 5-minute cache can expire during a long response, and the resuming request then writes the prompt to the cache again.
* **A growing prompt:** Earlier output can trigger [long context pricing](https://platform.claude.com/docs/en/about-claude/pricing#long-context-pricing) on some models, or leave the last cache write outside the [lookback window](https://platform.claude.com/docs/en/build-with-claude/prompt-caching#how-automatic-prefix-checking-works) and cause another write.
* **Refusals:** If a resuming request is refused after the API has begun to replay the incomplete block, you pay for the request’s input and any new output. The [rates for a refusal partway through the response](https://platform.claude.com/docs/en/build-with-claude/refusals-and-fallback/pricing#rates) apply, whatever the [refusal category](https://platform.claude.com/docs/en/build-with-claude/refusals-and-fallback/reference/categories).
* **Platform differences:** On Claude Models on Google Cloud (Google managed), the [order of a request’s JSON fields](https://platform.claude.com/docs/en/build-with-claude/resumption-requests#claude-models-on-google-cloud-google-managed) or a change to `max_tokens` (php: `maxTokens`; java: `.maxTokens()`; csharp, go: `MaxTokens`) can cause another cache write.

## Controlling spend

If you resume every pause, add up `usage` and stop at your own limit for the turn. `max_tokens`, `server_timeout_minutes`, and a server tool’s `max_uses` limit only one request. If the SDK [resumes automatically](https://platform.claude.com/docs/en/build-with-claude/resumption#resume-automatically), set its limit on resuming requests.

## More on Resumable Messages

<CardGroup cols={2}>
  <Card title="Resumable Messages" icon="book" href="https://platform.claude.com/docs/en/build-with-claude/resumption">
    Decide whether to use Resumable Messages, and resume a turn.
  </Card>

  <Card title="Resumable Messages troubleshooting" icon="tool" href="https://platform.claude.com/docs/en/build-with-claude/resumption-troubleshooting">
    Continue a turn that has no token, or fix a request that fails.
  </Card>
</CardGroup>

## Reference

<CardGroup cols={2}>
  <Card title="Resumable Messages requests and limits" icon="settings" href="https://platform.claude.com/docs/en/build-with-claude/resumption-requests">
    Fields that can change, token lifetime and size, and stops with no token.
  </Card>

  <Card title="Resumable Messages responses and streams" icon="code" href="https://platform.claude.com/docs/en/build-with-claude/resumption-responses">
    Response fields, stop reasons, and stream events.
  </Card>

  <Card title="Resumable Messages with other features" icon="link" href="https://platform.claude.com/docs/en/build-with-claude/resumption-special-cases">
    Rules for the SDK, tools, message threads, and the Message Batches API.
  </Card>

  <Card title="Refusals and fallback with Resumable Messages" icon="shield" href="https://platform.claude.com/docs/en/build-with-claude/resumption-refusals">
    How another model takes over a refused turn.
  </Card>
</CardGroup>