---
title: Resumable Messages requests and limits
url: https://platform.claude.com/docs/en/build-with-claude/resumption-requests
description: Look up what a resuming request can change, the limits of a token, the server timeout, and the stops that have no token.
featureMetadata:
  status: beta
  betaHeader: resumption-2026-10-08
  supportedModels:
    - claude-fable-5-2
    - claude-mythos-5-2
    - claude-fable-5-1
    - claude-mythos-5-1
    - claude-fable-5
    - claude-mythos-5
    - claude-opus-5-6
    - claude-opus-5-5
    - claude-opus-5
    - claude-sonnet-5-6
    - claude-sonnet-5-5
    - claude-sonnet-5
    - claude-haiku-5-5
    - claude-opus-4-8
  supportedPlatforms:
    Claude API: beta
    Amazon Bedrock:
      availability: beta
      note: Not available in AWS GovCloud.
    Amazon Bedrock (bedrock-runtime):
      availability: beta
      note: Through InvokeModel only (not Converse). Not available in AWS GovCloud.
    Claude Platform on AWS: beta
    Claude Models on Google Cloud (Anthropic managed): beta
    Claude Models on Google Cloud (Google managed): beta
    Microsoft Foundry: beta
---

These rules apply to a request that enables [Resumable Messages](https://platform.claude.com/docs/en/build-with-claude/resumption). They replace the steps on other features’ pages for the same stop.

Resumable Messages are in beta. This is a beta feature, provided under your agreement with Anthropic, such as the [Commercial Terms of Service](https://www.anthropic.com/legal/commercial-terms), and the Beta Services section of the [Service Specific Terms](https://www.anthropic.com/legal/service-specific-terms).

## Fields that can change

Apart from the appended blocks and the token, a resuming request can change only these fields:

* `max_tokens`, `stream`, [`server_timeout_minutes`](https://platform.claude.com/docs/en/build-with-claude/resumption-requests#server-timeout), `service_tier`, and `thread`
* `cache_control`, apart from the top-level value on a thread continue request
* The [`thinking.block_binding` setting](https://platform.claude.com/docs/en/build-with-claude/preserved-thinking/prefix-checks#preserved-thinking-controls)
* The authorization tokens in `mcp_servers`

Keep every other field, the beta headers, the [user profile](https://platform.claude.com/docs/en/manage-claude/user-profiles), and the complete blocks the same. The exceptions are the latest `container` ID and the changes that [Resumable Messages with other features](https://platform.claude.com/docs/en/build-with-claude/resumption-special-cases) and [Refusals and fallback with Resumable Messages](https://platform.claude.com/docs/en/build-with-claude/resumption-refusals) describe.

Keep the JSON keys in `tools` and `output_config` in the same order too. Some JSON libraries and databases reorder keys, and the request can then return `resumption_request_changed`.

A change to a field such as `thinking.block_binding` can change the blocks that Claude sees. If it does, and the token is from a stop at `max_tokens` or the server timeout, the request returns `resumption_request_changed`.

## Token lifetime, scope, and size

* **Lifetime:** A resumption token expires 24 hours after the response that returned it. An [`available_on_other_model` token](https://platform.claude.com/docs/en/build-with-claude/resumption-refusals#retry-on-another-model) expires after 5 minutes.
* **Scope:** Only the organization and workspace that received a token can use it. An `available_on_other_model` token is also bound to the platform.
* **Size:** A token grows with the incomplete block and counts toward the [request size limit](https://platform.claude.com/docs/en/api/overview#request-size-limits). Don’t store it in a column or header with a size limit.

## Server timeout

The server timeout is how long the API works on one request. It’s 60 minutes by default. To shorten it, send the beta header and set the top-level `server_timeout_minutes` field to an integer from 15 to 60.

With Resumable Messages enabled, a request that reaches the server timeout ends in a 200 response with `stop_reason: "server_timeout"`, sometimes earlier than the value. If it has a token, resume it as you resume a `max_tokens` stop. The request ends in a [`timeout_error` response](https://platform.claude.com/docs/en/api/errors#http-errors) only when it has no new output or the API can’t stop it cleanly.

## Stops with no token

At `max_tokens`, `server_timeout`, or `pause_turn`, a stop with no token has a `resumption` (csharp, go: `Resumption`) field of type `unavailable` in `stop_details` (java, php: `stopDetails`; csharp, go: `StopDetails`).

The following requests can pause only directly after a server tool call or result:

* Requests to a [model that can’t continue an incomplete block](https://platform.claude.com/docs/en/build-with-claude/resumption#feature-availability)
* Requests with a [strict tool](https://platform.claude.com/docs/en/agents-and-tools/tool-use/strict-tool-use)
* Requests with an [output format](https://platform.claude.com/docs/en/build-with-claude/structured-outputs)
* Some requests with `stop_sequences`

A [compaction request](https://platform.claude.com/docs/en/build-with-claude/compaction-on-demand) never gets a token. Neither does a response whose resuming request wouldn’t fit in the request size limit or the context window. A short response might not get a token. Other conditions can also prevent a token.

To continue such a turn, see [The response has no token](https://platform.claude.com/docs/en/build-with-claude/resumption-troubleshooting#the-response-has-no-token).

## Cloud platforms

On a [cloud platform that supports Resumable Messages](https://platform.claude.com/docs/en/build-with-claude/resumption#feature-availability), send the beta header as [Beta features on other platforms](https://platform.claude.com/docs/en/api/beta-headers#beta-features-on-other-platforms) describes. The token counts toward the platform’s [request size limit](https://platform.claude.com/docs/en/api/overview#request-size-limits).

### Amazon Bedrock (`bedrock-mantle` and `bedrock-runtime`)

* The AWS account takes the place of the organization and the workspace in the [token’s scope](https://platform.claude.com/docs/en/build-with-claude/resumption-requests#token-lifetime-scope-and-size).
* On [Amazon Bedrock (`bedrock-runtime`)](https://platform.claude.com/docs/en/build-with-claude/claude-on-amazon-bedrock-legacy), use the InvokeModel API, with or without streaming, and not the Converse API.
* A request in an Amazon Bedrock batch inference job doesn’t get a resumption token and can’t send one.
* [Message threads](https://platform.claude.com/docs/en/build-with-claude/message-threads) are not available, with or without Resumable Messages.

### Claude Models on Google Cloud (Anthropic managed)

* A request can end after 30 minutes, which is before the default server timeout, and then has no resumption token.
* Set `server_timeout_minutes` to a value from 15 to 29 so that the turn can pause first.

### Claude Models on Google Cloud (Google managed)

* If you use [prompt caching](https://platform.claude.com/docs/en/build-with-claude/prompt-caching), order every request body so that `messages` comes before `resumption` and any other top-level [field that changes](https://platform.claude.com/docs/en/build-with-claude/resumption-requests#fields-that-can-change) during the turn.
* If you use prompt caching with the Python, Go, Java, or PHP SDK, keep `max_tokens` (php: `maxTokens`; java: `.maxTokens()`; csharp, go: `MaxTokens`) the same for the whole turn instead of ordering the fields.
* The Google Cloud project takes the place of the organization and the workspace in the [token’s scope](https://platform.claude.com/docs/en/build-with-claude/resumption-requests#token-lifetime-scope-and-size).
* A request in a Google Cloud batch prediction job doesn’t get a resumption token and can’t send one.
* [Message threads](https://platform.claude.com/docs/en/build-with-claude/message-threads) are not available, with or without Resumable Messages.

## More on Resumable Messages

<CardGroup cols={3}>
  <Card title="Resumable Messages" icon="book" href="https://platform.claude.com/docs/en/build-with-claude/resumption">
    Decide whether to use Resumable Messages, and resume a turn.
  </Card>

  <Card title="Resumable Messages pricing" icon="coins" href="https://platform.claude.com/docs/en/build-with-claude/resumption-pricing">
    See how the requests of a turn are billed.
  </Card>

  <Card title="Resumable Messages troubleshooting" icon="tool" href="https://platform.claude.com/docs/en/build-with-claude/resumption-troubleshooting">
    Continue a turn that has no token, or fix a request that fails.
  </Card>
</CardGroup>

## More reference

<CardGroup cols={3}>
  <Card title="Resumable Messages responses and streams" icon="code" href="https://platform.claude.com/docs/en/build-with-claude/resumption-responses">
    Response fields, stop reasons, and stream events.
  </Card>

  <Card title="Resumable Messages with other features" icon="link" href="https://platform.claude.com/docs/en/build-with-claude/resumption-special-cases">
    Rules for the SDK, tools, message threads, and the Message Batches API.
  </Card>

  <Card title="Refusals and fallback with Resumable Messages" icon="shield" href="https://platform.claude.com/docs/en/build-with-claude/resumption-refusals">
    How another model takes over a refused turn.
  </Card>
</CardGroup>