---
title: Resumable Messages responses and streams
url: https://platform.claude.com/docs/en/build-with-claude/resumption-responses
description: Look up the fields of a paused response, the stop reasons of the last response, and the stream events.
featureMetadata:
  status: beta
  betaHeader: resumption-2026-10-08
  supportedModels:
    - claude-fable-5-2
    - claude-mythos-5-2
    - claude-fable-5-1
    - claude-mythos-5-1
    - claude-fable-5
    - claude-mythos-5
    - claude-opus-5-6
    - claude-opus-5-5
    - claude-opus-5
    - claude-sonnet-5-6
    - claude-sonnet-5-5
    - claude-sonnet-5
    - claude-haiku-5-5
    - claude-opus-4-8
  supportedPlatforms:
    Claude API: beta
    Amazon Bedrock:
      availability: beta
      note: Not available in AWS GovCloud.
    Amazon Bedrock (bedrock-runtime):
      availability: beta
      note: Through InvokeModel only (not Converse). Not available in AWS GovCloud.
    Claude Platform on AWS: beta
    Claude Models on Google Cloud (Anthropic managed): beta
    Claude Models on Google Cloud (Google managed): beta
    Microsoft Foundry: beta
---

A request that enables [Resumable Messages](https://platform.claude.com/docs/en/build-with-claude/resumption) can pause with or without streaming.

Resumable Messages are in beta. This is a beta feature, provided under your agreement with Anthropic, such as the [Commercial Terms of Service](https://www.anthropic.com/legal/commercial-terms), and the Beta Services section of the [Service Specific Terms](https://www.anthropic.com/legal/service-specific-terms).

## Response fields

| Field | What it holds at `max_tokens` or the server timeout |
| ----- | ----- |
| `content` | The complete blocks. It’s empty when no block completed. |
| `incomplete_content` | A list that shows the incomplete block from its start, as an item whose type is `incomplete_` and the block’s type, such as `incomplete_text`. It’s empty when the response stops between blocks. |
| `stop_details.resumption` | `{"type": "available", "token": "..."}` when you can resume. The other types are [`unavailable`](https://platform.claude.com/docs/en/build-with-claude/resumption-requests#stops-with-no-token) and, at a refusal, [`available_on_other_model`](https://platform.claude.com/docs/en/build-with-claude/resumption-refusals#retry-on-another-model). New types can be added, so check for `available`. |

`incomplete_content` is for information only, and you can ignore it when you resume. Don’t send its items back in `messages`.

## Incomplete block types

An item of `incomplete_content` has one of these types, and new types can be added:

* `incomplete_text`
* `incomplete_thinking`
* `incomplete_connector_text`
* `incomplete_tool_use`
* `incomplete_server_tool_use`
* `incomplete_mcp_tool_use`

A `redacted_thinking` block has no such type, so `incomplete_content` is empty when the response stops inside one.

## Stop reasons

With Resumable Messages enabled, every response has `stop_details`. When it has no `available` token, check `stop_reason`:

* **A value such as `end_turn`:** The turn ends. Follow [Handle the last response](https://platform.claude.com/docs/en/build-with-claude/resumption#handle-the-last-response).
* **`tool_use`:** Add this response’s `content` to the turn’s `assistant` message. Then, follow [Client tools](https://platform.claude.com/docs/en/build-with-claude/resumption-special-cases#client-tools), because earlier responses can have tool calls too.
* **`refusal`:** Don’t run the response’s tool calls. Follow [Refusals and fallback with Resumable Messages](https://platform.claude.com/docs/en/build-with-claude/resumption-refusals).
* **`schema_enforcement_failed`:** In this rare case, discard the response, and don’t run its tool calls. See [Troubleshooting structured outputs](https://platform.claude.com/docs/en/build-with-claude/structured-outputs/troubleshooting#schema-enforcement-failed).
* **`model_context_window_exceeded`:** See [The response has no token](https://platform.claude.com/docs/en/build-with-claude/resumption-troubleshooting#the-response-has-no-token).
* **`max_tokens`, `server_timeout`, or `pause_turn`:** `stop_details.resumption` has another type, such as `unavailable`. See [Stops with no token](https://platform.claude.com/docs/en/build-with-claude/resumption-requests#stops-with-no-token) and [The response has no token](https://platform.claude.com/docs/en/build-with-claude/resumption-troubleshooting#the-response-has-no-token).

## Stream events

Two event fields tell you what to keep:

* **`incomplete` on `content_block_stop`:** `true` when the block is incomplete. Leave that block out of `content`. A stream doesn’t fill `incomplete_content`.
* **`replayed` on `content_block_delta`:** `true` when the paused response already returned this output.

The SDK’s streaming helpers move an incomplete block from `content` to `incomplete_content`.

The paused stream ends with these events. The token is in `message_delta`:

```sse Paused stream
event: content_block_delta
data: {"type": "content_block_delta", "index": 1, "replayed": false, "delta": {"type": "text_delta", "text": "An ind"}}

event: content_block_stop
data: {"type": "content_block_stop", "index": 1, "incomplete": true}

event: message_delta
data: {"type": "message_delta", "delta": {"stop_reason": "max_tokens", "stop_sequence": null, "stop_details": {"type": "max_tokens", "resumption": {"type": "available", "token": "Er0BCkYIBxgC..."}}}, "usage": {"output_tokens": 32768}}

event: message_stop
data: {"type": "message_stop"}
```

The stream of the resuming request sends the incomplete block again from its start:

```sse Stream of the resuming request
event: content_block_start
data: {"type": "content_block_start", "index": 0, "content_block": {"type": "text", "text": ""}}

event: content_block_delta
data: {"type": "content_block_delta", "index": 0, "replayed": true, "delta": {"type": "text_delta", "text": "An ind"}}

event: content_block_delta
data: {"type": "content_block_delta", "index": 0, "replayed": false, "delta": {"type": "text_delta", "text": "ex speeds up"}}
```

Each response starts at `index` 0, so build each response’s blocks separately, from every delta. In your display, skip a replayed delta if you already showed that output.

## More on Resumable Messages

<CardGroup cols={3}>
  <Card title="Resumable Messages" icon="book" href="https://platform.claude.com/docs/en/build-with-claude/resumption">
    Decide whether to use Resumable Messages, and resume a turn.
  </Card>

  <Card title="Resumable Messages pricing" icon="coins" href="https://platform.claude.com/docs/en/build-with-claude/resumption-pricing">
    See how the requests of a turn are billed.
  </Card>

  <Card title="Resumable Messages troubleshooting" icon="tool" href="https://platform.claude.com/docs/en/build-with-claude/resumption-troubleshooting">
    Continue a turn that has no token, or fix a request that fails.
  </Card>
</CardGroup>

## More reference

<CardGroup cols={3}>
  <Card title="Resumable Messages requests and limits" icon="settings" href="https://platform.claude.com/docs/en/build-with-claude/resumption-requests">
    Fields that can change, token lifetime and size, and stops with no token.
  </Card>

  <Card title="Resumable Messages with other features" icon="link" href="https://platform.claude.com/docs/en/build-with-claude/resumption-special-cases">
    Rules for the SDK, tools, message threads, and the Message Batches API.
  </Card>

  <Card title="Refusals and fallback with Resumable Messages" icon="shield" href="https://platform.claude.com/docs/en/build-with-claude/resumption-refusals">
    How another model takes over a refused turn.
  </Card>
</CardGroup>