---
title: Resumable Messages troubleshooting
url: https://platform.claude.com/docs/en/build-with-claude/resumption-troubleshooting
description: Continue a turn that has no resumption token, and fix a resuming request that fails.
featureMetadata:
  status: beta
  betaHeader: resumption-2026-10-08
  supportedModels:
    - claude-fable-5-2
    - claude-mythos-5-2
    - claude-fable-5-1
    - claude-mythos-5-1
    - claude-fable-5
    - claude-mythos-5
    - claude-opus-5-6
    - claude-opus-5-5
    - claude-opus-5
    - claude-sonnet-5-6
    - claude-sonnet-5-5
    - claude-sonnet-5
    - claude-haiku-5-5
    - claude-opus-4-8
  supportedPlatforms:
    Claude API: beta
    Amazon Bedrock:
      availability: beta
      note: Not available in AWS GovCloud.
    Amazon Bedrock (bedrock-runtime):
      availability: beta
      note: Through InvokeModel only (not Converse). Not available in AWS GovCloud.
    Claude Platform on AWS: beta
    Claude Models on Google Cloud (Anthropic managed): beta
    Claude Models on Google Cloud (Google managed): beta
    Microsoft Foundry: beta
---

These fixes apply to a request that enables [Resumable Messages](https://platform.claude.com/docs/en/build-with-claude/resumption). They replace the steps on other features’ pages for the same stop.

Resumable Messages are in beta. This is a beta feature, provided under your agreement with Anthropic, such as the [Commercial Terms of Service](https://www.anthropic.com/legal/commercial-terms), and the Beta Services section of the [Service Specific Terms](https://www.anthropic.com/legal/service-specific-terms).

## The response has no token

Retry, start again, or ask Claude to continue when a turn is unfinished and you have no token that you can use. An `end_turn` or `tool_use` stop has its own steps in [Stop reasons](https://platform.claude.com/docs/en/build-with-claude/resumption-responses#stop-reasons).

If the context window is full, shorten the conversation and start again.

On a message thread, send the full conversation in a new create request unless you only add a `user` message. Do the same if that request returns `thread_not_found`.

You can do one of these:

* **Retry:** Send an earlier resuming request again, with its token and its blocks, and discard the later responses. This works only until that token expires. Server tools can run again.
* **Start again:** Send the request with no token and without the blocks of the turn. Remove the turn’s output from your display.
* **Ask Claude to continue:** Send a `user` message after the complete blocks. First, follow [Prepare the turn for a new message](https://platform.claude.com/docs/en/build-with-claude/resumption-troubleshooting#prepare-the-turn-for-a-new-message).

For common causes, see [Stops with no token](https://platform.claude.com/docs/en/build-with-claude/resumption-requests#stops-with-no-token). On a cloud platform, see [Cloud platforms](https://platform.claude.com/docs/en/build-with-claude/resumption-requests#cloud-platforms) too.

### Prepare the turn for a new message

Claude doesn’t see the incomplete block, unless you copy its text as the last step describes. Prepare the turn before you send the request:

1. Put a `tool_result` for each `tool_use` block at the start of the `user` message, apart from [skipped calls](https://platform.claude.com/docs/en/build-with-claude/resumption-refusals#fallback-blocks). After a refusal, send error results, and don’t run the calls.
2. Remove each `server_tool_use` or `mcp_tool_use` block that has no result and isn’t skipped.
3. Remove each `connector_text` block that no tool call or `fallback` block follows.
4. To let Claude see the incomplete text, copy it into a `text` block at the end of the `assistant` message.

## A resuming request fails or never returns

The API bills each retry that it serves, and a retry can run server tools again. If a resuming request fails with a 429 error, a 5xx error, or a stream `error` event, send it again with the same token. This includes a 529 error with the code `resumption_token_check_unavailable`. Do the same if the response never arrives. For a 400 error with a `resumption_` code, use the fix in [Resumable Messages errors](https://platform.claude.com/docs/en/build-with-claude/resumption-troubleshooting#errors). For a `thread_` code, follow [Thread errors](https://platform.claude.com/docs/en/build-with-claude/resumption-special-cases#thread-errors).

Each retry that the API serves generates new output. Remove the new output of a failed stream from your display.

A token arrives only at the end of a response, so you can’t resume a turn’s first request if its connection drops. Follow [Error recovery](https://platform.claude.com/docs/en/build-with-claude/streaming#error-recovery) in Streaming messages instead.

## A request on a message thread returns a `thread_` error code

Follow [Thread errors](https://platform.claude.com/docs/en/build-with-claude/resumption-special-cases#thread-errors) in Resumable Messages with other features.

## Your display shows the same output twice

In your display, skip a delta with `replayed: true` if you already showed that output, and still build the block from every delta. [Stream events](https://platform.claude.com/docs/en/build-with-claude/resumption-responses#stream-events) shows why the output repeats.

## Errors

If the API can’t resume the turn, it returns an error and doesn’t start the turn over. These 400 `invalid_request_error` responses have a code in `error.details.error_code`:

| Code | Cause | Fix |
| ----- | ----- | ----- |
| `resumption_request_changed` | A field, a beta header, the user profile, or a block differs from what the token allows, or `max_tokens` is too low. A [change in key order](https://platform.claude.com/docs/en/build-with-claude/resumption-requests#fields-that-can-change) can count as a difference. | Correct it and send the same token. |
| `resumption_token_invalid` | The token is malformed, or Anthropic didn’t issue it. | Send the token unchanged. |
| `resumption_token_unusable` | The token expired, the request is outside the [token’s scope](https://platform.claude.com/docs/en/build-with-claude/resumption-requests#token-lifetime-scope-and-size), or the API can’t use the token. | If the request is outside the scope, send it again from inside the scope. Otherwise, [continue without a token](https://platform.claude.com/docs/en/build-with-claude/resumption-troubleshooting#the-response-has-no-token). |
| `resumption_token_required` | The request has no token, and `messages` ends in a server tool call, a server tool result, or an incomplete `thinking` block. Or, on a message thread, a continue request from a paused response has no token and empty `messages`. | Send the token. If you have none, [continue without a token](https://platform.claude.com/docs/en/build-with-claude/resumption-troubleshooting#the-response-has-no-token). |
| `resumption_token_required` | The request has a [fallback credit](https://platform.claude.com/docs/en/build-with-claude/fallback-credit) token and no resumption token. | A fallback credit token comes from a request without Resumable Messages. Send its retry without `resumption` too. |

## Debugging tips

* **Report an unexpected response:** Send its [request ID](https://platform.claude.com/docs/en/api/errors#request-id) to support.

## More on Resumable Messages

<CardGroup cols={2}>
  <Card title="Resumable Messages" icon="book" href="https://platform.claude.com/docs/en/build-with-claude/resumption">
    Decide whether to use Resumable Messages, and resume a turn.
  </Card>

  <Card title="Resumable Messages pricing" icon="coins" href="https://platform.claude.com/docs/en/build-with-claude/resumption-pricing">
    See how the requests of a turn are billed.
  </Card>
</CardGroup>

## Reference

<CardGroup cols={2}>
  <Card title="Resumable Messages requests and limits" icon="settings" href="https://platform.claude.com/docs/en/build-with-claude/resumption-requests">
    Fields that can change, token lifetime and size, and stops with no token.
  </Card>

  <Card title="Resumable Messages responses and streams" icon="code" href="https://platform.claude.com/docs/en/build-with-claude/resumption-responses">
    Response fields, stop reasons, and stream events.
  </Card>

  <Card title="Resumable Messages with other features" icon="link" href="https://platform.claude.com/docs/en/build-with-claude/resumption-special-cases">
    Rules for the SDK, tools, message threads, and the Message Batches API.
  </Card>

  <Card title="Refusals and fallback with Resumable Messages" icon="shield" href="https://platform.claude.com/docs/en/build-with-claude/resumption-refusals">
    How another model takes over a refused turn.
  </Card>
</CardGroup>