---
title: Resumable Messages with other features
url: https://platform.claude.com/docs/en/build-with-claude/resumption-special-cases
description: Look up the rules for the SDK, tools, message threads, Message Batches, and other features when a request enables Resumable Messages.
featureMetadata:
  status: beta
  betaHeader: resumption-2026-10-08
  supportedModels:
    - claude-fable-5-2
    - claude-mythos-5-2
    - claude-fable-5-1
    - claude-mythos-5-1
    - claude-fable-5
    - claude-mythos-5
    - claude-opus-5-6
    - claude-opus-5-5
    - claude-opus-5
    - claude-sonnet-5-6
    - claude-sonnet-5-5
    - claude-sonnet-5
    - claude-haiku-5-5
    - claude-opus-4-8
  supportedPlatforms:
    Claude API: beta
    Amazon Bedrock:
      availability: beta
      note: Not available in AWS GovCloud.
    Amazon Bedrock (bedrock-runtime):
      availability: beta
      note: Through InvokeModel only (not Converse). Not available in AWS GovCloud.
    Claude Platform on AWS: beta
    Claude Models on Google Cloud (Anthropic managed): beta
    Claude Models on Google Cloud (Google managed): beta
    Microsoft Foundry: beta
---

These rules apply to a request that enables [Resumable Messages](https://platform.claude.com/docs/en/build-with-claude/resumption). They replace the steps on other features’ pages for the same stop.

Resumable Messages are in beta. This is a beta feature, provided under your agreement with Anthropic, such as the [Commercial Terms of Service](https://www.anthropic.com/legal/commercial-terms), and the Beta Services section of the [Service Specific Terms](https://www.anthropic.com/legal/service-specific-terms).

## SDK helpers

The SDK accepts `resumption` in its beta Messages methods. These rules apply when you [resume a turn](https://platform.claude.com/docs/en/build-with-claude/resumption#resume-a-turn) with the SDK:

* Without automatic resuming, a [tool runner](https://platform.claude.com/docs/en/agents-and-tools/tool-use/tool-runner) stops at `max_tokens` or the server timeout.
* To resume on the [thread helper](https://platform.claude.com/docs/en/build-with-claude/message-threads#sdk-helper-handles), create a new tool runner on the thread or send a request with no messages. The helper sends the token for you.
* The [fallback middleware](https://platform.claude.com/docs/en/build-with-claude/refusals-and-fallback/client-side-fallback) returns an error for a request that enables Resumable Messages. Use [server-side fallback](https://platform.claude.com/docs/en/build-with-claude/refusals-and-fallback/server-side-fallback) where it is available.

These rules apply when the SDK [resumes automatically](https://platform.claude.com/docs/en/build-with-claude/resumption#resume-automatically):

* The tool runner and the thread helper resume a turn for you.
* When a turn reaches your limit or has no token, you get the turn as it is. An incomplete block is in [`incomplete_content`](https://platform.claude.com/docs/en/build-with-claude/resumption-responses#response-fields), and `content` can be empty.
* If a resuming request fails, the call returns its error and no token, so start the turn again.
* `usage` is the total of the turn. If more than one model served the turn, `usage` covers the last one, and `usage.iterations` covers them all.
* Automatic resuming doesn’t apply to token counting, the Message Batches API, or requests where you set `thread` (csharp, go: `Thread`) without the thread helper.
* Automatic resuming doesn’t work with the fallback middleware.
* Only the first request of a turn can [fall back on the server](https://platform.claude.com/docs/en/build-with-claude/resumption-refusals#server-side-fallback).

## Client tools

A turn can pause inside a tool call. Don’t parse or run an incomplete call.

1. While the turn pauses, send each complete `tool_use` block back with the other complete blocks, without a `tool_result`.
2. When `stop_reason` is `tool_use`, run the calls from every response of the turn, apart from [skipped calls](https://platform.claude.com/docs/en/build-with-claude/resumption-refusals#fallback-blocks). The last response might hold no `tool_use` block.
3. In a new `user` message, send one `tool_result` for each call that you ran. Keep `resumption` enabled, and leave the token out.

## Server tools

A [`pause_turn` response](https://platform.claude.com/docs/en/agents-and-tools/tool-use/server-tools#the-server-side-loop-and-pause-turn) has `stop_details.resumption` and no incomplete block. [Resume it with its token](https://platform.claude.com/docs/en/build-with-claude/resumption#resume-a-turn), and the API runs each server tool call that has no result, apart from [skipped calls](https://platform.claude.com/docs/en/build-with-claude/resumption-refusals#fallback-blocks). With no token, see [The response has no token](https://platform.claude.com/docs/en/build-with-claude/resumption-troubleshooting#the-response-has-no-token).

If a response of the turn returned a [`container` object](https://platform.claude.com/docs/en/agents-and-tools/tool-use/code-execution-tool#container-reuse), send the latest container ID on each resuming request.

## Message threads

A [message thread](https://platform.claude.com/docs/en/build-with-claude/message-threads) stores the complete blocks, and you keep the token. A thread’s server storage expires long before the token does, so keep the conversation and the complete blocks too. If a turn ends with no complete block and you don’t resume it, keep its `assistant` message with empty `content` in your copy of the conversation. Send the `message-threads-2026-08-12` and `resumption-2026-10-08` beta headers on every request of the thread.

To resume, send a continue request from the latest paused response, with empty `messages` and the token. Leave `system` and `tools` out:

```json Resuming request on a thread
{
  "model": "claude-opus-5-6",
  "max_tokens": 32768,
  "messages": [],
  "thread": { "type": "continue", "previous_message_id": "msg_01XFDUDYJgAACzvnptvVoYEL" },
  "resumption": { "type": "enabled", "token": "Er0BCkYIBxgC..." }
}
```

A response on a thread might not get a token. With no token, see [The response has no token](https://platform.claude.com/docs/en/build-with-claude/resumption-troubleshooting#the-response-has-no-token).

### Thread errors

If the continue request returns an `error_code` that starts with `thread_`, follow the [thread error table](https://platform.claude.com/docs/en/build-with-claude/message-threads#errors), with these additions:

* To resume with the full conversation, in a new thread or without `thread`, include `system`, `tools`, the earlier turns, the complete blocks, the same token, and the same beta headers.
* The limit on [fields that can change](https://platform.claude.com/docs/en/build-with-claude/resumption-requests#fields-that-can-change) applies in a new thread too.
* If you receive a newer response, handle it as the next response of the turn. If it paused, use its token from then on.

For a `resumption_` code, a 429 error, or a 5xx error, see [Resumable Messages troubleshooting](https://platform.claude.com/docs/en/build-with-claude/resumption-troubleshooting).

## Message Batches

In a [Message Batch](https://platform.claude.com/docs/en/build-with-claude/batch-processing), a request that enables Resumable Messages [can pause](https://platform.claude.com/docs/en/build-with-claude/resumption#how-resumable-messages-work) before Claude finishes its turn. The batch itself doesn’t pause. You can resume the turn in a later batch:

1. Send the `resumption-2026-10-08` beta header when you create each batch. With the SDK, use the beta batch methods.

2. Add `"resumption": {"type": "enabled"}` to the `params` of each request that you might want to resume.

3. When the batch ends, look for `resumption` (csharp, go: `Resumption`) in the `stop_details` (java, php: `stopDetails`; csharp, go: `StopDetails`) of each `succeeded` result’s message. If it’s present and its `type` is `available`, the request paused, and `token` (csharp, go: `Token`) holds the resumption token.

4. As soon as you have the results, [send the token back](https://platform.claude.com/docs/en/build-with-claude/resumption#send-the-token-back) in a new batch. Don’t stream the request, because batches don’t support streaming.

   Claude needs its earlier output to continue, so end the request with one `assistant` message. In it, put the `content` (csharp, go: `Content`) blocks from every response in the turn. If no block is complete yet, don’t add a message.

   A [token’s 24-hour lifetime](https://platform.claude.com/docs/en/build-with-claude/resumption-requests#token-lifetime-scope-and-size) starts when its response completes, so it can expire soon after the batch ends. The token only has to be valid when you create the new batch.

5. Repeat steps 3 and 4 until the turn ends.

These rules also apply to batches:

* **No token:** A request can stop early without a token. See [The response has no token](https://platform.claude.com/docs/en/build-with-claude/resumption-troubleshooting#the-response-has-no-token).

* **Server timeout:** A batch request can’t set `server_timeout_minutes` (java, php: `serverTimeoutMinutes`; csharp, go: `ServerTimeoutMinutes`). At the default [server timeout](https://platform.claude.com/docs/en/build-with-claude/resumption-requests#server-timeout), it might keep running instead of stopping. If it pauses, resume it as you resume any other pause.

* **Refusals:** A refusal in a batch has no resumption token. To retry it, see [Retrying refused batch requests](https://platform.claude.com/docs/en/build-with-claude/refusals-and-fallback/examples/retrying-refused-batch-requests).

* **Retries on another model:** A batch doesn’t accept the [`available_on_other_model` token](https://platform.claude.com/docs/en/build-with-claude/resumption-refusals#retry-on-another-model) that a refusal on `/v1/messages` can return. Send that token to `/v1/messages`.

* **Changing endpoints:** Resume a turn on the endpoint where it paused.

  * If you move it between a batch and `/v1/messages`, the request might fail with [`resumption_token_unusable`](https://platform.claude.com/docs/en/build-with-claude/resumption-troubleshooting#errors).
  * A turn that sets `fallbacks` (csharp, go: `Fallbacks`) or `speed` (csharp, go: `Speed`) can’t move to a batch.

## Other features

| Feature | With Resumable Messages enabled |
| ----- | ----- |
| [Thinking](https://platform.claude.com/docs/en/build-with-claude/thinking) | An incomplete `thinking` block has no signature. The signature arrives when the block completes. |
| [Forced tool use](https://platform.claude.com/docs/en/agents-and-tools/tool-use/define-tools#forcing-tool-use) | `tool_choice` applies to the turn, so the model that paused isn’t forced to make another call. |
| [Context editing](https://platform.claude.com/docs/en/build-with-claude/context-editing) | A request with an `available` token repeats the earlier edits. It makes new edits only after a server tool result. |
| [Server-side fallback](https://platform.claude.com/docs/en/build-with-claude/refusals-and-fallback/server-side-fallback) | See [Server-side fallback rules](https://platform.claude.com/docs/en/build-with-claude/resumption-refusals#server-side-fallback) in Refusals and fallback with Resumable Messages. |
| [Token counting](https://platform.claude.com/docs/en/build-with-claude/token-counting) | The endpoint accepts `resumption`. The count includes the incomplete block, and the token stays usable. |

## More on Resumable Messages

<CardGroup cols={3}>
  <Card title="Resumable Messages" icon="book" href="https://platform.claude.com/docs/en/build-with-claude/resumption">
    Decide whether to use Resumable Messages, and resume a turn.
  </Card>

  <Card title="Resumable Messages pricing" icon="coins" href="https://platform.claude.com/docs/en/build-with-claude/resumption-pricing">
    See how the requests of a turn are billed.
  </Card>

  <Card title="Resumable Messages troubleshooting" icon="tool" href="https://platform.claude.com/docs/en/build-with-claude/resumption-troubleshooting">
    Continue a turn that has no token, or fix a request that fails.
  </Card>
</CardGroup>

## More reference

<CardGroup cols={3}>
  <Card title="Resumable Messages requests and limits" icon="settings" href="https://platform.claude.com/docs/en/build-with-claude/resumption-requests">
    Fields that can change, token lifetime and size, and stops with no token.
  </Card>

  <Card title="Resumable Messages responses and streams" icon="code" href="https://platform.claude.com/docs/en/build-with-claude/resumption-responses">
    Response fields, stop reasons, and stream events.
  </Card>

  <Card title="Refusals and fallback with Resumable Messages" icon="shield" href="https://platform.claude.com/docs/en/build-with-claude/resumption-refusals">
    How another model takes over a refused turn.
  </Card>
</CardGroup>
