---
title: Batch processing
url: https://platform.claude.com/docs/en/build-with-claude/batch-processing
description: Process large volumes of Messages requests asynchronously with the Message Batches API, cutting costs by 50 percent and increasing throughput.
featureMetadata:
  status: stable
  zdr:
    eligibility: not-eligible
    note: 29-day retention; async storage required.
  supportedModels:
    - claude-fable-5-2
    - claude-mythos-5-2
    - claude-fable-5-1
    - claude-mythos-5-1
    - claude-fable-5
    - claude-mythos-5
    - claude-mythos-preview
    - claude-opus-5-6
    - claude-opus-5-5
    - claude-opus-5
    - claude-sonnet-5-6
    - claude-sonnet-5-5
    - claude-sonnet-5
    - claude-haiku-5-5
    - claude-haiku-4-5-20251001
    - claude-opus-4-8
    - claude-opus-4-7
    - claude-opus-4-6
    - claude-sonnet-4-6
    - claude-opus-4-5-20251101
  supportedPlatforms:
    Claude API: stable
    Claude Platform on AWS: stable
    Claude Models on Google Cloud (Anthropic managed): stable
---

Batch processing is a powerful approach for handling large volumes of requests efficiently. Instead of processing requests one at a time with immediate responses, batch processing allows you to submit multiple requests together for asynchronous processing. This pattern is particularly useful when:

* You need to process large volumes of data
* Immediate responses are not required
* You want to optimize for cost efficiency
* You’re running large-scale evaluations or analyses

The Message Batches API implements this pattern.

# Message Batches API

The Message Batches API is a powerful, cost-effective way to asynchronously process large volumes of [Messages](https://platform.claude.com/docs/en/api/messages/create) requests. This approach is well-suited to tasks that do not require immediate responses, with most batches finishing in less than 1 hour while reducing costs by 50 percent and increasing throughput.

You can [explore the API reference directly](https://platform.claude.com/docs/en/api/messages/batches/create), in addition to this guide.

## How the Message Batches API works

When you send a request to the Message Batches API:

1. The system creates a new Message Batch with the provided Messages requests.
2. The batch is then processed asynchronously, with each request handled independently.
3. You can poll for the status of the batch and retrieve results when processing has ended for all requests.

This is especially useful for bulk operations that don’t require immediate results, such as:

* Large-scale evaluations: Process thousands of test cases efficiently.
* Content moderation: Analyze large volumes of user-generated content asynchronously.
* Data analysis: Generate insights or summaries for large datasets.
* Bulk content generation: Create large amounts of text for various purposes (for example, product descriptions, article summaries).

### Batch limitations

* A Message Batch is limited to either 100,000 Message requests or 256 MB in size, whichever is reached first.
* The system processes each batch as fast as possible, with most batches completing within 1 hour. You can access batch results when all messages have completed or after 24 hours, whichever comes first. Batches expire if processing does not complete within 24 hours.
* Batch results are available for 29 days after creation. After that, you can still view the batch, but its results are no longer available for download.
* Batches are scoped to a [Workspace in the Claude Console](https://platform.claude.com/settings/workspaces). You can view all batches (and their results) that were created within the Workspace your request runs in.
* Rate limits apply to both Batches API HTTP requests and the number of requests within a batch waiting to be processed. See [Message Batches API rate limits](https://platform.claude.com/docs/en/api/rate-limits#message-batches-api). Additionally, processing might be slowed down based on current demand and your request volume. In that case, you might see more requests expiring after 24 hours.
* Because of high throughput and concurrent processing, batches might go slightly over the [spend limit](https://platform.claude.com/docs/en/manage-claude/workspaces#setting-workspace-limits) configured in the Claude Console for your Workspace.
* Each batched request must have [`max_tokens`](https://platform.claude.com/docs/en/api/messages/create#create.max_tokens) of at least `1`. `max_tokens: 0` ([cache pre-warming](https://platform.claude.com/docs/en/build-with-claude/prompt-caching#pre-warming-the-cache)) is not supported inside a batch, because an ephemeral cache entry written during batch processing would likely expire before the follow-up request runs.

### Supported models

All [active models](https://platform.claude.com/docs/en/models/overview) support the Message Batches API.

### What can be batched

Almost any request you can make to the Messages API can be included in a batch. This includes:

* Vision
* Tool use, including all [server tools](https://platform.claude.com/docs/en/agents-and-tools/tool-use/server-tools) (web search, web fetch, code execution, MCP connectors, advisor, and tool search)
* System messages
* Multi-turn conversations
* Extended thinking
* [Resumable Messages](https://platform.claude.com/docs/en/build-with-claude/resumption), which are in beta, to continue a long response in a later request
* Most beta features

Because each request in the batch is processed independently, you can mix different types of requests within a single batch.

A small number of Messages API parameters are **not** supported in batch requests. Including any of these returns a validation error:

| Parameter | Why |
| ----- | ----- |
| `stream: true` | Batch results come back as a single file, not a stream. |
| `speed` ([Fast mode](https://platform.claude.com/docs/en/build-with-claude/fast-mode)) | Fast mode tunes synchronous latency, which doesn’t apply to asynchronous batch processing. |
| `fallbacks` ([Server-side fallback](https://platform.claude.com/docs/en/build-with-claude/refusals-and-fallback/server-side-fallback)) | Server-side fallback doesn’t apply to batches. To retry refused requests, see [Retrying refused batch requests](https://platform.claude.com/docs/en/build-with-claude/refusals-and-fallback/examples/retrying-refused-batch-requests). |
| `max_tokens: 0` | See [Batch limitations](https://platform.claude.com/docs/en/build-with-claude/batch-processing#batch-limitations). |
| `status` on a `tool_result` block and the `wait_20261101` tool ([Async tools](https://platform.claude.com/docs/en/agents-and-tools/tool-use/async-tools)) | Async tools aren’t available in batch requests. |
| `server_timeout_minutes` ([Server timeout](https://platform.claude.com/docs/en/build-with-claude/resumption-requests#server-timeout), beta) | A batch request uses the default server timeout. |

Because batches can take longer than 5 minutes to process, consider using the [1-hour cache duration](https://platform.claude.com/docs/en/build-with-claude/prompt-caching#1-hour-cache-duration) with prompt caching for better cache hit rates when processing batches with shared context.

## Pricing

The Batches API offers significant cost savings. All usage is charged at 50 percent of the standard API prices.

| Model | Batch input | Batch output |
| :---- | :---- | :---- |
| Claude Fable 5.2 | $4 / MTok | $20 / MTok |
| Claude Mythos 5.2 ([limited availability](https://support.claude.com/articles/14604842)) | $4 / MTok | $20 / MTok |
| Claude Fable 5.1 | $5 / MTok | $25 / MTok |
| Claude Mythos 5.1 ([limited availability](https://support.claude.com/articles/14604842)) | $5 / MTok | $25 / MTok |
| Claude Fable 5 | $5 / MTok | $25 / MTok |
| Claude Mythos 5 ([limited availability](https://support.claude.com/articles/14604842)) | $5 / MTok | $25 / MTok |
| Claude Opus 5.6 | $2 / MTok | $10 / MTok |
| Claude Opus 5.5 | $2 / MTok | $10 / MTok |
| Claude Opus 5 | $2.50 / MTok | $12.50 / MTok |
| Claude Opus 4.8 | $2.50 / MTok | $12.50 / MTok |
| Claude Opus 4.7 | $2.50 / MTok | $12.50 / MTok |
| Claude Opus 4.6 | $2.50 / MTok | $12.50 / MTok |
| Claude Opus 4.5 | $2.50 / MTok | $12.50 / MTok |
| Claude Opus 4.1 ([retired, except on Claude Models on Google Cloud (Google managed) and Bedrock](https://platform.claude.com/docs/en/about-claude/model-deprecations)) | $7.50 / MTok | $37.50 / MTok |
| Claude Opus 4 ([retired, except on Claude Models on Google Cloud (Google managed)](https://platform.claude.com/docs/en/about-claude/model-deprecations)) | $7.50 / MTok | $37.50 / MTok |
| Claude Sonnet 5.6 | $1 / MTok | $5 / MTok |
| Claude Sonnet 5.5 | $1 / MTok | $5 / MTok |
| Claude Sonnet 5 | $1 / MTok | $5 / MTok |
| Claude Sonnet 4.6 | $1.50 / MTok | $7.50 / MTok |
| Claude Sonnet 4.5 ([retired, except on Amazon Bedrock (bedrock-runtime)](https://platform.claude.com/docs/en/about-claude/model-deprecations)) | $1.50 / MTok | $7.50 / MTok |
| Claude Sonnet 4 ([retired, except on Claude Models on Google Cloud (Google managed)](https://platform.claude.com/docs/en/about-claude/model-deprecations)) | $1.50 / MTok | $7.50 / MTok |
| Claude Haiku 5.5 (for prompts up to 100,000 tokens) | $0.05 / MTok | $0.25 / MTok |
| Claude Haiku 5.5 (for prompts over 100,000 tokens) | $0.25 / MTok | $1.25 / MTok |
| Claude Haiku 4.5 | $0.50 / MTok | $2.50 / MTok |

* **MTok:** Million tokens. $5 / MTok is $5 for every million tokens.
* **Limited access:** Available only to organizations verified through Anthropic’s verification programs, such as the [Cyber Verification Program](https://support.claude.com/articles/14604842). To request access, apply to the program that covers your use case.
* **Retired:** May still be available on other cloud platforms. See [Model deprecations](https://platform.claude.com/docs/en/about-claude/model-deprecations) for more.

## How to use the Message Batches API

### Prepare and create your batch

A Message Batch is composed of a list of requests to create a Message. The shape of an individual request comprises:

* A unique [`custom_id`](https://platform.claude.com/docs/en/api/messages/batches/create#create.requests.custom_id) for identifying the Messages request. Must be 1 to 64 characters and contain only alphanumeric characters, hyphens, and underscores (matching `^[a-zA-Z0-9_-]{1,64}$`).
* A [`params`](https://platform.claude.com/docs/en/api/messages/batches/create#create.requests.params) object with the standard [Messages API](https://platform.claude.com/docs/en/api/messages/create) parameters

You can [create a batch](https://platform.claude.com/docs/en/api/messages/batches/create) by passing this list into the `requests` parameter:

<CodeGroup>
  ```bash cURL
  curl https://api.anthropic.com/v1/messages/batches \
    -H "x-api-key: $ANTHROPIC_API_KEY" \
    -H "anthropic-version: 2026-10-21" \
    -H "content-type: application/json" \
    -d '{
      "requests": [
        {
          "custom_id": "my-first-request",
          "params": {
            "model": "claude-opus-5-6",
            "max_tokens": 1024,
            "messages": [
              {"role": "user", "content": "Hello, world"}
            ]
          }
        },
        {
          "custom_id": "my-second-request",
          "params": {
            "model": "claude-opus-5-6",
            "max_tokens": 1024,
            "messages": [
              {"role": "user", "content": "Hi again, friend"}
            ]
          }
        }
      ]
    }'
  ```

  ```bash CLI
  ant messages:batches create <<'YAML'
  requests:
    - custom_id: my-first-request
      params:
        model: claude-opus-5-6
        max_tokens: 1024
        messages:
          - role: user
            content: Hello, world
    - custom_id: my-second-request
      params:
        model: claude-opus-5-6
        max_tokens: 1024
        messages:
          - role: user
            content: Hi again, friend
  YAML
  ```

  ```python Python
  from anthropic.types.message_create_params import MessageCreateParamsNonStreaming
  from anthropic.types.messages.batch_create_params import Request

  client = anthropic.Anthropic()

  message_batch = client.messages.batches.create(
      requests=[
          Request(
              custom_id="my-first-request",
              params=MessageCreateParamsNonStreaming(
                  model="claude-opus-5-6",
                  max_tokens=1024,
                  messages=[
                      {
                          "role": "user",
                          "content": "Hello, world",
                      }
                  ],
              ),
          ),
          Request(
              custom_id="my-second-request",
              params=MessageCreateParamsNonStreaming(
                  model="claude-opus-5-6",
                  max_tokens=1024,
                  messages=[
                      {
                          "role": "user",
                          "content": "Hi again, friend",
                      }
                  ],
              ),
          ),
      ]
  )

  print(message_batch)
  ```

  ```typescript TypeScript
  const client = new Anthropic();

  const messageBatch = await client.messages.batches.create({
    requests: [
      {
        custom_id: "my-first-request",
        params: {
          model: "claude-opus-5-6",
          max_tokens: 1024,
          messages: [{ role: "user", content: "Hello, world" }]
        }
      },
      {
        custom_id: "my-second-request",
        params: {
          model: "claude-opus-5-6",
          max_tokens: 1024,
          messages: [{ role: "user", content: "Hi again, friend" }]
        }
      }
    ]
  });

  console.log(messageBatch);
  ```

  ```csharp C#
  using Anthropic;
  using Anthropic.Models.Messages;
  using Anthropic.Models.Messages.Batches;

  AnthropicClient client = new();

  var batch = await client.Messages.Batches.Create(new BatchCreateParams
  {
      Requests =
      [
          new()
          {
              CustomID = "my-first-request",
              Params = new()
              {
                  Model = Model.ClaudeOpus5_6,
                  MaxTokens = 1024,
                  Messages = [new UserMessageParam { Content = "Hello, world" }]
              }
          },
          new()
          {
              CustomID = "my-second-request",
              Params = new()
              {
                  Model = Model.ClaudeOpus5_6,
                  MaxTokens = 1024,
                  Messages = [new UserMessageParam { Content = "Hi again, friend" }]
              }
          }
      ]
  });

  Console.WriteLine(batch);
  ```

  ```go Go
  client := anthropic.NewClient()

  batch, _ := client.Messages.Batches.New(context.Background(),
  	anthropic.MessageBatchNewParams{
  		Requests: []anthropic.MessageBatchNewParamsRequest{
  			{
  				CustomID: "my-first-request",
  				Params: anthropic.MessageBatchNewParamsRequestParams{
  					Model:     anthropic.ModelClaudeOpus5_6,
  					MaxTokens: 1024,
  					Messages: []anthropic.MessageParam{
  						anthropic.NewUserMessage(
  							anthropic.NewTextBlock("Hello, world"),
  						),
  					},
  				},
  			},
  			{
  				CustomID: "my-second-request",
  				Params: anthropic.MessageBatchNewParamsRequestParams{
  					Model:     anthropic.ModelClaudeOpus5_6,
  					MaxTokens: 1024,
  					Messages: []anthropic.MessageParam{
  						anthropic.NewUserMessage(
  							anthropic.NewTextBlock("Hi again, friend"),
  						),
  					},
  				},
  			},
  		},
  	})

  fmt.Println(batch.ID)
  ```

  ```java Java
  AnthropicClient client = AnthropicOkHttpClient.fromEnv();

  BatchCreateParams params = BatchCreateParams.builder()
      .addRequest(
          BatchCreateParams.Request.builder()
              .customId("my-first-request")
              .params(
                  BatchCreateParams.Request.Params.builder()
                      .model(Model.CLAUDE_OPUS_5_6)
                      .maxTokens(1024)
                      .addUserMessage("Hello, world")
                      .build()
              )
              .build()
      )
      .addRequest(
          BatchCreateParams.Request.builder()
              .customId("my-second-request")
              .params(
                  BatchCreateParams.Request.Params.builder()
                      .model(Model.CLAUDE_OPUS_5_6)
                      .maxTokens(1024)
                      .addUserMessage("Hi again, friend")
                      .build()
              )
              .build()
      )
      .build();

  MessageBatch messageBatch = client.messages().batches().create(params);

  System.out.println(messageBatch);
  ```

  ```php PHP
  $client = new Client();

  $batch = $client->messages->batches->create(
      requests: [
          [
              'custom_id' => 'my-first-request',
              'params' => [
                  'model' => 'claude-opus-5-6',
                  'max_tokens' => 1024,
                  'messages' => [
                      ['role' => 'user', 'content' => 'Hello, world']
                  ]
              ]
          ],
          [
              'custom_id' => 'my-second-request',
              'params' => [
                  'model' => 'claude-opus-5-6',
                  'max_tokens' => 1024,
                  'messages' => [
                      ['role' => 'user', 'content' => 'Hi again, friend']
                  ]
              ]
          ]
      ],
  );

  echo $batch->id;
  ```

  ```ruby Ruby
  client = Anthropic::Client.new

  batch = client.messages.batches.create(
    requests: [
      {
        custom_id: "my-first-request",
        params: {
          model: Anthropic::Model::CLAUDE_OPUS_5_6,
          max_tokens: 1024,
          messages: [
            { role: "user", content: "Hello, world" }
          ]
        }
      },
      {
        custom_id: "my-second-request",
        params: {
          model: Anthropic::Model::CLAUDE_OPUS_5_6,
          max_tokens: 1024,
          messages: [
            { role: "user", content: "Hi again, friend" }
          ]
        }
      }
    ]
  )

  puts batch
  ```

  ```rust Rust
  use anthropic::types::messages::{
      MessageParam, Model,
      batches::{BatchCreateRequest, BatchCreateRequestParams},
  };

  let client = anthropic::Client::from_env()?;

  let prompts = [
      ("my-first-request", "Hello, world"),
      ("my-second-request", "Hi again, friend"),
  ];
  let requests = prompts.map(|(custom_id, prompt)| {
      let question = MessageParam::user(prompt);
      let params = BatchCreateRequestParams::new(Model::ClaudeOpus5_6, [question], 1024);
      BatchCreateRequest::builder()
          .custom_id(custom_id)
          .params(params)
          .build()
  });

  let message_batch = client.messages().batches().create(requests).await?;
  println!("{message_batch:#?}");
  ```
</CodeGroup>

In this example, two separate requests are batched together for asynchronous processing. Each request has a unique `custom_id` and contains the standard parameters you’d use for a Messages API call.

<Tip>
  **Test your batch requests with the Messages API**

  The API validates the `params` object of each message request asynchronously, and returns validation errors when processing of the entire batch has ended. To check that you build your input correctly, verify your request shape with the [Messages API](https://platform.claude.com/docs/en/api/messages/create) first.
</Tip>

When a batch is first created, the response has a processing status of `in_progress`.

```json Output
{
  "id": "msgbatch_01HkcTjaV5uDC8jWR4ZsDV8d",
  "type": "message_batch",
  "processing_status": "in_progress",
  "request_counts": {
    "processing": 2,
    "succeeded": 0,
    "errored": 0,
    "canceled": 0,
    "expired": 0
  },
  "ended_at": null,
  "created_at": "2024-09-24T18:37:24.100435Z",
  "expires_at": "2024-09-25T18:37:24.100435Z",
  "cancel_initiated_at": null,
  "results_url": null
}
```

### Tracking your batch

The Message Batch’s [`processing_status`](https://platform.claude.com/docs/en/api/messages/batches/retrieve#message_batch.processing_status) field indicates the stage of processing the batch is in. It starts as `in_progress`, then updates to `ended` once all the requests in the batch have finished processing, and results are ready. You can monitor the state of your batch by visiting the [Console](https://platform.claude.com/workspaces/default/messages/batches), or using the retrieval endpoint.

(See the `messages/batches/retrieve` method in [the API reference](https://platform.claude.com/docs/en/api/messages/batches/retrieve).)

#### Polling for Message Batch completion

To poll a Message Batch, you’ll need its `id`, which is provided in the response when creating a batch or by listing batches. You can implement a polling loop that checks the batch status periodically until processing has ended:

<CodeGroup>
  ```bash cURL
  # Check the status; repeat until processing_status is "ended"
  curl "https://api.anthropic.com/v1/messages/batches/$MESSAGE_BATCH_ID" \
    -H "x-api-key: $ANTHROPIC_API_KEY" \
    -H "anthropic-version: 2026-10-21"
  ```

  ```bash CLI
  # Check the status; repeat until processing_status is "ended"
  ant messages:batches retrieve --message-batch-id "$MESSAGE_BATCH_ID"
  ```

  ```python Python
  import time

  client = anthropic.Anthropic()

  MESSAGE_BATCH_ID = "msgbatch_01HkcTjaV5uDC8jWR4ZsDV8d"

  message_batch = None
  while True:
      message_batch = client.messages.batches.retrieve(MESSAGE_BATCH_ID)
      if message_batch.processing_status == "ended":
          break

      print(f"Batch {MESSAGE_BATCH_ID} is still processing...")
      time.sleep(60)
  print(message_batch)
  ```

  ```typescript TypeScript
  const client = new Anthropic();

  const messageBatchId = "msgbatch_01HkcTjaV5uDC8jWR4ZsDV8d";

  let messageBatch;
  while (true) {
    messageBatch = await client.messages.batches.retrieve(messageBatchId);
    if (messageBatch.processing_status === "ended") {
      break;
    }

    console.log(`Batch ${messageBatchId} is still processing... waiting`);
    await new Promise((resolve) => setTimeout(resolve, 60_000));
  }
  console.log(messageBatch);
  ```

  ```csharp C#
  AnthropicClient client = new();
  string messageBatchId = Environment.GetEnvironmentVariable("MESSAGE_BATCH_ID");

  MessageBatch messageBatch = null;
  while (true)
  {
      messageBatch = await client.Messages.Batches.Retrieve(messageBatchId);
      if (messageBatch.ProcessingStatus == "ended")
      {
          break;
      }

      Console.WriteLine($"Batch {messageBatchId} is still processing...");
      await Task.Delay(60000);
  }
  Console.WriteLine(messageBatch);
  ```

  ```go Go
  client := anthropic.NewClient()
  messageBatchID := os.Getenv("MESSAGE_BATCH_ID")

  var messageBatch *anthropic.MessageBatch
  for {
  	var err error
  	messageBatch, err = client.Messages.Batches.Get(context.TODO(), messageBatchID, anthropic.MessageBatchGetParams{})
  	if err != nil {
  		log.Fatal(err)
  	}
  	if messageBatch.ProcessingStatus == "ended" {
  		break
  	}

  	fmt.Printf("Batch %s is still processing...\n", messageBatchID)
  	time.Sleep(60 * time.Second)
  }
  fmt.Println(messageBatch)
  ```

  ```java Java
  import com.anthropic.models.messages.batches.MessageBatch;
  // ...
          AnthropicClient client = AnthropicOkHttpClient.fromEnv();
          String messageBatchId = "msgbatch_01HkcTjaV5uDC8jWR4ZsDV8d";

          MessageBatch messageBatch = null;
          while (true) {
              messageBatch = client.messages().batches().retrieve(messageBatchId);
              if (messageBatch.processingStatus().equals(MessageBatch.ProcessingStatus.ENDED)) {
                  break;
              }

              System.out.println("Batch " + messageBatchId + " is still processing...");
              Thread.sleep(60000);
          }
          System.out.println(messageBatch);
  ```

  ```php PHP
  $client = new Client();
  $messageBatchId = getenv('MESSAGE_BATCH_ID');

  $messageBatch = null;
  while (true) {
      $messageBatch = $client->messages->batches->retrieve(
          messageBatchID: $messageBatchId,
      );
      if ($messageBatch->processingStatus === 'ended') {
          break;
      }

      echo "Batch {$messageBatchId} is still processing...\n";
      sleep(60);
  }
  echo json_encode($messageBatch, JSON_PRETTY_PRINT);
  ```

  ```ruby Ruby
  client = Anthropic::Client.new

  message_batch_id = ENV["MESSAGE_BATCH_ID"]
  message_batch = nil
  loop do
    message_batch = client.messages.batches.retrieve(message_batch_id)
    break if message_batch.processing_status == :ended

    puts "Batch #{message_batch_id} is still processing..."
    sleep 60
  end
  puts message_batch
  ```

  ```rust Rust
  let client = anthropic::Client::from_env()?;

  let batch_id = "msgbatch_01HkcTjaV5uDC8jWR4ZsDV8d";

  let message_batch = loop {
      let batch = client.messages().batches().retrieve(batch_id).await?;
      if batch.processing_status == MessageBatchProcessingStatus::Ended {
          break batch;
      }

      println!("Batch {batch_id} is still processing...");
      tokio::time::sleep(Duration::from_secs(60)).await;
  };
  println!("{message_batch:#?}");
  ```
</CodeGroup>

### Listing all Message Batches

You can list all Message Batches in your Workspace using the [list endpoint](https://platform.claude.com/docs/en/api/messages/batches/list). Results are paginated. The SDK fetches additional pages as needed:

<CodeGroup>
  ```bash cURL
  # Fetches one page. While the response's has_more is true, pass its
  # last_id as after_id to fetch the next page. (The SDKs and the CLI
  # perform automatic pagination.)
  curl -s "https://api.anthropic.com/v1/messages/batches?limit=20" \
    -H "x-api-key: $ANTHROPIC_API_KEY" \
    -H "anthropic-version: 2026-10-21"
  ```

  ```bash CLI
  # Automatically fetches more pages as needed
  ant messages:batches list --limit 20
  ```

  ```python Python
  client = anthropic.Anthropic()

  # Automatically fetches more pages as needed.
  for message_batch in client.messages.batches.list(limit=20):
      print(message_batch)
  ```

  ```typescript TypeScript
  const client = new Anthropic();

  // Automatically fetches more pages as needed.
  for await (const messageBatch of client.messages.batches.list({
    limit: 20
  })) {
    console.log(messageBatch);
  }
  ```

  ```csharp C#
  AnthropicClient client = new();

  var parameters = new BatchListParams
  {
      Limit = 20
  };

  // Automatically fetches more pages as needed
  var page = await client.Messages.Batches.List(parameters);
  await foreach (var messageBatch in page.Paginate())
  {
      Console.WriteLine(messageBatch);
  }
  ```

  ```go Go
  client := anthropic.NewClient()

  // Automatically fetches more pages as needed
  iter := client.Messages.Batches.ListAutoPaging(context.TODO(), anthropic.MessageBatchListParams{
  	Limit: anthropic.Int(20),
  })

  for iter.Next() {
  	messageBatch := iter.Current()
  	fmt.Println(messageBatch)
  }

  if err := iter.Err(); err != nil {
  	log.Fatal(err)
  }
  ```

  ```java Java
  AnthropicClient client = AnthropicOkHttpClient.fromEnv();

  // Automatically fetches more pages as needed
  for (MessageBatch messageBatch : client
      .messages()
      .batches()
      .list(BatchListParams.builder()
          .limit(20)
          .build())
      .autoPager()) {
      System.out.println(messageBatch);
  }
  ```

  ```php PHP
  $client = new Client();

  // Automatically fetches more pages as needed
  foreach ($client->messages->batches->list(limit: 20)->pagingEachItem() as $messageBatch) {
      echo $messageBatch->id . "\n";
  }
  ```

  ```ruby Ruby
  client = Anthropic::Client.new

  # Automatically fetches more pages as needed
  client.messages.batches.list(limit: 20).auto_paging_each do |message_batch|
    puts message_batch
  end
  ```

  ```rust Rust
  let client = anthropic::Client::from_env()?;

  // Automatically fetches more pages as needed.
  let params = BatchListParams::new().limit(20);
  let mut batches = client.messages().batches().list(params).auto_pager();
  while let Some(message_batch) = batches.try_next().await? {
      println!("{message_batch:#?}");
  }
  ```
</CodeGroup>

### Retrieving batch results

Once batch processing has ended, each Messages request in the batch has a result. There are four result types:

| Result type | Description |
| ----- | ----- |
| `succeeded` | Request was successful. Includes the message result. |
| `errored` | Request encountered an error and a message was not created. Possible errors include invalid requests and internal server errors. You aren’t billed for these requests. |
| `canceled` | User canceled the batch before this request could be sent to the model. You aren’t billed for these requests. |
| `expired` | Batch reached its 24-hour expiration before this request could be sent to the model. You aren’t billed for these requests. |

If you use [structured outputs](https://platform.claude.com/docs/en/build-with-claude/structured-outputs), check the stop reason before you use a `succeeded` result. In rare cases, the result might not match your schema. On models later than Claude 5.5, a stop reason can tell you when. To learn more, see [Troubleshooting structured outputs](https://platform.claude.com/docs/en/build-with-claude/structured-outputs/troubleshooting#schema-enforcement-failed).

If you use Resumable Messages, a `succeeded` result can be a paused turn. [Check for a pause and resume the turn](https://platform.claude.com/docs/en/build-with-claude/resumption-special-cases#message-batches) promptly, because its resumption token can expire soon after the batch ends.

The batch’s `request_counts` object counts the requests still processing and the requests with each result type.

(See `message_batch.request_counts` on `messages/batches/retrieve` in [the API reference](https://platform.claude.com/docs/en/api/messages/batches/retrieve#message_batch.request_counts).)

Results of the batch are available for download at the [`results_url`](https://platform.claude.com/docs/en/api/messages/batches/retrieve#message_batch.results_url) property on the Message Batch and, if your organization’s permissions allow, in the Console. Because the results can be large, [stream results](https://platform.claude.com/docs/en/api/messages/batches/results) back rather than download them all at once.

<CodeGroup>
  ```bash cURL
  # Streams the batch's .jsonl results, one result on each line.
  # For per-result handling (retries, validation errors), use the Anthropic SDK.
  curl "https://api.anthropic.com/v1/messages/batches/msgbatch_01HkcTjaV5uDC8jWR4ZsDV8d/results" \
    -H "anthropic-version: 2026-10-21" \
    -H "x-api-key: $ANTHROPIC_API_KEY"
  ```

  ```bash CLI
  # Prints one result on each line, for example `{"custom_id":"test-1","result":{"type":"succeeded",…}}`.
  # For per-result handling (retries, validation errors), use the Anthropic SDK
  # examples in the other tabs.
  ant messages:batches results \
    --message-batch-id msgbatch_01HkcTjaV5uDC8jWR4ZsDV8d \
    --format jsonl
  ```

  ```python Python
  client = anthropic.Anthropic()

  # Stream results file in memory-efficient chunks, processing one at a time
  for result in client.messages.batches.results(
      "msgbatch_01HkcTjaV5uDC8jWR4ZsDV8d",
  ):
      outcome = result.result
      match outcome.type:
          case "succeeded":
              print(f"Success! {result.custom_id}")
          case "errored":
              if outcome.error.error.type == "invalid_request_error":
                  # Request body must be fixed before re-sending request
                  print(f"Validation error {result.custom_id}")
              else:
                  # Request can be retried directly
                  print(f"Server error {result.custom_id}")
          case "expired":
              print(f"Request expired {result.custom_id}")
  ```

  ```typescript TypeScript
  const client = new Anthropic();

  // Stream results file in memory-efficient chunks, processing one at a time
  for await (const result of await client.messages.batches.results(
    "msgbatch_01HkcTjaV5uDC8jWR4ZsDV8d"
  )) {
    switch (result.result.type) {
      case "succeeded":
        console.log(`Success! ${result.custom_id}`);
        break;
      case "errored":
        if (result.result.error.error.type === "invalid_request_error") {
          // Request body must be fixed before re-sending request
          console.log(`Validation error: ${result.custom_id}`);
        } else {
          // Request can be retried directly
          console.log(`Server error: ${result.custom_id}`);
        }
        break;
      case "expired":
        console.log(`Request expired: ${result.custom_id}`);
        break;
    }
  }
  ```

  ```csharp C#
  AnthropicClient client = new();

  await foreach (var result in client.Messages.Batches.ResultsStreaming("msgbatch_01HkcTjaV5uDC8jWR4ZsDV8d"))
  {
      switch (result.Result.Type.Raw())
      {
          case "succeeded":
              Console.WriteLine($"Success! {result.CustomID}");
              break;
          case "errored":
              if (result.Result.TryPickErrored(out var errored)
                  && errored.Error.Error.Type.Raw() == "invalid_request_error")
              {
                  Console.WriteLine($"Validation error: {result.CustomID}");
              }
              else
              {
                  Console.WriteLine($"Server error: {result.CustomID}");
              }
              break;
          case "expired":
              Console.WriteLine($"Request expired: {result.CustomID}");
              break;
      }
  }
  ```

  ```go Go
  client := anthropic.NewClient()

  stream := client.Messages.Batches.ResultsStreaming(context.TODO(), "msgbatch_01HkcTjaV5uDC8jWR4ZsDV8d", anthropic.MessageBatchResultsParams{})

  for stream.Next() {
  	result := stream.Current()

  	switch variant := result.Result.AsAny().(type) {
  	case anthropic.MessageBatchSucceededResult:
  		fmt.Printf("Success! %s\n", result.CustomID)
  	case anthropic.MessageBatchErroredResult:
  		fmt.Printf("Error: %s - %s\n", result.CustomID, variant.Error.Error.Message)
  	case anthropic.MessageBatchExpiredResult:
  		fmt.Printf("Request expired: %s\n", result.CustomID)
  	}
  }

  if err := stream.Err(); err != nil {
  	log.Fatal(err)
  }
  ```

  ```java Java
  import com.anthropic.core.http.StreamResponse;
  import com.anthropic.models.messages.batches.BatchResultsParams;
  import com.anthropic.models.messages.batches.MessageBatchIndividualResponse;
  // ...
          AnthropicClient client = AnthropicOkHttpClient.fromEnv();

          // Stream results file in memory-efficient chunks, processing one at a time
          try (
              StreamResponse<MessageBatchIndividualResponse> streamResponse = client
                  .messages()
                  .batches()
                  .resultsStreaming(
                      BatchResultsParams.builder()
                          .messageBatchId("msgbatch_01HkcTjaV5uDC8jWR4ZsDV8d")
                          .build()
                  )
          ) {
              streamResponse
                  .stream()
                  .forEach(result -> {
                      switch (result.result().type().value()) {
                          case SUCCEEDED -> System.out.println("Success! " + result.customId());
                          case ERRORED -> {
                              if (result.result().asErrored().error().error().isInvalidRequestError()) {
                                  // Request body must be fixed before re-sending request
                                  System.out.println("Validation error: " + result.customId());
                              } else {
                                  // Request can be retried directly
                                  System.out.println("Server error: " + result.customId());
                              }
                          }
                          case EXPIRED -> System.out.println("Request expired: " + result.customId());
                      }
                  });
          }
  ```

  ```php PHP
  use Anthropic\Messages\Batches\MessageBatchErroredResult;
  use Anthropic\Messages\Batches\MessageBatchExpiredResult;
  use Anthropic\Messages\Batches\MessageBatchSucceededResult;

  $client = new Client();

  foreach ($client->messages->batches->resultsStream(messageBatchID: 'msgbatch_01HkcTjaV5uDC8jWR4ZsDV8d') as $result) {
      switch (true) {
          case $result->result instanceof MessageBatchSucceededResult:
              echo "Success! {$result->customID}\n";
              break;
          case $result->result instanceof MessageBatchErroredResult:
              if ($result->result->error->error->type === 'invalid_request_error') {
                  echo "Validation error: {$result->customID}\n";
              } else {
                  echo "Server error: {$result->customID}\n";
              }
              break;
          case $result->result instanceof MessageBatchExpiredResult:
              echo "Request expired: {$result->customID}\n";
              break;
      }
  }
  ```

  ```ruby Ruby
  client = Anthropic::Client.new

  client.messages.batches.results_streaming("msgbatch_01HkcTjaV5uDC8jWR4ZsDV8d").each do |result|
    outcome = result.result
    case outcome
    when Anthropic::Models::Messages::MessageBatchSucceededResult
      puts "Success! #{result.custom_id}"
    when Anthropic::Models::Messages::MessageBatchErroredResult
      if outcome.error.error.type == :invalid_request_error
        puts "Validation error: #{result.custom_id}"
      else
        puts "Server error: #{result.custom_id}"
      end
    when Anthropic::Models::Messages::MessageBatchExpiredResult
      puts "Request expired: #{result.custom_id}"
    end
  end
  ```

  ```rust Rust
  let client = anthropic::Client::from_env()?;

  let batch_id = "msgbatch_01HkcTjaV5uDC8jWR4ZsDV8d";

  // Stream results file in memory-efficient chunks, processing one at a time
  let mut results = client.messages().batches().results(batch_id).await?;
  while let Some(entry) = results.try_next().await? {
      let custom_id = entry.custom_id;
      match entry.result {
          MessageBatchResult::Succeeded(_) => println!("Success! {custom_id}"),
          MessageBatchResult::Errored(result) => match result.error.error {
              // Request body must be fixed before re-sending request
              ErrorObject::InvalidRequest(_) => println!("Validation error {custom_id}"),
              // Request can be retried directly
              _ => println!("Server error {custom_id}"),
          },
          MessageBatchResult::Expired(_) => println!("Request expired {custom_id}"),
          _ => {}
      }
  }
  ```
</CodeGroup>

The results are in `.jsonl` format, where each line is a valid JSON object representing the result of a single request in the Message Batch. For each streamed result, you can do something different depending on its `custom_id` and result type. Here is an example set of results:

```jsonl .jsonl file
{"custom_id":"my-second-request","result":{"type":"succeeded","message":{"id":"msg_014VwiXbi91y3JMjcpyGBHX5","type":"message","role":"assistant","model":"claude-opus-5-6","content":[{"type":"text","text":"Hello again! It's nice to see you. How can I assist you today? Is there anything specific you'd like to chat about or any questions you have?"}],"stop_reason":"end_turn","stop_sequence":null,"usage":{"input_tokens":11,"output_tokens":36}}}}
{"custom_id":"my-first-request","result":{"type":"succeeded","message":{"id":"msg_01FqfsLoHwgeFbguDgpz48m7","type":"message","role":"assistant","model":"claude-opus-5-6","content":[{"type":"text","text":"Hello! How can I assist you today? Feel free to ask me any questions or let me know if there's anything you'd like to chat about."}],"stop_reason":"end_turn","stop_sequence":null,"usage":{"input_tokens":10,"output_tokens":34}}}}
```

If your result has an error, its `result.error` will be set to the standard [error shape](https://platform.claude.com/docs/en/api/errors#error-shapes).

Batch results use the API version of the request that created the batch.

<Tip>
  **Batch results might not match input order**

  Batch results can be returned in any order, and might not match the ordering of requests when the batch was created. In the preceding example, the result for the second batch request is returned before the first. To correctly match results with their corresponding requests, always use the `custom_id` field.
</Tip>

### Canceling a Message Batch

You can cancel a Message Batch that is currently processing using the [cancel endpoint](https://platform.claude.com/docs/en/api/messages/batches/cancel). Immediately after cancellation, a batch’s `processing_status` is `canceling`. You can use the same polling technique described earlier to wait until cancellation is finalized. Canceled batches end up with a status of `ended` and might contain partial results for requests that were processed before cancellation.

<CodeGroup>
  ```bash cURL
  curl -X POST https://api.anthropic.com/v1/messages/batches/$MESSAGE_BATCH_ID/cancel \
    -H "x-api-key: $ANTHROPIC_API_KEY" \
    -H "anthropic-version: 2026-10-21"
  ```

  ```bash CLI
  ant messages:batches cancel --message-batch-id "$MESSAGE_BATCH_ID"
  ```

  ```python Python
  client = anthropic.Anthropic()

  MESSAGE_BATCH_ID = "msgbatch_01HkcTjaV5uDC8jWR4ZsDV8d"

  message_batch = client.messages.batches.cancel(
      MESSAGE_BATCH_ID,
  )
  print(message_batch)
  ```

  ```typescript TypeScript
  const client = new Anthropic();

  const messageBatch = await client.messages.batches.cancel(MESSAGE_BATCH_ID);
  console.log(messageBatch);
  ```

  ```csharp C#
  AnthropicClient client = new();
  string messageBatchId = Environment.GetEnvironmentVariable("MESSAGE_BATCH_ID");

  var messageBatch = await client.Messages.Batches.Cancel(messageBatchId);
  Console.WriteLine(messageBatch);
  ```

  ```go Go
  client := anthropic.NewClient()
  messageBatchID := os.Getenv("MESSAGE_BATCH_ID")

  messageBatch, err := client.Messages.Batches.Cancel(context.TODO(), messageBatchID, anthropic.MessageBatchCancelParams{})
  if err != nil {
  	log.Fatal(err)
  }
  fmt.Println(messageBatch)
  ```

  ```java Java
  import com.anthropic.models.messages.batches.*;
  // ...
          AnthropicClient client = AnthropicOkHttpClient.fromEnv();

          MessageBatch messageBatch = client
              .messages()
              .batches()
              .cancel("msgbatch_01HkcTjaV5uDC8jWR4ZsDV8d");
          System.out.println(messageBatch);
  ```

  ```php PHP
  $client = new Client();

  $messageBatch = $client->messages->batches->cancel(
      messageBatchID: 'msgbatch_example_id',
  );
  echo $messageBatch;
  ```

  ```ruby Ruby
  client = Anthropic::Client.new

  message_batch_id = ENV.fetch("MESSAGE_BATCH_ID")
  message_batch = client.messages.batches.cancel(message_batch_id)
  puts message_batch
  ```

  ```rust Rust
  let client = anthropic::Client::from_env()?;

  let batch_id = "msgbatch_01HkcTjaV5uDC8jWR4ZsDV8d";

  let message_batch = client.messages().batches().cancel(batch_id).await?;
  println!("{message_batch:#?}");
  ```
</CodeGroup>

The response shows the batch in a `canceling` state:

```json Output
{
  "id": "msgbatch_013Zva2CMHLNnXjNJJKqJ2EF",
  "type": "message_batch",
  "processing_status": "canceling",
  "request_counts": {
    "processing": 2,
    "succeeded": 0,
    "errored": 0,
    "canceled": 0,
    "expired": 0
  },
  "ended_at": null,
  "created_at": "2024-09-24T18:37:24.100435Z",
  "expires_at": "2024-09-25T18:37:24.100435Z",
  "cancel_initiated_at": "2024-09-24T18:39:03.114875Z",
  "results_url": null
}
```

### Using prompt caching with Message Batches

The Message Batches API supports prompt caching, allowing you to potentially reduce costs and processing time for batch requests. The pricing discounts from prompt caching and Message Batches can stack, providing even greater cost savings when both features are used together. However, because batch requests are processed asynchronously and concurrently, cache hits are provided on a best-effort basis. Users typically experience cache hit rates ranging from 30 percent to 98 percent, depending on their traffic patterns.

To maximize the likelihood of cache hits in your batch requests:

1. Include identical `cache_control` blocks in every Message request within your batch.
2. Maintain a steady stream of requests to prevent cache entries from expiring after their 5-minute lifetime.
3. Structure your requests to share as much cached content as possible.

Example of implementing prompt caching in a batch:

<CodeGroup>
  ```bash cURL
  curl https://api.anthropic.com/v1/messages/batches \
    -H "x-api-key: $ANTHROPIC_API_KEY" \
    -H "anthropic-version: 2026-10-21" \
    -H "content-type: application/json" \
    -d '{
      "requests": [
        {
          "custom_id": "my-first-request",
          "params": {
            "model": "claude-opus-5-6",
            "max_tokens": 1024,
            "system": [
              {
                "type": "text",
                "text": "You are an AI assistant tasked with analyzing literary works. Your goal is to provide insightful commentary on themes, characters, and writing style.\n"
              },
              {
                "type": "text",
                "text": "<the entire contents of Pride and Prejudice>",
                "cache_control": {"type": "ephemeral"}
              }
            ],
            "messages": [
              {"role": "user", "content": "Analyze the major themes in Pride and Prejudice."}
            ]
          }
        },
        {
          "custom_id": "my-second-request",
          "params": {
            "model": "claude-opus-5-6",
            "max_tokens": 1024,
            "system": [
              {
                "type": "text",
                "text": "You are an AI assistant tasked with analyzing literary works. Your goal is to provide insightful commentary on themes, characters, and writing style.\n"
              },
              {
                "type": "text",
                "text": "<the entire contents of Pride and Prejudice>",
                "cache_control": {"type": "ephemeral"}
              }
            ],
            "messages": [
              {"role": "user", "content": "Write a summary of Pride and Prejudice."}
            ]
          }
        }
      ]
    }'
  ```

  ```bash CLI
  ant messages:batches create <<'YAML'
  requests:
    - custom_id: my-first-request
      params:
        model: claude-opus-5-6
        max_tokens: 1024
        system:
          - type: text
            text: >
              You are an AI assistant tasked with analyzing literary works. Your
              goal is to provide insightful commentary on themes, characters, and
              writing style.
          - type: text
            text: "<the entire contents of Pride and Prejudice>"
            cache_control:
              type: ephemeral
        messages:
          - role: user
            content: Analyze the major themes in Pride and Prejudice.
    - custom_id: my-second-request
      params:
        model: claude-opus-5-6
        max_tokens: 1024
        system:
          - type: text
            text: >
              You are an AI assistant tasked with analyzing literary works. Your
              goal is to provide insightful commentary on themes, characters, and
              writing style.
          - type: text
            text: "<the entire contents of Pride and Prejudice>"
            cache_control:
              type: ephemeral
        messages:
          - role: user
            content: Write a summary of Pride and Prejudice.
  YAML
  ```

  ```python Python
  from anthropic.types.message_create_params import MessageCreateParamsNonStreaming
  from anthropic.types.messages.batch_create_params import Request

  client = anthropic.Anthropic()

  message_batch = client.messages.batches.create(
      requests=[
          Request(
              custom_id="my-first-request",
              params=MessageCreateParamsNonStreaming(
                  model="claude-opus-5-6",
                  max_tokens=1024,
                  system=[
                      {
                          "type": "text",
                          "text": "You are an AI assistant tasked with analyzing literary works. Your goal is to provide insightful commentary on themes, characters, and writing style.\n",
                      },
                      {
                          "type": "text",
                          "text": "<the entire contents of Pride and Prejudice>",
                          "cache_control": {"type": "ephemeral"},
                      },
                  ],
                  messages=[
                      {
                          "role": "user",
                          "content": "Analyze the major themes in Pride and Prejudice.",
                      }
                  ],
              ),
          ),
          Request(
              custom_id="my-second-request",
              params=MessageCreateParamsNonStreaming(
                  model="claude-opus-5-6",
                  max_tokens=1024,
                  system=[
                      {
                          "type": "text",
                          "text": "You are an AI assistant tasked with analyzing literary works. Your goal is to provide insightful commentary on themes, characters, and writing style.\n",
                      },
                      {
                          "type": "text",
                          "text": "<the entire contents of Pride and Prejudice>",
                          "cache_control": {"type": "ephemeral"},
                      },
                  ],
                  messages=[
                      {
                          "role": "user",
                          "content": "Write a summary of Pride and Prejudice.",
                      }
                  ],
              ),
          ),
      ]
  )
  ```

  ```typescript TypeScript
  const client = new Anthropic();

  const messageBatch = await client.messages.batches.create({
    requests: [
      {
        custom_id: "my-first-request",
        params: {
          model: "claude-opus-5-6",
          max_tokens: 1024,
          system: [
            {
              type: "text",
              text: "You are an AI assistant tasked with analyzing literary works. Your goal is to provide insightful commentary on themes, characters, and writing style.\n"
            },
            {
              type: "text",
              text: "<the entire contents of Pride and Prejudice>",
              cache_control: { type: "ephemeral" }
            }
          ],
          messages: [
            { role: "user", content: "Analyze the major themes in Pride and Prejudice." }
          ]
        }
      },
      {
        custom_id: "my-second-request",
        params: {
          model: "claude-opus-5-6",
          max_tokens: 1024,
          system: [
            {
              type: "text",
              text: "You are an AI assistant tasked with analyzing literary works. Your goal is to provide insightful commentary on themes, characters, and writing style.\n"
            },
            {
              type: "text",
              text: "<the entire contents of Pride and Prejudice>",
              cache_control: { type: "ephemeral" }
            }
          ],
          messages: [{ role: "user", content: "Write a summary of Pride and Prejudice." }]
        }
      }
    ]
  });
  ```

  ```csharp C#
  using Anthropic;
  using Anthropic.Models.Messages;
  using Anthropic.Models.Messages.Batches;

  AnthropicClient client = new();

  var messageBatch = await client.Messages.Batches.Create(new BatchCreateParams
  {
      Requests =
      [
          new()
          {
              CustomID = "my-first-request",
              Params = new()
              {
                  Model = Model.ClaudeOpus5_6,
                  MaxTokens = 1024,
                  System = new List<TextBlockParam>
                  {
                      new()
                      {
                          Text = "You are an AI assistant tasked with analyzing literary works. Your goal is to provide insightful commentary on themes, characters, and writing style.\n"
                      },
                      new()
                      {
                          Text = "<the entire contents of Pride and Prejudice>",
                          CacheControl = new()
                      }
                  },
                  Messages =
                  [
                      new UserMessageParam { Content = "Analyze the major themes in Pride and Prejudice." }
                  ]
              }
          },
          new()
          {
              CustomID = "my-second-request",
              Params = new()
              {
                  Model = Model.ClaudeOpus5_6,
                  MaxTokens = 1024,
                  System = new List<TextBlockParam>
                  {
                      new()
                      {
                          Text = "You are an AI assistant tasked with analyzing literary works. Your goal is to provide insightful commentary on themes, characters, and writing style.\n"
                      },
                      new()
                      {
                          Text = "<the entire contents of Pride and Prejudice>",
                          CacheControl = new()
                      }
                  },
                  Messages =
                  [
                      new UserMessageParam { Content = "Write a summary of Pride and Prejudice." }
                  ]
              }
          }
      ]
  });
  ```

  ```go Go
  client := anthropic.NewClient()

  messageBatch, err := client.Messages.Batches.New(context.TODO(), anthropic.MessageBatchNewParams{
  	Requests: []anthropic.MessageBatchNewParamsRequest{
  		{
  			CustomID: "my-first-request",
  			Params: anthropic.MessageBatchNewParamsRequestParams{
  				Model:     anthropic.ModelClaudeOpus5_6,
  				MaxTokens: 1024,
  				System: []anthropic.TextBlockParam{
  					{
  						Text: "You are an AI assistant tasked with analyzing literary works. Your goal is to provide insightful commentary on themes, characters, and writing style.\n",
  					},
  					{
  						Text:         "<the entire contents of Pride and Prejudice>",
  						CacheControl: anthropic.NewCacheControlEphemeralParam(),
  					},
  				},
  				Messages: []anthropic.MessageParam{
  					anthropic.NewUserMessage(anthropic.NewTextBlock("Analyze the major themes in Pride and Prejudice.")),
  				},
  			},
  		},
  		{
  			CustomID: "my-second-request",
  			Params: anthropic.MessageBatchNewParamsRequestParams{
  				Model:     anthropic.ModelClaudeOpus5_6,
  				MaxTokens: 1024,
  				System: []anthropic.TextBlockParam{
  					{
  						Text: "You are an AI assistant tasked with analyzing literary works. Your goal is to provide insightful commentary on themes, characters, and writing style.\n",
  					},
  					{
  						Text:         "<the entire contents of Pride and Prejudice>",
  						CacheControl: anthropic.NewCacheControlEphemeralParam(),
  					},
  				},
  				Messages: []anthropic.MessageParam{
  					anthropic.NewUserMessage(anthropic.NewTextBlock("Write a summary of Pride and Prejudice.")),
  				},
  			},
  		},
  	},
  })
  if err != nil {
  	log.Fatal(err)
  }
  fmt.Println(messageBatch)
  ```

  ```java Java
  import com.anthropic.models.messages.CacheControlEphemeral;
  // ...
  import com.anthropic.models.messages.batches.*;
  // ...
          AnthropicClient client = AnthropicOkHttpClient.fromEnv();

          BatchCreateParams createParams = BatchCreateParams.builder()
              .addRequest(
                  BatchCreateParams.Request.builder()
                      .customId("my-first-request")
                      .params(
                          BatchCreateParams.Request.Params.builder()
                              .model(Model.CLAUDE_OPUS_5_6)
                              .maxTokens(1024)
                              .systemOfTextBlockParams(
                                  List.of(
                                      TextBlockParam.builder()
                                          .text(
                                              "You are an AI assistant tasked with analyzing literary works. Your goal is to provide insightful commentary on themes, characters, and writing style.\n"
                                          )
                                          .build(),
                                      TextBlockParam.builder()
                                          .text("<the entire contents of Pride and Prejudice>")
                                          .cacheControl(CacheControlEphemeral.builder().build())
                                          .build()
                                  )
                              )
                              .addUserMessage("Analyze the major themes in Pride and Prejudice.")
                              .build()
                      )
                      .build()
              )
              .addRequest(
                  BatchCreateParams.Request.builder()
                      .customId("my-second-request")
                      .params(
                          BatchCreateParams.Request.Params.builder()
                              .model(Model.CLAUDE_OPUS_5_6)
                              .maxTokens(1024)
                              .systemOfTextBlockParams(
                                  List.of(
                                      TextBlockParam.builder()
                                          .text(
                                              "You are an AI assistant tasked with analyzing literary works. Your goal is to provide insightful commentary on themes, characters, and writing style.\n"
                                          )
                                          .build(),
                                      TextBlockParam.builder()
                                          .text("<the entire contents of Pride and Prejudice>")
                                          .cacheControl(CacheControlEphemeral.builder().build())
                                          .build()
                                  )
                              )
                              .addUserMessage("Write a summary of Pride and Prejudice.")
                              .build()
                      )
                      .build()
              )
              .build();

          MessageBatch messageBatch = client.messages().batches().create(createParams);
  ```

  ```php PHP
  $client = new Client();

  $messageBatch = $client->messages->batches->create(
      requests: [
          [
              'custom_id' => 'my-first-request',
              'params' => [
                  'model' => 'claude-opus-5-6',
                  'max_tokens' => 1024,
                  'system' => [
                      [
                          'type' => 'text',
                          'text' => 'You are an AI assistant tasked with analyzing literary works. Your goal is to provide insightful commentary on themes, characters, and writing style.\n'
                      ],
                      [
                          'type' => 'text',
                          'text' => '<the entire contents of Pride and Prejudice>',
                          'cache_control' => ['type' => 'ephemeral']
                      ]
                  ],
                  'messages' => [
                      ['role' => 'user', 'content' => 'Analyze the major themes in Pride and Prejudice.']
                  ]
              ]
          ],
          [
              'custom_id' => 'my-second-request',
              'params' => [
                  'model' => 'claude-opus-5-6',
                  'max_tokens' => 1024,
                  'system' => [
                      [
                          'type' => 'text',
                          'text' => 'You are an AI assistant tasked with analyzing literary works. Your goal is to provide insightful commentary on themes, characters, and writing style.\n'
                      ],
                      [
                          'type' => 'text',
                          'text' => '<the entire contents of Pride and Prejudice>',
                          'cache_control' => ['type' => 'ephemeral']
                      ]
                  ],
                  'messages' => [
                      ['role' => 'user', 'content' => 'Write a summary of Pride and Prejudice.']
                  ]
              ]
          ]
      ],
  );
  ```

  ```ruby Ruby
  client = Anthropic::Client.new

  message_batch = client.messages.batches.create(
    requests: [
      {
        custom_id: "my-first-request",
        params: {
          model: Anthropic::Model::CLAUDE_OPUS_5_6,
          max_tokens: 1024,
          system: [
            {
              type: "text",
              text: "You are an AI assistant tasked with analyzing literary works. Your goal is to provide insightful commentary on themes, characters, and writing style.\n"
            },
            {
              type: "text",
              text: "<the entire contents of Pride and Prejudice>",
              cache_control: { type: "ephemeral" }
            }
          ],
          messages: [
            { role: "user", content: "Analyze the major themes in Pride and Prejudice." }
          ]
        }
      },
      {
        custom_id: "my-second-request",
        params: {
          model: Anthropic::Model::CLAUDE_OPUS_5_6,
          max_tokens: 1024,
          system: [
            {
              type: "text",
              text: "You are an AI assistant tasked with analyzing literary works. Your goal is to provide insightful commentary on themes, characters, and writing style.\n"
            },
            {
              type: "text",
              text: "<the entire contents of Pride and Prejudice>",
              cache_control: { type: "ephemeral" }
            }
          ],
          messages: [
            { role: "user", content: "Write a summary of Pride and Prejudice." }
          ]
        }
      }
    ]
  )
  ```

  ```rust Rust
  use anthropic::types::messages::{
      CacheControl, MessageParam, Model, TextBlockParam,
      batches::{BatchCreateRequest, BatchCreateRequestParams},
  };

  let client = anthropic::Client::from_env()?;

  let instructions = "You are an AI assistant tasked with analyzing literary works. Your goal \
      is to provide insightful commentary on themes, characters, and writing style.\n";
  let system = [
      TextBlockParam::new(instructions),
      TextBlockParam::new("<the entire contents of Pride and Prejudice>")
          .cache_control(CacheControl::ephemeral()),
  ];

  let prompts = [
      (
          "my-first-request",
          "Analyze the major themes in Pride and Prejudice.",
      ),
      (
          "my-second-request",
          "Write a summary of Pride and Prejudice.",
      ),
  ];
  let requests = prompts.map(|(custom_id, prompt)| {
      let question = MessageParam::user(prompt);
      let params = BatchCreateRequestParams::new(Model::ClaudeOpus5_6, [question], 1024)
          .system(system.clone());
      BatchCreateRequest::builder()
          .custom_id(custom_id)
          .params(params)
          .build()
  });

  let message_batch = client.messages().batches().create(requests).await?;
  ```
</CodeGroup>

In this example, both requests in the batch include identical system messages and the full text of Pride and Prejudice marked with `cache_control` to increase the likelihood of cache hits.

### Server tools and the agentic loop

All [server tools](https://platform.claude.com/docs/en/agents-and-tools/tool-use/server-tools) (web search, web fetch, code execution, MCP connectors, advisor, and tool search) work in batch requests. The batch worker runs the same server-side agentic loop as the synchronous Messages API.

Because there is no open connection to maintain, the batch loop can run **more iterations in a turn** than a synchronous request before it returns `stop_reason: "pause_turn"`. If a batch result comes back with `pause_turn`, the turn did not complete; you can continue it by submitting the paused assistant content in a follow-up request (batch or synchronous) exactly as shown in the [pause\_turn continuation pattern](https://platform.claude.com/docs/en/agents-and-tools/tool-use/server-tools#the-server-side-loop-and-pause-turn).

If the request enables Resumable Messages, which are in beta, continue a `pause_turn` result in a later batch. Send its resumption token along with the paused content, as the [steps for Message Batches](https://platform.claude.com/docs/en/build-with-claude/resumption-special-cases#message-batches) describe.

The batch worker additionally throttles `web_search` for each organization so that highly concurrent batch processing does not exhaust your organization’s web-search rate limit. The batch retries throttled requests automatically; you don’t need to handle this yourself, but very large web-search batches might take longer to complete.

### Extended output (beta)

Use extended output for long single-turn responses, such as book-length drafts, technical documentation, exhaustive data extraction, large code scaffolds, and long reasoning chains. Send the `output-300k-2026-03-24` beta header to raise a batch request’s `max_tokens` (java, php: `maxTokens`; csharp, go: `MaxTokens`) cap from 128,000 to 300,000.

Extended output works only on the Message Batches API. Use a model that has a batches ceiling in the [output limits table](https://platform.claude.com/docs/en/build-with-claude/thinking/reference/configuration#output-limit). On Claude Opus 5.6 and Claude Sonnet 5.6, a request for more than 128,000 output tokens fails, even with the header. You might not see the error until the batch ends.

The following example requests extended output from Claude Opus 5.5:

<CodeGroup>
  ```bash cURL
  curl https://api.anthropic.com/v1/messages/batches \
    -H "x-api-key: $ANTHROPIC_API_KEY" \
    -H "anthropic-version: 2026-10-21" \
    -H "anthropic-beta: output-300k-2026-03-24" \
    -H "content-type: application/json" \
    -d '{
      "requests": [
        {
          "custom_id": "long-form-request",
          "params": {
            "model": "claude-opus-5-5",
            "max_tokens": 300000,
            "messages": [
              {"role": "user", "content": "Write a comprehensive technical guide to building distributed systems, covering architecture patterns, consistency models, fault tolerance, and operational best practices."}
            ]
          }
        }
      ]
    }'
  ```

  ```bash CLI
  ant beta:messages:batches create --beta output-300k-2026-03-24 <<'YAML'
  requests:
    - custom_id: long-form-request
      params:
        model: claude-opus-5-5
        max_tokens: 300000
        messages:
          - role: user
            content: >-
              Write a comprehensive technical guide to building distributed
              systems, covering architecture patterns, consistency models,
              fault tolerance, and operational best practices.
  YAML
  ```

  ```python Python
  from anthropic.types.beta.message_create_params import MessageCreateParamsNonStreaming
  from anthropic.types.beta.messages.batch_create_params import Request

  client = anthropic.Anthropic()

  message_batch = client.beta.messages.batches.create(
      betas=["output-300k-2026-03-24"],
      requests=[
          Request(
              custom_id="long-form-request",
              params=MessageCreateParamsNonStreaming(
                  model="claude-opus-5-5",
                  max_tokens=300_000,
                  messages=[
                      {
                          "role": "user",
                          "content": "Write a comprehensive technical guide to building distributed systems, covering architecture patterns, consistency models, fault tolerance, and operational best practices.",
                      }
                  ],
              ),
          ),
      ],
  )

  print(message_batch)
  ```

  ```typescript TypeScript
  const client = new Anthropic();

  const messageBatch = await client.beta.messages.batches.create({
    betas: ["output-300k-2026-03-24"],
    requests: [
      {
        custom_id: "long-form-request",
        params: {
          model: "claude-opus-5-5",
          max_tokens: 300000,
          messages: [
            {
              role: "user",
              content:
                "Write a comprehensive technical guide to building distributed systems, covering architecture patterns, consistency models, fault tolerance, and operational best practices."
            }
          ]
        }
      }
    ]
  });

  console.log(messageBatch);
  ```

  ```csharp C#
  using Anthropic;
  using Anthropic.Models.Beta.Messages;
  using Anthropic.Models.Beta.Messages.Batches;
  using Model = Anthropic.Models.Messages.Model;

  AnthropicClient client = new();

  var batch = await client.Beta.Messages.Batches.Create(new BatchCreateParams
  {
      Betas = ["output-300k-2026-03-24"],
      Requests =
      [
          new()
          {
              CustomID = "long-form-request",
              Params = new()
              {
                  Model = Model.ClaudeOpus5_5,
                  MaxTokens = 300_000,
                  Messages =
                  [
                      new BetaUserMessageParam { Content = "Write a comprehensive technical guide to building distributed systems, covering architecture patterns, consistency models, fault tolerance, and operational best practices." }
                  ]
              }
          }
      ]
  });

  Console.WriteLine(batch);
  ```

  ```go Go
  client := anthropic.NewClient()

  batch, err := client.Beta.Messages.Batches.New(context.Background(),
  	anthropic.BetaMessageBatchNewParams{
  		Betas: []anthropic.AnthropicBeta{"output-300k-2026-03-24"},
  		Requests: []anthropic.BetaMessageBatchNewParamsRequest{
  			{
  				CustomID: "long-form-request",
  				Params: anthropic.BetaMessageBatchNewParamsRequestParams{
  					Model:     anthropic.ModelClaudeOpus5_5,
  					MaxTokens: 300_000,
  					Messages: []anthropic.BetaMessageParam{
  						anthropic.NewBetaUserMessage(
  							anthropic.NewBetaTextBlock("Write a comprehensive technical guide to building distributed systems, covering architecture patterns, consistency models, fault tolerance, and operational best practices."),
  						),
  					},
  				},
  			},
  		},
  	})
  if err != nil {
  	panic(err)
  }

  fmt.Println(batch.ID)
  ```

  ```java Java
  import com.anthropic.models.beta.messages.batches.*;

  void main() {
      AnthropicClient client = AnthropicOkHttpClient.fromEnv();

      BatchCreateParams params = BatchCreateParams.builder()
          .addBeta("output-300k-2026-03-24")
          .addRequest(
              BatchCreateParams.Request.builder()
                  .customId("long-form-request")
                  .params(
                      BatchCreateParams.Request.Params.builder()
                          .model(Model.CLAUDE_OPUS_5_5)
                          .maxTokens(300_000L)
                          .addUserMessage("Write a comprehensive technical guide to building distributed systems, covering architecture patterns, consistency models, fault tolerance, and operational best practices.")
                          .build()
                  )
                  .build()
          )
          .build();

      BetaMessageBatch messageBatch = client.beta().messages().batches().create(params);

      IO.println(messageBatch);
  }
  ```

  ```php PHP
  $client = new Client();

  $batch = $client->beta->messages->batches->create(
      betas: ['output-300k-2026-03-24'],
      requests: [
          [
              'custom_id' => 'long-form-request',
              'params' => [
                  'model' => Model::CLAUDE_OPUS_5_5,
                  'max_tokens' => 300_000,
                  'messages' => [
                      ['role' => 'user', 'content' => 'Write a comprehensive technical guide to building distributed systems, covering architecture patterns, consistency models, fault tolerance, and operational best practices.']
                  ]
              ]
          ]
      ],
  );

  echo $batch->id;
  ```

  ```ruby Ruby
  client = Anthropic::Client.new

  batch = client.beta.messages.batches.create(
    betas: ["output-300k-2026-03-24"],
    requests: [
      {
        custom_id: "long-form-request",
        params: {
          model: Anthropic::Model::CLAUDE_OPUS_5_5,
          max_tokens: 300_000,
          messages: [
            { role: "user", content: "Write a comprehensive technical guide to building distributed systems, covering architecture patterns, consistency models, fault tolerance, and operational best practices." }
          ]
        }
      }
    ]
  )

  puts batch
  ```

  ```rust Rust
  use anthropic::types::{
      beta::{
          AnthropicBeta,
          messages::{
              BetaMessageParam,
              batches::{BatchCreateParams, BatchCreateRequest, BatchCreateRequestParams},
          },
      },
      messages::Model,
  };

  let client = anthropic::Client::from_env()?;

  let prompt = "Write a comprehensive technical guide to building distributed systems, \
      covering architecture patterns, consistency models, fault tolerance, and operational \
      best practices.";
  let question = BetaMessageParam::user(prompt);
  let params = BatchCreateRequestParams::new(Model::ClaudeOpus5_5, [question], 300_000);
  let request = BatchCreateRequest::builder()
      .custom_id("long-form-request")
      .params(params)
      .build();

  let batch = BatchCreateParams::new([request]).add_beta(AnthropicBeta::Output300k2026_03_24);
  let message_batch = client.beta().messages().batches().create(batch).await?;
  println!("{message_batch:#?}");
  ```
</CodeGroup>

A single 300,000-token response can take over an hour, so plan your batches around the 24-hour processing window. Standard [batch pricing](https://platform.claude.com/docs/en/build-with-claude/batch-processing#pricing) applies.

### Best practices for effective batching

To use the Batches API effectively:

* Monitor batch processing status regularly and implement appropriate retry logic for failed requests.
* Use meaningful `custom_id` values to easily match results with requests, because order is not guaranteed.
* Consider breaking very large datasets into multiple batches for better manageability.
* Dry run a single request shape with the Messages API to avoid validation errors.

### Troubleshooting common issues

If experiencing unexpected behavior:

* Verify that the total batch request size doesn’t exceed 256 MB. If the request size is too large, you might get a 413 `request_too_large` error.
* Check that you’re using [supported models](https://platform.claude.com/docs/en/build-with-claude/batch-processing#supported-models) for all requests in the batch.
* Ensure each request in the batch has a unique `custom_id`.
* Ensure that it has been less than 29 days since batch `created_at` (not processing `ended_at`) time. After 29 days, results are no longer available for download.
* Confirm that the batch has not been canceled.

Note that the failure of one request in a batch does not affect the processing of other requests.

## Batch storage and privacy

* **Workspace isolation:** Batches are isolated within the Workspace they are created in. They can only be accessed by API requests in that same Workspace, or users with permission to view Workspace batches in the Console.

* **Result availability:** Batch results are available for 29 days after the batch is created, allowing ample time for retrieval and processing.

## FAQ

<AccordionGroup>
  <Accordion title="How long does it take for a batch to process?">
    Batches might take up to 24 hours for processing, but many complete sooner. Actual processing time depends on the size of the batch, current demand, and your request volume. It is possible for a batch to expire and not complete within 24 hours.
  </Accordion>

  <Accordion title="Is the Batches API available for all models?">
    See [Supported models](https://platform.claude.com/docs/en/build-with-claude/batch-processing#supported-models) for the list of supported models.
  </Accordion>

  <Accordion title="Can I use the Message Batches API with other API features?">
    Yes, the Message Batches API supports nearly all features available in the Messages API, including most beta features. A small number of parameters (`stream`, `speed`, `fallbacks`, `server_timeout_minutes`, and `max_tokens: 0`) are not supported. [Async tools](https://platform.claude.com/docs/en/agents-and-tools/tool-use/async-tools) aren’t available either. See [What can be batched](https://platform.claude.com/docs/en/build-with-claude/batch-processing#what-can-be-batched) for the full list.
  </Accordion>

  <Accordion title="How does the Message Batches API affect pricing?">
    The Message Batches API offers a 50 percent discount on all usage compared to standard API prices. This applies to input tokens, output tokens, and any special tokens. For more on pricing, visit [Pricing](https://claude.com/pricing#anthropic-api).
  </Accordion>

  <Accordion title="Can I update a batch after it’s been submitted?">
    No, once a batch has been submitted, it cannot be modified. If you need to make changes, cancel the current batch and submit a new one. Note that cancellation might not take immediate effect.
  </Accordion>

  <Accordion title="Are there Message Batches API rate limits and do they interact with the Messages API rate limits?">
    The Message Batches API has HTTP requests-based rate limits in addition to limits on the number of requests in need of processing. See [Message Batches API rate limits](https://platform.claude.com/docs/en/api/rate-limits#message-batches-api). Usage of the Batches API does not affect rate limits in the Messages API.
  </Accordion>

  <Accordion title="How do I handle errors in my batch requests?">
    When you retrieve the results, each request has a `result` field indicating whether it `succeeded`, `errored`, was `canceled`, or `expired`. For `errored` results, additional error information is provided. View the error response object in the [API reference](https://platform.claude.com/docs/en/api/messages/batches/create).
  </Accordion>

  <Accordion title="How does the Message Batches API handle privacy and data separation?">
    The Message Batches API is designed with strong privacy and data separation measures:

    1. Batches and their results are isolated within the Workspace in which they were created. This means they can only be accessed by API requests in that same Workspace.
    2. Each request within a batch is processed independently, with no data leakage between requests.
    3. Results are only available for a limited time (29 days), and follow Anthropic’s [data retention policy](https://support.claude.com/en/articles/7996866-how-long-do-you-store-personal-data).
    4. Downloading batch results in the Console can be disabled on the organization level or on a per-workspace basis.
  </Accordion>

  <Accordion title="Can I use prompt caching in the Message Batches API?">
    Yes, it is possible to use prompt caching with the Message Batches API. However, because asynchronous batch requests can be processed concurrently and in any order, cache hits are provided on a best-effort basis.
  </Accordion>
</AccordionGroup>

## Availability

Batch processing is available on every model.

### API support

* **[Managed Agents](https://platform.claude.com/docs/en/managed-agents/overview)**: Not available.

#### Claude API, [Claude Platform on AWS](https://platform.claude.com/docs/en/build-with-claude/claude-platform-on-aws), [Claude Models on Google Cloud (Anthropic managed)](https://platform.claude.com/docs/en/build-with-claude/claude-models-on-google-cloud/anthropic-managed)

| API | Status | Models |
| ----- | ----- | ----- |
| [Messages API](https://platform.claude.com/docs/en/build-with-claude/working-with-messages) | Available | [All models](https://platform.claude.com/docs/en/models/overview) |

### Data handling

[Data handling overview](https://platform.claude.com/docs/en/manage-claude/api-and-data-retention#feature-eligibility)

| Item | Zero data retention | HIPAA |
| ----- | ----- | ----- |
| Status | Not eligible | Not eligible |
| Details | 29-day retention; async storage required. [Learn more](https://platform.claude.com/docs/en/build-with-claude/batch-processing#data-retention) | — |

Applicable endpoints:

* `/v1/messages/batches`

Batch processing stores request and response data for up to 29 days after batch creation. You can delete a message batch at any time after processing using the [`DELETE /v1/messages/batches/{batch_id}`](https://platform.claude.com/docs/en/api/messages/batches/delete) endpoint. To delete an in-progress batch, cancel it first. Asynchronous processing requires server-side storage of both inputs and outputs until batch completion and result retrieval.

## Next steps

<CardGroup cols={2}>
  <Card title="Search results" icon="magnifying-glass" href="https://platform.claude.com/docs/en/build-with-claude/search-results">
    Get natural citations for RAG applications by providing search results with source attribution.
  </Card>

  <Card title="Prompt caching" icon="database" href="https://platform.claude.com/docs/en/build-with-claude/prompt-caching">
    Reduce cost and latency by caching prompt prefixes shared across requests in a batch.
  </Card>
</CardGroup>