---
title: Citations
url: https://platform.claude.com/docs/en/build-with-claude/citations
description: Ground Claude's responses in your source documents. Citations return the exact passages that support each claim, so you can verify answers and surface sources to your users.
featureMetadata:
  status: stable
  zdr:
    eligibility: eligible
    note: Restrictions apply to [Covered Models](https://platform.claude.com/docs/en/manage-claude/api-and-data-retention#model-specific-data-retention-requirements).
  supportedModels:
    - claude-fable-5-2
    - claude-mythos-5-2
    - claude-fable-5-1
    - claude-mythos-5-1
    - claude-fable-5
    - claude-mythos-5
    - claude-mythos-preview
    - claude-opus-5-6
    - claude-opus-5-5
    - claude-opus-5
    - claude-sonnet-5-6
    - claude-sonnet-5-5
    - claude-sonnet-5
    - claude-haiku-5-5
    - claude-haiku-4-5-20251001
    - claude-opus-4-8
    - claude-opus-4-7
    - claude-opus-4-6
    - claude-sonnet-4-6
    - claude-opus-4-5-20251101
  supportedPlatforms:
    Claude API: stable
    Amazon Bedrock: stable
    Amazon Bedrock (bedrock-runtime): stable
    Claude Platform on AWS: stable
    Claude Models on Google Cloud (Anthropic managed): stable
    Claude Models on Google Cloud (Google managed): stable
    Microsoft Foundry: stable
---

Claude can provide detailed citations when answering questions about documents, helping you track and verify the sources behind each response.

All [active models](https://platform.claude.com/docs/en/models/overview) support citations.

<Tip>
  Share your feedback and suggestions about the citations feature using the [citations feedback form](https://forms.gle/9n9hSrKnKe3rpowH9).
</Tip>

The following example shows how to enable citations on a plain text document with the Messages API:

<CodeGroup>
  ```bash cURL
  curl https://api.anthropic.com/v1/messages \
    -H "content-type: application/json" \
    -H "x-api-key: $ANTHROPIC_API_KEY" \
    -H "anthropic-version: 2026-10-21" \
    -d '{
      "model": "claude-opus-5-6",
      "max_tokens": 1024,
      "messages": [
        {
          "role": "user",
          "content": [
            {
              "type": "document",
              "source": {
                "type": "text",
                "media_type": "text/plain",
                "data": "The grass is green. The sky is blue."
              },
              "title": "My Document",
              "context": "This is a trustworthy document.",
              "citations": {"enabled": true}
            },
            {
              "type": "text",
              "text": "What color is the grass and sky?"
            }
          ]
        }
      ]
    }'
  ```

  ```bash CLI
  ant messages create <<'YAML'
  model: claude-opus-5-6
  max_tokens: 1024
  messages:
    - role: user
      content:
        - type: document
          source:
            type: text
            media_type: text/plain
            data: The grass is green. The sky is blue.
          title: My Document
          context: This is a trustworthy document.
          citations:
            enabled: true
        - type: text
          text: What color is the grass and sky?
  YAML
  ```

  ```python Python
  client = anthropic.Anthropic()

  response = client.messages.create(
      model="claude-opus-5-6",
      max_tokens=1024,
      messages=[
          {
              "role": "user",
              "content": [
                  {
                      "type": "document",
                      "source": {
                          "type": "text",
                          "media_type": "text/plain",
                          "data": "The grass is green. The sky is blue.",
                      },
                      "title": "My Document",
                      "context": "This is a trustworthy document.",
                      "citations": {"enabled": True},
                  },
                  {"type": "text", "text": "What color is the grass and sky?"},
              ],
          }
      ],
  )
  print(response)
  ```

  ```typescript TypeScript
  const client = new Anthropic();

  const response = await client.messages.create({
    model: "claude-opus-5-6",
    max_tokens: 1024,
    messages: [
      {
        role: "user",
        content: [
          {
            type: "document",
            source: {
              type: "text",
              media_type: "text/plain",
              data: "The grass is green. The sky is blue."
            },
            title: "My Document",
            context: "This is a trustworthy document.",
            citations: { enabled: true }
          },
          {
            type: "text",
            text: "What color is the grass and sky?"
          }
        ]
      }
    ]
  });
  console.log(response);
  ```

  ```csharp C#
  var client = new AnthropicClient();

  var response = await client.Messages.Create(
      new()
      {
          Model = Model.ClaudeOpus5_6,
          MaxTokens = 1024,
          Messages =
          [
              new UserMessageParam
              {
                  Content = new List<ContentBlockParam>
                  {
                      new ContentBlockParam(new DocumentBlockParam(
                          new DocumentBlockParamSource(new PlainTextSource()
                          {
                              Data = "The grass is green. The sky is blue.",
                          })
                      )
                      {
                          Title = "My Document",
                          Context = "This is a trustworthy document.",
                          Citations = new CitationsConfigParam { Enabled = true },
                      }),
                      new ContentBlockParam(new TextBlockParam("What color is the grass and sky?")),
                  },
              },
          ],
      }
  );

  Console.WriteLine(response);
  ```

  ```go Go
  client := anthropic.NewClient()

  response, err := client.Messages.New(context.TODO(), anthropic.MessageNewParams{
  	Model:     anthropic.ModelClaudeOpus5_6,
  	MaxTokens: 1024,
  	Messages: []anthropic.MessageParam{
  		anthropic.NewUserMessage(
  			anthropic.ContentBlockParamUnion{
  				OfDocument: &anthropic.DocumentBlockParam{
  					Source: anthropic.DocumentBlockParamSourceUnion{
  						OfText: &anthropic.PlainTextSourceParam{
  							Data: "The grass is green. The sky is blue.",
  						},
  					},
  					Title:     anthropic.String("My Document"),
  					Context:   anthropic.String("This is a trustworthy document."),
  					Citations: anthropic.CitationsConfigParam{Enabled: anthropic.Bool(true)},
  				},
  			},
  			anthropic.NewTextBlock("What color is the grass and sky?"),
  		),
  	},
  })
  if err != nil {
  	log.Fatal(err)
  }
  fmt.Println(response)
  ```

  ```java Java
  AnthropicClient client = AnthropicOkHttpClient.fromEnv();

  PlainTextSource source = PlainTextSource.builder()
      .data("The grass is green. The sky is blue.")
      .build();

  DocumentBlockParam documentParam = DocumentBlockParam.builder()
      .source(source)
      .title("My Document")
      .context("This is a trustworthy document.")
      .citations(CitationsConfigParam.builder()
          .enabled(true)
          .build())
      .build();

  TextBlockParam textBlockParam = TextBlockParam.builder()
      .text("What color is the grass and sky?")
      .build();

  MessageCreateParams params = MessageCreateParams.builder()
      .model(Model.CLAUDE_OPUS_5_6)
      .maxTokens(1024)
      .addUserMessageOfContentBlockParams(
          List.of(
              ContentBlockParam.ofDocument(documentParam),
              ContentBlockParam.ofText(textBlockParam)
          )
      )
      .build();

  Message message = client.messages().create(params);
  IO.println(message);
  ```

  ```php PHP
  $client = new Client();

  $response = $client->messages->create(
      maxTokens: 1024,
      messages: [
          [
              'role' => 'user',
              'content' => [
                  [
                      'type' => 'document',
                      'source' => [
                          'type' => 'text',
                          'mediaType' => 'text/plain',
                          'data' => 'The grass is green. The sky is blue.',
                      ],
                      'title' => 'My Document',
                      'context' => 'This is a trustworthy document.',
                      'citations' => ['enabled' => true],
                  ],
                  [
                      'type' => 'text',
                      'text' => 'What color is the grass and sky?',
                  ],
              ],
          ],
      ],
      model: Model::CLAUDE_OPUS_5_6,
  );

  echo json_encode($response, JSON_PRETTY_PRINT);
  ```

  ```ruby Ruby
  client = Anthropic::Client.new

  response = client.messages.create(
    model: Anthropic::Model::CLAUDE_OPUS_5_6,
    max_tokens: 1024,
    messages: [
      {
        role: "user",
        content: [
          {
            type: "document",
            source: {
              type: "text",
              media_type: "text/plain",
              data: "The grass is green. The sky is blue."
            },
            title: "My Document",
            context: "This is a trustworthy document.",
            citations: { enabled: true }
          },
          {
            type: "text",
            text: "What color is the grass and sky?"
          }
        ]
      }
    ]
  )

  puts response
  ```

  ```rust Rust
  let client = Client::from_env()?;

  let document = DocumentBlockParam::from_text("The grass is green. The sky is blue.")
      .title("My Document")
      .context("This is a trustworthy document.")
      .citations(CitationsConfigParam::new().enabled(true));
  let question = MessageParam::user([
      document.into(),
      ContentBlockParam::text("What color is the grass and sky?"),
  ]);
  let params = MessageCreateParams::builder()
      .model(Model::ClaudeOpus5_6)
      .max_tokens(1024)
      .messages([question])
      .build();
  let response = client.messages().create(params).await?;
  println!("{response:#?}");
  ```
</CodeGroup>

<Tip>
  **Comparison with prompt-based approaches**

  Compared to prompting Claude to cite sources, the citations feature offers the following advantages:

  * **Cost savings:** If your prompt-based approach asks Claude to output direct quotes, you might see cost savings because `cited_text` does not count toward your output tokens.
  * **Better citation reliability:** Because the API parses citations into the response formats described in the following sections and extracts `cited_text` directly, citations are guaranteed to contain valid pointers to the provided documents.
  * **Improved citation quality:** In Anthropic’s evaluations, the citations feature is significantly more likely to cite the most relevant quotes from documents than purely prompt-based approaches.
</Tip>

***

## How citations work

Citations work in three stages:

<Steps>
  <Step title="You provide documents and enable citations">
    * Include documents in any of the supported formats: [PDFs](https://platform.claude.com/docs/en/build-with-claude/citations#pdf-documents), [plain text](https://platform.claude.com/docs/en/build-with-claude/citations#plain-text-documents), or [custom content](https://platform.claude.com/docs/en/build-with-claude/citations#custom-content-documents) documents.
    * Set `citations.enabled=true` on each of your documents. A request can’t mix documents that have citations enabled with documents that don’t.
    * Claude can cite text but not images.
  </Step>

  <Step title="The API processes the documents">
    * Document contents are “chunked” to define the minimum granularity of possible citations. For example, sentence chunking lets Claude cite a single sentence or chain together multiple consecutive sentences to cite a paragraph or longer passage.

      * **For PDFs:** The API extracts text as described in [PDF support](https://platform.claude.com/docs/en/build-with-claude/pdf-support) and chunks it into sentences. Claude can’t cite images in PDFs.
      * **For plain text documents:** The API chunks the content into sentences.
      * **For custom content documents:** The API uses your content blocks as they are and does no further chunking.
  </Step>

  <Step title="Claude responds with citations">
    * A response might include multiple text blocks. Each text block can contain a claim that Claude makes and a list of citations that support it.

    * Citations reference specific locations in source documents. A citation’s format depends on the type of document that Claude cites.

      * **For PDFs:** Citations include the page number range (1-indexed).
      * **For plain text documents:** Citations include the character index range (0-indexed).
      * **For custom content documents:** Citations include the content block index range (0-indexed) corresponding to the original content list provided.

    * Document indices are provided to indicate the reference source and are 0-indexed according to the list of all documents in your original request.
  </Step>
</Steps>

<Tip>
  **Automatic chunking versus custom content**

  By default, plain text and PDF documents are automatically chunked into sentences. If you need more control over citation granularity (for example, for bullet points or transcripts), use custom content documents instead. See [Document types](https://platform.claude.com/docs/en/build-with-claude/citations#document-types) for more details.

  For example, if you want Claude to be able to cite specific sentences from your RAG chunks, you should put each RAG chunk into a plain text document. Otherwise, if you do not want any further chunking to be done, or if you want to customize any additional chunking, you can put RAG chunks into custom content document(s).
</Tip>

### Citable versus non-citable content

* Text found within a document’s `source` content can be cited from.
* `title` and `context` are optional fields that are passed to the model but not used toward cited content.
* `title` is limited in length, so the `context` field is useful for storing document metadata as text or stringified JSON.

### Citation indices

* Document indices are 0-indexed from the list of all document content blocks in the request (spanning across all messages).
* Character indices are 0-indexed with exclusive end indices.
* Page numbers are 1-indexed with exclusive end page numbers.
* Content block indices are 0-indexed with exclusive end indices from the `content` list provided in the custom content document.

### Token costs

* Enabling citations incurs a slight increase in input tokens because of system prompt additions and document chunking.
* However, the citations feature is very efficient with output tokens. Internally, the model outputs citations in a standardized format, and those citations are then parsed into cited text and document location indices. The `cited_text` field is provided for convenience and does not count toward output tokens.
* When passed back in subsequent conversation turns, `cited_text` is also not counted toward input tokens.

## Feature compatibility

Citations work with other API features, including [prompt caching](https://platform.claude.com/docs/en/build-with-claude/prompt-caching), [token counting](https://platform.claude.com/docs/en/build-with-claude/token-counting), and [batch processing](https://platform.claude.com/docs/en/build-with-claude/batch-processing).

<Warning>
  **Citations and structured outputs are incompatible**

  Citations cannot be used together with [structured outputs](https://platform.claude.com/docs/en/build-with-claude/structured-outputs). If you enable citations on any user-provided document (`document` blocks or `search_result` blocks) and also include the `output_config.format` parameter (or the deprecated `output_format` parameter), the API returns a 400 error.

  This is because citations require interleaving citation blocks with text output, which is incompatible with the strict JSON schema constraints of structured outputs.
</Warning>

### Get structured data with citations

To get a citation for each extracted value, prompt Claude to answer with one line per field. Then parse the lines into structured data in your code.

Avoid user or system prompts that ask for only JSON, such as “Return only a JSON object, no other text.” A request with such a prompt succeeds, but the response might contain few or no citations.

The following prompt asks for two fields from the plain text document in the example at the top of this page. Send it in place of that example’s question:

```text wrap
Extract these fields from the document: grass_color, sky_color.
Answer with one line per field in the form "field: value", and cite the document for each line. After the colon, write only the value, with no explanation or quotation.
```

In the following response, each value has its own citations:

```json
{
  "content": [
    { "type": "text", "text": "grass_color: " },
    {
      "type": "text",
      "text": "green",
      "citations": [
        {
          "type": "char_location",
          "cited_text": "The grass is green. ",
          "document_index": 0,
          "document_title": "My Document",
          "start_char_index": 0,
          "end_char_index": 20
        }
      ]
    },
    { "type": "text", "text": "\nsky_color: " },
    {
      "type": "text",
      "text": "blue",
      "citations": [
        {
          "type": "char_location",
          "cited_text": "The sky is blue.",
          "document_index": 0,
          "document_title": "My Document",
          "start_char_index": 20,
          "end_char_index": 36
        }
      ]
    }
  ]
}
```

To parse the response, follow these steps:

1. Read the `text` blocks in order, and add each block’s text to the current line. Start a new line at each newline character.
2. Attach each block’s `citations` to every line that contains part of its text. A cited block can hold only a value, as in this example, or a whole line.
3. Skip lines that have no colon. Split each remaining line at its first colon into a field name and a value, and trim spaces from both. Skip lines whose name isn’t one of your fields, such as a closing note.
4. Check that each field has a value and at least one citation. The API doesn’t guarantee either.

### Using prompt caching with citations

The citation blocks generated in responses cannot be cached directly, but the source documents they reference can be cached. To optimize performance, apply `cache_control` to your top-level document content blocks.

<CodeGroup>
  ```bash cURL
  curl https://api.anthropic.com/v1/messages \
    -H "content-type: application/json" \
    -H "x-api-key: $ANTHROPIC_API_KEY" \
    -H "anthropic-version: 2026-10-21" \
    -d '{
      "model": "claude-opus-5-6",
      "max_tokens": 1024,
      "messages": [
        {
          "role": "user",
          "content": [
            {
              "type": "document",
              "source": {
                "type": "text",
                "media_type": "text/plain",
                "data": "This is a very long document with thousands of words..."
              },
              "citations": {"enabled": true},
              "cache_control": {"type": "ephemeral"}
            },
            {
              "type": "text",
              "text": "What does this document say about API features?"
            }
          ]
        }
      ]
    }'
  ```

  ```bash CLI
  ant messages create --model claude-opus-5-6 --max-tokens 1024 <<'YAML'
  messages:
    - role: user
      content:
        - type: document
          source:
            type: text
            media_type: text/plain
            data: This is a very long document with thousands of words...
          citations:
            enabled: true
          cache_control:
            type: ephemeral
        - type: text
          text: What does this document say about API features?
  YAML
  ```

  ```python Python
  client = anthropic.Anthropic()

  # Long document content (for example, technical documentation)
  long_document = (
      "This is a very long document with thousands of words..." + " ... " * 1000
  )  # Minimum cacheable length

  response = client.messages.create(
      model="claude-opus-5-6",
      max_tokens=1024,
      messages=[
          {
              "role": "user",
              "content": [
                  {
                      "type": "document",
                      "source": {
                          "type": "text",
                          "media_type": "text/plain",
                          "data": long_document,
                      },
                      "citations": {"enabled": True},
                      "cache_control": {
                          "type": "ephemeral"
                      },  # Cache the document content
                  },
                  {
                      "type": "text",
                      "text": "What does this document say about API features?",
                  },
              ],
          }
      ],
  )
  print(response)
  ```

  ```typescript TypeScript
  const client = new Anthropic();

  // Long document content (for example, technical documentation)
  const longDocument =
    "This is a very long document with thousands of words..." + " ... ".repeat(1000); // Minimum cacheable length

  const response = await client.messages.create({
    model: "claude-opus-5-6",
    max_tokens: 1024,
    messages: [
      {
        role: "user",
        content: [
          {
            type: "document",
            source: {
              type: "text",
              media_type: "text/plain",
              data: longDocument
            },
            citations: { enabled: true },
            cache_control: { type: "ephemeral" } // Cache the document content
          },
          {
            type: "text",
            text: "What does this document say about API features?"
          }
        ]
      }
    ]
  });
  console.log(response);
  ```

  ```csharp C#
  var client = new AnthropicClient();

  // Long document content (for example, technical documentation)
  var longDocument =
      "This is a very long document with thousands of words..."
      + string.Concat(Enumerable.Repeat(" ... ", 1000)); // Minimum cacheable length

  var response = await client.Messages.Create(
      new()
      {
          Model = Model.ClaudeOpus5_6,
          MaxTokens = 1024,
          Messages =
          [
              new UserMessageParam
              {
                  Content = new List<ContentBlockParam>
                  {
                      new ContentBlockParam(new DocumentBlockParam(
                          new DocumentBlockParamSource(new PlainTextSource() { Data = longDocument })
                      )
                      {
                          Citations = new CitationsConfigParam { Enabled = true },
                          CacheControl = new CacheControlEphemeral(), // Cache the document content
                      }),
                      new ContentBlockParam(new TextBlockParam("What does this document say about API features?")),
                  },
              },
          ],
      }
  );

  Console.WriteLine(response);
  ```

  ```go Go
  client := anthropic.NewClient()

  // Long document content (for example, technical documentation)
  longDocument := "This is a very long document with thousands of words..." +
  	strings.Repeat(" ... ", 1000) // Minimum cacheable length

  response, err := client.Messages.New(context.TODO(), anthropic.MessageNewParams{
  	Model:     anthropic.ModelClaudeOpus5_6,
  	MaxTokens: 1024,
  	Messages: []anthropic.MessageParam{
  		anthropic.NewUserMessage(
  			anthropic.ContentBlockParamUnion{
  				OfDocument: &anthropic.DocumentBlockParam{
  					Source: anthropic.DocumentBlockParamSourceUnion{
  						OfText: &anthropic.PlainTextSourceParam{Data: longDocument},
  					},
  					Citations:    anthropic.CitationsConfigParam{Enabled: anthropic.Bool(true)},
  					CacheControl: anthropic.NewCacheControlEphemeralParam(), // Cache the document content
  				},
  			},
  			anthropic.NewTextBlock("What does this document say about API features?"),
  		),
  	},
  })
  if err != nil {
  	log.Fatal(err)
  }
  fmt.Println(response)
  ```

  ```java Java
  AnthropicClient client = AnthropicOkHttpClient.fromEnv();

  // Long document content (for example, technical documentation)
  String longDocument =
      "This is a very long document with thousands of words..."
          + " ... ".repeat(1000); // Minimum cacheable length

  DocumentBlockParam documentParam = DocumentBlockParam.builder()
      .source(PlainTextSource.builder()
          .data(longDocument)
          .build())
      .citations(CitationsConfigParam.builder()
          .enabled(true)
          .build())
      .cacheControl(CacheControlEphemeral.builder().build()) // Cache the document content
      .build();

  TextBlockParam textBlockParam = TextBlockParam.builder()
      .text("What does this document say about API features?")
      .build();

  MessageCreateParams params = MessageCreateParams.builder()
      .model(Model.CLAUDE_OPUS_5_6)
      .maxTokens(1024)
      .addUserMessageOfContentBlockParams(
          List.of(
              ContentBlockParam.ofDocument(documentParam),
              ContentBlockParam.ofText(textBlockParam)
          )
      )
      .build();

  Message message = client.messages().create(params);
  IO.println(message);
  ```

  ```php PHP
  $client = new Client();

  // Long document content (for example, technical documentation)
  $longDocument =
      'This is a very long document with thousands of words...'
      . str_repeat(' ... ', 1000); // Minimum cacheable length

  $response = $client->messages->create(
      maxTokens: 1024,
      messages: [
          [
              'role' => 'user',
              'content' => [
                  [
                      'type' => 'document',
                      'source' => [
                          'type' => 'text',
                          'mediaType' => 'text/plain',
                          'data' => $longDocument,
                      ],
                      'citations' => ['enabled' => true],
                      'cacheControl' => ['type' => 'ephemeral'], // Cache the document content
                  ],
                  [
                      'type' => 'text',
                      'text' => 'What does this document say about API features?',
                  ],
              ],
          ],
      ],
      model: Model::CLAUDE_OPUS_5_6,
  );

  echo json_encode($response, JSON_PRETTY_PRINT);
  ```

  ```ruby Ruby
  client = Anthropic::Client.new

  # Long document content (for example, technical documentation)
  long_document =
    "This is a very long document with thousands of words..." +
    " ... " * 1000 # Minimum cacheable length

  response = client.messages.create(
    model: Anthropic::Model::CLAUDE_OPUS_5_6,
    max_tokens: 1024,
    messages: [
      {
        role: "user",
        content: [
          {
            type: "document",
            source: {
              type: "text",
              media_type: "text/plain",
              data: long_document
            },
            citations: { enabled: true },
            cache_control: { type: "ephemeral" } # Cache the document content
          },
          {
            type: "text",
            text: "What does this document say about API features?"
          }
        ]
      }
    ]
  )

  puts response
  ```

  ```rust Rust
  let client = Client::from_env()?;

  // Long document content (for example, technical documentation)
  let padding = " ... ".repeat(1000); // Minimum cacheable length
  let long_document = format!("This is a very long document with thousands of words...{padding}");

  let document = DocumentBlockParam::from_text(long_document)
      .citations(CitationsConfigParam::new().enabled(true))
      .cache_control(CacheControl::ephemeral()); // Cache the document content
  let question = MessageParam::user([
      document.into(),
      ContentBlockParam::text("What does this document say about API features?"),
  ]);
  let params = MessageCreateParams::builder()
      .model(Model::ClaudeOpus5_6)
      .max_tokens(1024)
      .messages([question])
      .build();
  let response = client.messages().create(params).await?;
  println!("{response:#?}");
  ```
</CodeGroup>

In this example:

* The document content is cached using `cache_control` on the document block.
* Citations are enabled on the document.
* Claude can generate responses with citations while benefiting from cached document content.
* Subsequent requests using the same document benefit from the cached content.

## Document types

### Choosing a document type

Three document types are supported for citations. Documents can be provided directly in the message (base64, text, or URL) or uploaded through the [Files API](https://platform.claude.com/docs/en/build-with-claude/files) and referenced by `file_id`:

| Type | Best for | Chunking | Citation format |
| ----- | ----- | ----- | ----- |
| Plain text | Simple text documents, prose | Sentence | Character indices (0-indexed) |
| PDF | PDF files with text content | Sentence | Page numbers (1-indexed) |
| Custom content | Lists, transcripts, special formatting, more granular citations | No additional chunking | Block indices (0-indexed) |

<Note>
  For file types that the `document` block doesn’t support (for example, .docx and .xlsx), convert the files to plain text and include the content directly in message content. Files that are already plain text, such as .csv and .md files, can also be uploaded with an explicit `text/plain` content type. See [Working with other file formats](https://platform.claude.com/docs/en/build-with-claude/files#working-with-other-file-formats).
</Note>

### Plain text documents

Plain text documents are automatically chunked into sentences. You can provide them inline or by reference with their `file_id`:

<Tabs>
  <Tab title="Inline text">
    For a complete plain text request, see the first example on this page. The document block uses a `text` source:

    ```json
    {
      "type": "document",
      "source": {
        "type": "text",
        "media_type": "text/plain",
        "data": "Plain text content..."
      },
      "title": "Document Title",
      "context": "Context about the document that will not be cited from",
      "citations": { "enabled": true }
    }
    ```
  </Tab>

  <Tab title="Files API">
    In these examples, the `source` of a `document` block references a file uploaded through the [Files API](https://platform.claude.com/docs/en/build-with-claude/files). The file ID in each example is the `id` that the upload returns (see [Uploading a file](https://platform.claude.com/docs/en/build-with-claude/files#uploading-a-file)).

    <CodeGroup>
      ```bash cURL
      curl -X POST https://api.anthropic.com/v1/messages \
        -H "x-api-key: $ANTHROPIC_API_KEY" \
        -H "anthropic-version: 2026-10-21" \
        -H "content-type: application/json" \
        -d '{
          "model": "claude-opus-5-6",
          "max_tokens": 1024,
          "messages": [
            {
              "role": "user",
              "content": [
                {
                  "type": "document",
                  "source": {"type": "file", "file_id": "'"$FILE_ID"'"},
                  "title": "Document Title",
                  "context": "Context about the document that will not be cited from",
                  "citations": {"enabled": true}
                },
                {
                  "type": "text",
                  "text": "Summarize this document."
                }
              ]
            }
          ]
        }'
      ```

      ```bash CLI
      ant messages create <<YAML
      model: claude-opus-5-6
      max_tokens: 1024
      messages:
        - role: user
          content:
            - type: document
              source:
                type: file
                file_id: $FILE_ID
              title: Document Title
              context: Context about the document that will not be cited from
              citations:
                enabled: true
            - type: text
              text: Summarize this document.
      YAML
      ```

      ```python Python
      cited_response = client.messages.create(
          model="claude-opus-5-6",
          max_tokens=1024,
          messages=[
              {
                  "role": "user",
                  "content": [
                      {
                          "type": "document",
                          "source": {"type": "file", "file_id": file_id},
                          "title": "Document Title",
                          "context": "Context about the document that will not be cited from",
                          "citations": {"enabled": True},
                      },
                      {"type": "text", "text": "Summarize this document."},
                  ],
              }
          ],
      )
      print(cited_response)
      ```

      ```typescript TypeScript
      const citedResponse = await client.messages.create({
        model: "claude-opus-5-6",
        max_tokens: 1024,
        messages: [
          {
            role: "user",
            content: [
              {
                type: "document",
                source: { type: "file", file_id: uploaded.id },
                title: "Document Title",
                context: "Context about the document that will not be cited from",
                citations: { enabled: true }
              },
              {
                type: "text",
                text: "Summarize this document."
              }
            ]
          }
        ]
      });
      console.log(citedResponse);
      ```

      ```csharp C#
      var citedResponse = await client.Messages.Create(
          new MessageCreateParams
          {
              Model = Model.ClaudeOpus5_6,
              MaxTokens = 1024,
              Messages =
              [
                  new UserMessageParam
                  {
                      Content = new List<ContentBlockParam>
                      {
                          new DocumentBlockParam
                          {
                              Source = new FileDocumentSource { FileID = fileId },
                              Title = "Document Title",
                              Context = "Context about the document that will not be cited from",
                              Citations = new CitationsConfigParam { Enabled = true },
                          },
                          new TextBlockParam { Text = "Summarize this document." },
                      }
                  }
              ]
          });

      Console.WriteLine(citedResponse);
      ```

      ```go Go
      citedMsg, err := client.Messages.New(context.Background(),
      	anthropic.MessageNewParams{
      		Model:     anthropic.ModelClaudeOpus5_6,
      		MaxTokens: 1024,
      		Messages: []anthropic.MessageParam{
      			anthropic.NewUserMessage(
      				anthropic.ContentBlockParamUnion{
      					OfDocument: &anthropic.DocumentBlockParam{
      						Source: anthropic.DocumentBlockParamSourceUnion{
      							OfFile: &anthropic.FileDocumentSourceParam{FileID: fileID},
      						},
      						Title:     anthropic.String("Document Title"),
      						Context:   anthropic.String("Context about the document that will not be cited from"),
      						Citations: anthropic.CitationsConfigParam{Enabled: anthropic.Bool(true)},
      					},
      				},
      				anthropic.NewTextBlock("Summarize this document."),
      			),
      		},
      	})
      if err != nil {
      	log.Fatal(err)
      }
      fmt.Println(citedMsg)
      ```

      ```java Java
      MessageCreateParams citedParams = MessageCreateParams.builder()
          .model(Model.CLAUDE_OPUS_5_6)
          .maxTokens(1024)
          .addUserMessageOfContentBlockParams(List.of(
              ContentBlockParam.ofDocument(DocumentBlockParam.builder()
                  .fileSource(fileId)
                  .title("Document Title")
                  .context("Context about the document that will not be cited from")
                  .citations(CitationsConfigParam.builder()
                      .enabled(true)
                      .build())
                  .build()),
              ContentBlockParam.ofText(TextBlockParam.builder()
                  .text("Summarize this document.")
                  .build())
          ))
          .build();

      Message citedMessage = client.messages().create(citedParams);
      IO.println(citedMessage);
      ```

      ```php PHP
      $citedResponse = $client->messages->create(
          maxTokens: 1024,
          messages: [
              [
                  'role' => 'user',
                  'content' => [
                      [
                          'type' => 'document',
                          'source' => ['type' => 'file', 'fileID' => $fileId],
                          'title' => 'Document Title',
                          'context' => 'Context about the document that will not be cited from',
                          'citations' => ['enabled' => true],
                      ],
                      ['type' => 'text', 'text' => 'Summarize this document.'],
                  ],
              ],
          ],
          model: Model::CLAUDE_OPUS_5_6,
      );

      echo $citedResponse;
      ```

      ```ruby Ruby
      cited_response = client.messages.create(
        model: Anthropic::Model::CLAUDE_OPUS_5_6,
        max_tokens: 1024,
        messages: [
          {
            role: "user",
            content: [
              {
                type: "document",
                source: { type: "file", file_id: file_id },
                title: "Document Title",
                context: "Context about the document that will not be cited from",
                citations: { enabled: true }
              },
              {
                type: "text",
                text: "Summarize this document."
              }
            ]
          }
        ]
      )

      puts cited_response
      ```

      ```rust Rust
      let document = DocumentBlockParam::from_file_id(&file_id)
          .title("Document Title")
          .context("Context about the document that will not be cited from")
          .citations(CitationsConfigParam::new().enabled(true));
      let question = MessageParam::user([
          document.into(),
          ContentBlockParam::text("Summarize this document."),
      ]);
      let params = MessageCreateParams::builder()
          .model(Model::ClaudeOpus5_6)
          .max_tokens(1024)
          .messages([question])
          .build();
      let cited_response = client.messages().create(params).await?;
      println!("{cited_response:#?}");
      ```
    </CodeGroup>
  </Tab>
</Tabs>

<Accordion title="Example plain text citation">
  ```json
  {
    "type": "char_location",
    "cited_text": "The exact text being cited", // not counted toward output tokens
    "document_index": 0,
    "document_title": "Document Title",
    "start_char_index": 0, // 0-indexed
    "end_char_index": 50 // exclusive
  }
  ```
</Accordion>

### PDF documents

You can provide PDF documents as base64-encoded data, as a URL, or by `file_id`. The API extracts their text and chunks it into sentences.

Claude can’t cite images, so it can’t cite a PDF that is a scan of a document and has no extractable text.

<Tabs>
  <Tab title="Base64">
    <CodeGroup>
      ```bash cURL
      PDF_BASE64=$(base64 /path/to/document.pdf | tr -d '\n')

      curl https://api.anthropic.com/v1/messages \
        -H "content-type: application/json" \
        -H "x-api-key: $ANTHROPIC_API_KEY" \
        -H "anthropic-version: 2026-10-21" \
        -d @- <<EOF
      {
        "model": "claude-opus-5-6",
        "max_tokens": 1024,
        "messages": [
          {
            "role": "user",
            "content": [
              {
                "type": "document",
                "source": {
                  "type": "base64",
                  "media_type": "application/pdf",
                  "data": "$PDF_BASE64"
                },
                "title": "Document Title",
                "context": "Context about the document that will not be cited from",
                "citations": {"enabled": true}
              },
              {
                "type": "text",
                "text": "Summarize this document."
              }
            ]
          }
        ]
      }
      EOF
      ```

      ```bash CLI
      ant messages create <<'YAML'
      model: claude-opus-5-6
      max_tokens: 1024
      messages:
        - role: user
          content:
            - type: document
              source:
                type: base64
                media_type: application/pdf
                data: "@/path/to/document.pdf"
              title: Document Title
              context: Context about the document that will not be cited from
              citations:
                enabled: true
            - type: text
              text: Summarize this document.
      YAML
      ```

      ```python Python
      client = anthropic.Anthropic()

      pdf_base64 = base64.standard_b64encode(
          pathlib.Path("/path/to/document.pdf").read_bytes()
      ).decode()

      response = client.messages.create(
          model="claude-opus-5-6",
          max_tokens=1024,
          messages=[
              {
                  "role": "user",
                  "content": [
                      {
                          "type": "document",
                          "source": {
                              "type": "base64",
                              "media_type": "application/pdf",
                              "data": pdf_base64,
                          },
                          "title": "Document Title",
                          "context": "Context about the document that will not be cited from",
                          "citations": {"enabled": True},
                      },
                      {"type": "text", "text": "Summarize this document."},
                  ],
              }
          ],
      )
      print(response)
      ```

      ```typescript TypeScript
      const client = new Anthropic();

      const pdfBase64 = Buffer.from(await readFile("/path/to/document.pdf")).toString("base64");

      const response = await client.messages.create({
        model: "claude-opus-5-6",
        max_tokens: 1024,
        messages: [
          {
            role: "user",
            content: [
              {
                type: "document",
                source: {
                  type: "base64",
                  media_type: "application/pdf",
                  data: pdfBase64
                },
                title: "Document Title",
                context: "Context about the document that will not be cited from",
                citations: { enabled: true }
              },
              {
                type: "text",
                text: "Summarize this document."
              }
            ]
          }
        ]
      });
      console.log(response);
      ```

      ```csharp C#
      var client = new AnthropicClient();

      var pdfBase64 = Convert.ToBase64String(await File.ReadAllBytesAsync("/path/to/document.pdf"));

      var response = await client.Messages.Create(
          new()
          {
              Model = Model.ClaudeOpus5_6,
              MaxTokens = 1024,
              Messages =
              [
                  new UserMessageParam
                  {
                      Content = new List<ContentBlockParam>
                      {
                          new ContentBlockParam(new DocumentBlockParam(
                              new DocumentBlockParamSource(new Base64PdfSource() { Data = pdfBase64 })
                          )
                          {
                              Title = "Document Title",
                              Context = "Context about the document that will not be cited from",
                              Citations = new CitationsConfigParam { Enabled = true },
                          }),
                          new ContentBlockParam(new TextBlockParam("Summarize this document.")),
                      },
                  },
              ],
          }
      );

      Console.WriteLine(response);
      ```

      ```go Go
      client := anthropic.NewClient()

      pdfBytes, err := os.ReadFile("/path/to/document.pdf")
      if err != nil {
      	log.Fatal(err)
      }
      pdfBase64 := base64.StdEncoding.EncodeToString(pdfBytes)

      response, err := client.Messages.New(context.TODO(), anthropic.MessageNewParams{
      	Model:     anthropic.ModelClaudeOpus5_6,
      	MaxTokens: 1024,
      	Messages: []anthropic.MessageParam{
      		anthropic.NewUserMessage(
      			anthropic.ContentBlockParamUnion{
      				OfDocument: &anthropic.DocumentBlockParam{
      					Source: anthropic.DocumentBlockParamSourceUnion{
      						OfBase64: &anthropic.Base64PDFSourceParam{
      							Data: pdfBase64,
      						},
      					},
      					Title:     anthropic.String("Document Title"),
      					Context:   anthropic.String("Context about the document that will not be cited from"),
      					Citations: anthropic.CitationsConfigParam{Enabled: anthropic.Bool(true)},
      				},
      			},
      			anthropic.NewTextBlock("Summarize this document."),
      		),
      	},
      })
      if err != nil {
      	log.Fatal(err)
      }
      fmt.Println(response)
      ```

      ```java Java
      AnthropicClient client = AnthropicOkHttpClient.fromEnv();

      byte[] pdfBytes = Files.readAllBytes(Path.of("/path/to/document.pdf"));
      String pdfBase64 = Base64.getEncoder().encodeToString(pdfBytes);

      DocumentBlockParam documentParam = DocumentBlockParam.builder()
          .source(Base64PdfSource.builder()
              .data(pdfBase64)
              .build())
          .title("Document Title")
          .context("Context about the document that will not be cited from")
          .citations(CitationsConfigParam.builder()
              .enabled(true)
              .build())
          .build();

      MessageCreateParams params = MessageCreateParams.builder()
          .model(Model.CLAUDE_OPUS_5_6)
          .maxTokens(1024)
          .addUserMessageOfContentBlockParams(
              List.of(
                  ContentBlockParam.ofDocument(documentParam),
                  ContentBlockParam.ofText(TextBlockParam.builder()
                      .text("Summarize this document.")
                      .build())
              )
          )
          .build();

      Message message = client.messages().create(params);
      IO.println(message);
      ```

      ```php PHP
      $client = new Client();

      $pdfBytes = file_get_contents('/path/to/document.pdf')
          ?: throw new \RuntimeException('Could not read /path/to/document.pdf.');
      $pdfBase64 = base64_encode($pdfBytes);

      $response = $client->messages->create(
          maxTokens: 1024,
          messages: [
              [
                  'role' => 'user',
                  'content' => [
                      [
                          'type' => 'document',
                          'source' => [
                              'type' => 'base64',
                              'mediaType' => 'application/pdf',
                              'data' => $pdfBase64,
                          ],
                          'title' => 'Document Title',
                          'context' => 'Context about the document that will not be cited from',
                          'citations' => ['enabled' => true],
                      ],
                      [
                          'type' => 'text',
                          'text' => 'Summarize this document.',
                      ],
                  ],
              ],
          ],
          model: Model::CLAUDE_OPUS_5_6,
      );

      echo json_encode($response, JSON_PRETTY_PRINT);
      ```

      ```ruby Ruby
      client = Anthropic::Client.new

      pdf_base64 = Base64.strict_encode64(File.binread("/path/to/document.pdf"))

      response = client.messages.create(
        model: Anthropic::Model::CLAUDE_OPUS_5_6,
        max_tokens: 1024,
        messages: [
          {
            role: "user",
            content: [
              {
                type: "document",
                source: {
                  type: "base64",
                  media_type: "application/pdf",
                  data: pdf_base64
                },
                title: "Document Title",
                context: "Context about the document that will not be cited from",
                citations: { enabled: true }
              },
              {
                type: "text",
                text: "Summarize this document."
              }
            ]
          }
        ]
      )

      puts response
      ```

      ```rust Rust
      let client = Client::from_env()?;

      let pdf = tokio::fs::read("/path/to/document.pdf").await?;

      let document = DocumentBlockParam::from_pdf_bytes(pdf)
          .title("Document Title")
          .context("Context about the document that will not be cited from")
          .citations(CitationsConfigParam::new().enabled(true));
      let question = MessageParam::user([
          document.into(),
          ContentBlockParam::text("Summarize this document."),
      ]);
      let params = MessageCreateParams::builder()
          .model(Model::ClaudeOpus5_6)
          .max_tokens(1024)
          .messages([question])
          .build();
      let response = client.messages().create(params).await?;
      println!("{response:#?}");
      ```
    </CodeGroup>
  </Tab>

  <Tab title="URL">
    <CodeGroup>
      ```bash cURL
      curl https://api.anthropic.com/v1/messages \
        -H "content-type: application/json" \
        -H "x-api-key: $ANTHROPIC_API_KEY" \
        -H "anthropic-version: 2026-10-21" \
        -d '{
          "model": "claude-opus-5-6",
          "max_tokens": 1024,
          "messages": [
            {
              "role": "user",
              "content": [
                {
                  "type": "document",
                  "source": {
                    "type": "url",
                    "url": "https://assets.anthropic.com/m/1cd9d098ac3e6467/original/Claude-3-Model-Card-October-Addendum.pdf"
                  },
                  "title": "Document Title",
                  "context": "Context about the document that will not be cited from",
                  "citations": {"enabled": true}
                },
                {
                  "type": "text",
                  "text": "Summarize this document."
                }
              ]
            }
          ]
        }'
      ```

      ```bash CLI
      ant messages create <<'YAML'
      model: claude-opus-5-6
      max_tokens: 1024
      messages:
        - role: user
          content:
            - type: document
              source:
                type: url
                url: https://assets.anthropic.com/m/1cd9d098ac3e6467/original/Claude-3-Model-Card-October-Addendum.pdf
              title: Document Title
              context: Context about the document that will not be cited from
              citations:
                enabled: true
            - type: text
              text: Summarize this document.
      YAML
      ```

      ```python Python
      client = anthropic.Anthropic()

      response = client.messages.create(
          model="claude-opus-5-6",
          max_tokens=1024,
          messages=[
              {
                  "role": "user",
                  "content": [
                      {
                          "type": "document",
                          "source": {
                              "type": "url",
                              "url": "https://assets.anthropic.com/m/1cd9d098ac3e6467/original/Claude-3-Model-Card-October-Addendum.pdf",
                          },
                          "title": "Document Title",
                          "context": "Context about the document that will not be cited from",
                          "citations": {"enabled": True},
                      },
                      {"type": "text", "text": "Summarize this document."},
                  ],
              }
          ],
      )
      print(response)
      ```

      ```typescript TypeScript
      const client = new Anthropic();

      const response = await client.messages.create({
        model: "claude-opus-5-6",
        max_tokens: 1024,
        messages: [
          {
            role: "user",
            content: [
              {
                type: "document",
                source: {
                  type: "url",
                  url: "https://assets.anthropic.com/m/1cd9d098ac3e6467/original/Claude-3-Model-Card-October-Addendum.pdf"
                },
                title: "Document Title",
                context: "Context about the document that will not be cited from",
                citations: { enabled: true }
              },
              {
                type: "text",
                text: "Summarize this document."
              }
            ]
          }
        ]
      });
      console.log(response);
      ```

      ```csharp C#
      var client = new AnthropicClient();

      var response = await client.Messages.Create(
          new()
          {
              Model = Model.ClaudeOpus5_6,
              MaxTokens = 1024,
              Messages =
              [
                  new UserMessageParam
                  {
                      Content = new List<ContentBlockParam>
                      {
                          new ContentBlockParam(new DocumentBlockParam(
                              new DocumentBlockParamSource(new UrlPdfSource()
                              {
                                  Url = "https://assets.anthropic.com/m/1cd9d098ac3e6467/original/Claude-3-Model-Card-October-Addendum.pdf",
                              })
                          )
                          {
                              Title = "Document Title",
                              Context = "Context about the document that will not be cited from",
                              Citations = new CitationsConfigParam { Enabled = true },
                          }),
                          new ContentBlockParam(new TextBlockParam("Summarize this document.")),
                      },
                  },
              ],
          }
      );

      Console.WriteLine(response);
      ```

      ```go Go
      client := anthropic.NewClient()

      response, err := client.Messages.New(context.TODO(), anthropic.MessageNewParams{
      	Model:     anthropic.ModelClaudeOpus5_6,
      	MaxTokens: 1024,
      	Messages: []anthropic.MessageParam{
      		anthropic.NewUserMessage(
      			anthropic.ContentBlockParamUnion{
      				OfDocument: &anthropic.DocumentBlockParam{
      					Source: anthropic.DocumentBlockParamSourceUnion{
      						OfURL: &anthropic.URLPDFSourceParam{
      							URL: "https://assets.anthropic.com/m/1cd9d098ac3e6467/original/Claude-3-Model-Card-October-Addendum.pdf",
      						},
      					},
      					Title:     anthropic.String("Document Title"),
      					Context:   anthropic.String("Context about the document that will not be cited from"),
      					Citations: anthropic.CitationsConfigParam{Enabled: anthropic.Bool(true)},
      				},
      			},
      			anthropic.NewTextBlock("Summarize this document."),
      		),
      	},
      })
      if err != nil {
      	log.Fatal(err)
      }
      fmt.Println(response)
      ```

      ```java Java
      AnthropicClient client = AnthropicOkHttpClient.fromEnv();

      DocumentBlockParam documentParam = DocumentBlockParam.builder()
          .source(UrlPdfSource.builder()
              .url("https://assets.anthropic.com/m/1cd9d098ac3e6467/original/Claude-3-Model-Card-October-Addendum.pdf")
              .build())
          .title("Document Title")
          .context("Context about the document that will not be cited from")
          .citations(CitationsConfigParam.builder()
              .enabled(true)
              .build())
          .build();

      MessageCreateParams params = MessageCreateParams.builder()
          .model(Model.CLAUDE_OPUS_5_6)
          .maxTokens(1024)
          .addUserMessageOfContentBlockParams(
              List.of(
                  ContentBlockParam.ofDocument(documentParam),
                  ContentBlockParam.ofText(TextBlockParam.builder()
                      .text("Summarize this document.")
                      .build())
              )
          )
          .build();

      Message message = client.messages().create(params);
      IO.println(message);
      ```

      ```php PHP
      $client = new Client();

      $response = $client->messages->create(
          maxTokens: 1024,
          messages: [
              [
                  'role' => 'user',
                  'content' => [
                      [
                          'type' => 'document',
                          'source' => [
                              'type' => 'url',
                              'url' => 'https://assets.anthropic.com/m/1cd9d098ac3e6467/original/Claude-3-Model-Card-October-Addendum.pdf',
                          ],
                          'title' => 'Document Title',
                          'context' => 'Context about the document that will not be cited from',
                          'citations' => ['enabled' => true],
                      ],
                      [
                          'type' => 'text',
                          'text' => 'Summarize this document.',
                      ],
                  ],
              ],
          ],
          model: Model::CLAUDE_OPUS_5_6,
      );

      echo json_encode($response, JSON_PRETTY_PRINT);
      ```

      ```ruby Ruby
      client = Anthropic::Client.new

      response = client.messages.create(
        model: Anthropic::Model::CLAUDE_OPUS_5_6,
        max_tokens: 1024,
        messages: [
          {
            role: "user",
            content: [
              {
                type: "document",
                source: {
                  type: "url",
                  url: "https://assets.anthropic.com/m/1cd9d098ac3e6467/original/Claude-3-Model-Card-October-Addendum.pdf"
                },
                title: "Document Title",
                context: "Context about the document that will not be cited from",
                citations: { enabled: true }
              },
              {
                type: "text",
                text: "Summarize this document."
              }
            ]
          }
        ]
      )

      puts response
      ```

      ```rust Rust
      let client = Client::from_env()?;

      let url = "https://assets.anthropic.com/m/1cd9d098ac3e6467/original/Claude-3-Model-Card-October-Addendum.pdf";
      let document = DocumentBlockParam::from_pdf_url(url)
          .title("Document Title")
          .context("Context about the document that will not be cited from")
          .citations(CitationsConfigParam::new().enabled(true));
      let question = MessageParam::user([
          document.into(),
          ContentBlockParam::text("Summarize this document."),
      ]);
      let params = MessageCreateParams::builder()
          .model(Model::ClaudeOpus5_6)
          .max_tokens(1024)
          .messages([question])
          .build();
      let response = client.messages().create(params).await?;
      println!("{response:#?}");
      ```
    </CodeGroup>
  </Tab>

  <Tab title="Files API">
    In these examples, the `source` of a `document` block references a file uploaded through the [Files API](https://platform.claude.com/docs/en/build-with-claude/files). The file ID in each example is the `id` that the upload returns (see [Uploading a file](https://platform.claude.com/docs/en/build-with-claude/files#uploading-a-file)).

    <CodeGroup>
      ```bash cURL
      curl -X POST https://api.anthropic.com/v1/messages \
        -H "x-api-key: $ANTHROPIC_API_KEY" \
        -H "anthropic-version: 2026-10-21" \
        -H "content-type: application/json" \
        -d '{
          "model": "claude-opus-5-6",
          "max_tokens": 1024,
          "messages": [
            {
              "role": "user",
              "content": [
                {
                  "type": "document",
                  "source": {"type": "file", "file_id": "'"$FILE_ID"'"},
                  "title": "Document Title",
                  "context": "Context about the document that will not be cited from",
                  "citations": {"enabled": true}
                },
                {
                  "type": "text",
                  "text": "Summarize this document."
                }
              ]
            }
          ]
        }'
      ```

      ```bash CLI
      ant messages create <<YAML
      model: claude-opus-5-6
      max_tokens: 1024
      messages:
        - role: user
          content:
            - type: document
              source:
                type: file
                file_id: $FILE_ID
              title: Document Title
              context: Context about the document that will not be cited from
              citations:
                enabled: true
            - type: text
              text: Summarize this document.
      YAML
      ```

      ```python Python
      cited_response = client.messages.create(
          model="claude-opus-5-6",
          max_tokens=1024,
          messages=[
              {
                  "role": "user",
                  "content": [
                      {
                          "type": "document",
                          "source": {"type": "file", "file_id": file_id},
                          "title": "Document Title",
                          "context": "Context about the document that will not be cited from",
                          "citations": {"enabled": True},
                      },
                      {"type": "text", "text": "Summarize this document."},
                  ],
              }
          ],
      )
      print(cited_response)
      ```

      ```typescript TypeScript
      const citedResponse = await client.messages.create({
        model: "claude-opus-5-6",
        max_tokens: 1024,
        messages: [
          {
            role: "user",
            content: [
              {
                type: "document",
                source: { type: "file", file_id: uploaded.id },
                title: "Document Title",
                context: "Context about the document that will not be cited from",
                citations: { enabled: true }
              },
              {
                type: "text",
                text: "Summarize this document."
              }
            ]
          }
        ]
      });
      console.log(citedResponse);
      ```

      ```csharp C#
      var citedResponse = await client.Messages.Create(
          new MessageCreateParams
          {
              Model = Model.ClaudeOpus5_6,
              MaxTokens = 1024,
              Messages =
              [
                  new UserMessageParam
                  {
                      Content = new List<ContentBlockParam>
                      {
                          new DocumentBlockParam
                          {
                              Source = new FileDocumentSource { FileID = fileId },
                              Title = "Document Title",
                              Context = "Context about the document that will not be cited from",
                              Citations = new CitationsConfigParam { Enabled = true },
                          },
                          new TextBlockParam { Text = "Summarize this document." },
                      }
                  }
              ]
          });

      Console.WriteLine(citedResponse);
      ```

      ```go Go
      citedMsg, err := client.Messages.New(context.Background(),
      	anthropic.MessageNewParams{
      		Model:     anthropic.ModelClaudeOpus5_6,
      		MaxTokens: 1024,
      		Messages: []anthropic.MessageParam{
      			anthropic.NewUserMessage(
      				anthropic.ContentBlockParamUnion{
      					OfDocument: &anthropic.DocumentBlockParam{
      						Source: anthropic.DocumentBlockParamSourceUnion{
      							OfFile: &anthropic.FileDocumentSourceParam{FileID: fileID},
      						},
      						Title:     anthropic.String("Document Title"),
      						Context:   anthropic.String("Context about the document that will not be cited from"),
      						Citations: anthropic.CitationsConfigParam{Enabled: anthropic.Bool(true)},
      					},
      				},
      				anthropic.NewTextBlock("Summarize this document."),
      			),
      		},
      	})
      if err != nil {
      	log.Fatal(err)
      }
      fmt.Println(citedMsg)
      ```

      ```java Java
      MessageCreateParams citedParams = MessageCreateParams.builder()
          .model(Model.CLAUDE_OPUS_5_6)
          .maxTokens(1024)
          .addUserMessageOfContentBlockParams(List.of(
              ContentBlockParam.ofDocument(DocumentBlockParam.builder()
                  .fileSource(fileId)
                  .title("Document Title")
                  .context("Context about the document that will not be cited from")
                  .citations(CitationsConfigParam.builder()
                      .enabled(true)
                      .build())
                  .build()),
              ContentBlockParam.ofText(TextBlockParam.builder()
                  .text("Summarize this document.")
                  .build())
          ))
          .build();

      Message citedMessage = client.messages().create(citedParams);
      IO.println(citedMessage);
      ```

      ```php PHP
      $citedResponse = $client->messages->create(
          maxTokens: 1024,
          messages: [
              [
                  'role' => 'user',
                  'content' => [
                      [
                          'type' => 'document',
                          'source' => ['type' => 'file', 'fileID' => $fileId],
                          'title' => 'Document Title',
                          'context' => 'Context about the document that will not be cited from',
                          'citations' => ['enabled' => true],
                      ],
                      ['type' => 'text', 'text' => 'Summarize this document.'],
                  ],
              ],
          ],
          model: Model::CLAUDE_OPUS_5_6,
      );

      echo $citedResponse;
      ```

      ```ruby Ruby
      cited_response = client.messages.create(
        model: Anthropic::Model::CLAUDE_OPUS_5_6,
        max_tokens: 1024,
        messages: [
          {
            role: "user",
            content: [
              {
                type: "document",
                source: { type: "file", file_id: file_id },
                title: "Document Title",
                context: "Context about the document that will not be cited from",
                citations: { enabled: true }
              },
              {
                type: "text",
                text: "Summarize this document."
              }
            ]
          }
        ]
      )

      puts cited_response
      ```

      ```rust Rust
      let document = DocumentBlockParam::from_file_id(&file_id)
          .title("Document Title")
          .context("Context about the document that will not be cited from")
          .citations(CitationsConfigParam::new().enabled(true));
      let question = MessageParam::user([
          document.into(),
          ContentBlockParam::text("Summarize this document."),
      ]);
      let params = MessageCreateParams::builder()
          .model(Model::ClaudeOpus5_6)
          .max_tokens(1024)
          .messages([question])
          .build();
      let cited_response = client.messages().create(params).await?;
      println!("{cited_response:#?}");
      ```
    </CodeGroup>
  </Tab>
</Tabs>

<Accordion title="Example PDF citation">
  ```json
  {
    "type": "page_location",
    "cited_text": "The exact text being cited", // not counted toward output tokens
    "document_index": 0,
    "document_title": "Document Title",
    "start_page_number": 1, // 1-indexed
    "end_page_number": 2 // exclusive
  }
  ```
</Accordion>

### Custom content documents

Custom content documents give you control over citation granularity. In the document’s `source`, `type` is `content`, and the `content` field holds a list of content blocks. The API does no further chunking: each text block that you provide is one chunk, the smallest unit that Claude can cite.

<CodeGroup>
  ```bash cURL
  curl https://api.anthropic.com/v1/messages \
    -H "content-type: application/json" \
    -H "x-api-key: $ANTHROPIC_API_KEY" \
    -H "anthropic-version: 2026-10-21" \
    -d '{
      "model": "claude-opus-5-6",
      "max_tokens": 1024,
      "messages": [
        {
          "role": "user",
          "content": [
            {
              "type": "document",
              "source": {
                "type": "content",
                "content": [
                  {"type": "text", "text": "First chunk"},
                  {"type": "text", "text": "Second chunk"}
                ]
              },
              "title": "Document Title",
              "context": "Context about the document that will not be cited from",
              "citations": {"enabled": true}
            },
            {
              "type": "text",
              "text": "Summarize this document."
            }
          ]
        }
      ]
    }'
  ```

  ```bash CLI
  ant messages create <<'YAML'
  model: claude-opus-5-6
  max_tokens: 1024
  messages:
    - role: user
      content:
        - type: document
          source:
            type: content
            content:
              - type: text
                text: First chunk
              - type: text
                text: Second chunk
          title: Document Title
          context: Context about the document that will not be cited from
          citations:
            enabled: true
        - type: text
          text: Summarize this document.
  YAML
  ```

  ```python Python
  client = anthropic.Anthropic()

  response = client.messages.create(
      model="claude-opus-5-6",
      max_tokens=1024,
      messages=[
          {
              "role": "user",
              "content": [
                  {
                      "type": "document",
                      "source": {
                          "type": "content",
                          "content": [
                              {"type": "text", "text": "First chunk"},
                              {"type": "text", "text": "Second chunk"},
                          ],
                      },
                      "title": "Document Title",
                      "context": "Context about the document that will not be cited from",
                      "citations": {"enabled": True},
                  },
                  {"type": "text", "text": "Summarize this document."},
              ],
          }
      ],
  )
  print(response)
  ```

  ```typescript TypeScript
  const client = new Anthropic();

  const response = await client.messages.create({
    model: "claude-opus-5-6",
    max_tokens: 1024,
    messages: [
      {
        role: "user",
        content: [
          {
            type: "document",
            source: {
              type: "content",
              content: [
                { type: "text", text: "First chunk" },
                { type: "text", text: "Second chunk" }
              ]
            },
            title: "Document Title",
            context: "Context about the document that will not be cited from",
            citations: { enabled: true }
          },
          {
            type: "text",
            text: "Summarize this document."
          }
        ]
      }
    ]
  });
  console.log(response);
  ```

  ```csharp C#
  var client = new AnthropicClient();

  var response = await client.Messages.Create(
      new()
      {
          Model = Model.ClaudeOpus5_6,
          MaxTokens = 1024,
          Messages =
          [
              new UserMessageParam
              {
                  Content = new List<ContentBlockParam>
                  {
                      new ContentBlockParam(new DocumentBlockParam(
                          new DocumentBlockParamSource(new ContentBlockSource()
                          {
                              Content = new ContentBlockSourceContent(new List<MessageContentBlockSourceContent>
                              {
                                  new TextBlockParam("First chunk"),
                                  new TextBlockParam("Second chunk"),
                              }),
                          })
                      )
                      {
                          Title = "Document Title",
                          Context = "Context about the document that will not be cited from",
                          Citations = new CitationsConfigParam { Enabled = true },
                      }),
                      new ContentBlockParam(new TextBlockParam("Summarize this document.")),
                  },
              },
          ],
      }
  );

  Console.WriteLine(response);
  ```

  ```go Go
  client := anthropic.NewClient()

  response, err := client.Messages.New(context.TODO(), anthropic.MessageNewParams{
  	Model:     anthropic.ModelClaudeOpus5_6,
  	MaxTokens: 1024,
  	Messages: []anthropic.MessageParam{
  		anthropic.NewUserMessage(
  			anthropic.ContentBlockParamUnion{
  				OfDocument: &anthropic.DocumentBlockParam{
  					Source: anthropic.DocumentBlockParamSourceUnion{
  						OfContent: &anthropic.ContentBlockSourceParam{
  							Content: anthropic.ContentBlockSourceContentUnionParam{
  								OfContentBlockSourceContent: []anthropic.ContentBlockSourceContentItemUnionParam{
  									{OfText: &anthropic.TextBlockParam{Text: "First chunk"}},
  									{OfText: &anthropic.TextBlockParam{Text: "Second chunk"}},
  								},
  							},
  						},
  					},
  					Title:     anthropic.String("Document Title"),
  					Context:   anthropic.String("Context about the document that will not be cited from"),
  					Citations: anthropic.CitationsConfigParam{Enabled: anthropic.Bool(true)},
  				},
  			},
  			anthropic.NewTextBlock("Summarize this document."),
  		),
  	},
  })
  if err != nil {
  	log.Fatal(err)
  }
  fmt.Println(response)
  ```

  ```java Java
  AnthropicClient client = AnthropicOkHttpClient.fromEnv();

  DocumentBlockParam documentParam = DocumentBlockParam.builder()
      .source(ContentBlockSource.builder()
          .contentOfBlockSource(
              List.of(
                  ContentBlockSourceContent.ofText(TextBlockParam.builder()
                      .text("First chunk")
                      .build()),
                  ContentBlockSourceContent.ofText(TextBlockParam.builder()
                      .text("Second chunk")
                      .build())
              )
          )
          .build())
      .title("Document Title")
      .context("Context about the document that will not be cited from")
      .citations(CitationsConfigParam.builder()
          .enabled(true)
          .build())
      .build();

  MessageCreateParams params = MessageCreateParams.builder()
      .model(Model.CLAUDE_OPUS_5_6)
      .maxTokens(1024)
      .addUserMessageOfContentBlockParams(
          List.of(
              ContentBlockParam.ofDocument(documentParam),
              ContentBlockParam.ofText(TextBlockParam.builder()
                  .text("Summarize this document.")
                  .build())
          )
      )
      .build();

  Message message = client.messages().create(params);
  IO.println(message);
  ```

  ```php PHP
  $client = new Client();

  $response = $client->messages->create(
      maxTokens: 1024,
      messages: [
          [
              'role' => 'user',
              'content' => [
                  [
                      'type' => 'document',
                      'source' => [
                          'type' => 'content',
                          'content' => [
                              ['type' => 'text', 'text' => 'First chunk'],
                              ['type' => 'text', 'text' => 'Second chunk'],
                          ],
                      ],
                      'title' => 'Document Title',
                      'context' => 'Context about the document that will not be cited from',
                      'citations' => ['enabled' => true],
                  ],
                  [
                      'type' => 'text',
                      'text' => 'Summarize this document.',
                  ],
              ],
          ],
      ],
      model: Model::CLAUDE_OPUS_5_6,
  );

  echo json_encode($response, JSON_PRETTY_PRINT);
  ```

  ```ruby Ruby
  client = Anthropic::Client.new

  response = client.messages.create(
    model: Anthropic::Model::CLAUDE_OPUS_5_6,
    max_tokens: 1024,
    messages: [
      {
        role: "user",
        content: [
          {
            type: "document",
            source: {
              type: "content",
              content: [
                { type: "text", text: "First chunk" },
                { type: "text", text: "Second chunk" }
              ]
            },
            title: "Document Title",
            context: "Context about the document that will not be cited from",
            citations: { enabled: true }
          },
          {
            type: "text",
            text: "Summarize this document."
          }
        ]
      }
    ]
  )

  puts response
  ```

  ```rust Rust
  let client = Client::from_env()?;

  let source = ContentBlockSource::new(["First chunk", "Second chunk"]);
  let document = DocumentBlockParam::new(source)
      .title("Document Title")
      .context("Context about the document that will not be cited from")
      .citations(CitationsConfigParam::new().enabled(true));
  let question = MessageParam::user([
      document.into(),
      ContentBlockParam::text("Summarize this document."),
  ]);
  let params = MessageCreateParams::builder()
      .model(Model::ClaudeOpus5_6)
      .max_tokens(1024)
      .messages([question])
      .build();
  let response = client.messages().create(params).await?;
  println!("{response:#?}");
  ```
</CodeGroup>

<Accordion title="Example citation">
  ```json
  {
    "type": "content_block_location",
    "cited_text": "The exact text being cited", // not counted toward output tokens
    "document_index": 0,
    "document_title": "Document Title",
    "start_block_index": 0, // 0-indexed
    "end_block_index": 1 // exclusive
  }
  ```
</Accordion>

***

## Response structure

When citations are enabled, responses include multiple text blocks with citations:

```json
{
  "content": [
    { "type": "text", "text": "According to the document, " },
    {
      "type": "text",
      "text": "the grass is green",
      "citations": [
        {
          "type": "char_location",
          "cited_text": "The grass is green. ",
          "document_index": 0,
          "document_title": "Example Document",
          "start_char_index": 0,
          "end_char_index": 20
        }
      ]
    },
    { "type": "text", "text": " and " },
    {
      "type": "text",
      "text": "the sky is blue",
      "citations": [
        {
          "type": "char_location",
          "cited_text": "The sky is blue.",
          "document_index": 0,
          "document_title": "Example Document",
          "start_char_index": 20,
          "end_char_index": 36
        }
      ]
    },
    {
      "type": "text",
      "text": ". Information from page 5 states that "
    },
    {
      "type": "text",
      "text": "water is essential",
      "citations": [
        {
          "type": "page_location",
          "cited_text": "Water is essential for life.",
          "document_index": 1,
          "document_title": "PDF Document",
          "start_page_number": 5,
          "end_page_number": 6
        }
      ]
    },
    {
      "type": "text",
      "text": ". The custom document mentions "
    },
    {
      "type": "text",
      "text": "important findings",
      "citations": [
        {
          "type": "content_block_location",
          "cited_text": "These are important findings.",
          "document_index": 2,
          "document_title": "Custom Content Document",
          "start_block_index": 0,
          "end_block_index": 1
        }
      ]
    }
  ]
}
```

### Streaming support

For streaming responses, citations arrive as a `citations_delta` delta type inside `content_block_delta` events. Each delta contains a single citation to add to the `citations` list on the current `text` content block.

<AccordionGroup>
  <Accordion title="Example streaming events">
    ```sse
    event: message_start
    data: {"type": "message_start", ...}

    event: content_block_start
    data: {"type": "content_block_start", "index": 0, ...}

    event: content_block_delta
    data: {"type": "content_block_delta", "index": 0,
           "delta": {"type": "text_delta", "text": "According to..."}}

    event: content_block_delta
    data: {"type": "content_block_delta", "index": 0,
           "delta": {"type": "citations_delta",
                     "citation": {
                         "type": "char_location",
                         "cited_text": "...",
                         "document_index": 0,
                         ...
                     }}}

    event: content_block_stop
    data: {"type": "content_block_stop", "index": 0}

    event: message_stop
    data: {"type": "message_stop"}
    ```
  </Accordion>
</AccordionGroup>

## Next steps

<CardGroup cols={2}>
  <Card title="Streaming messages" icon="wifi-high" href="https://platform.claude.com/docs/en/build-with-claude/streaming">
    Learn the event flow and the other content block delta types that arrive alongside `citations_delta`.
  </Card>

  <Card title="Search results" icon="book-bookmark" href="https://platform.claude.com/docs/en/build-with-claude/search-results">
    Pass search results from your RAG pipeline as first-class content blocks with built-in citation support.
  </Card>

  <Card title="PDF support" icon="file" href="https://platform.claude.com/docs/en/build-with-claude/pdf-support">
    Learn how Claude extracts text from PDFs and how page-based citations map back to your source files.
  </Card>

  <Card title="Files API" icon="hard-drives" href="https://platform.claude.com/docs/en/build-with-claude/files">
    Upload documents once and reference them by `file_id` across multiple citation requests.
  </Card>
</CardGroup>

## Availability

Citations are available on every model and eligible for zero data retention and HIPAA readiness.

### API support

* **[Managed Agents](https://platform.claude.com/docs/en/managed-agents/overview)**: Not available.

#### Claude API, [Amazon Bedrock](https://platform.claude.com/docs/en/build-with-claude/claude-in-amazon-bedrock), [Amazon Bedrock (bedrock-runtime)](https://platform.claude.com/docs/en/build-with-claude/claude-on-amazon-bedrock-legacy), [Claude Platform on AWS](https://platform.claude.com/docs/en/build-with-claude/claude-platform-on-aws), [Claude Models on Google Cloud (Anthropic managed)](https://platform.claude.com/docs/en/build-with-claude/claude-models-on-google-cloud/anthropic-managed), [Claude Models on Google Cloud (Google managed)](https://platform.claude.com/docs/en/build-with-claude/claude-models-on-google-cloud/google-managed), [Microsoft Foundry](https://platform.claude.com/docs/en/build-with-claude/claude-in-microsoft-foundry)

| API | Status | Models |
| ----- | ----- | ----- |
| [Messages API](https://platform.claude.com/docs/en/build-with-claude/working-with-messages) | Available | [All models](https://platform.claude.com/docs/en/models/overview) |

### Data handling

[Data handling overview](https://platform.claude.com/docs/en/manage-claude/api-and-data-retention#feature-eligibility)

| Item | Zero data retention | HIPAA |
| ----- | ----- | ----- |
| Status | Eligible (restrictions apply to [Covered Models](https://platform.claude.com/docs/en/manage-claude/api-and-data-retention#model-specific-data-retention-requirements)) | Eligible |

Applicable endpoints:

* `/v1/messages`