---
title: Embeddings
url: https://platform.claude.com/docs/en/build-with-claude/embeddings
description: Text embeddings are numerical representations of text that let you measure semantic similarity. This guide introduces embeddings, their applications, and how to use embedding models for tasks such as search, recommendations, and anomaly detection.
---

## Before implementing embeddings

When selecting an embeddings provider, there are several factors you can consider depending on your needs and preferences:

* Dataset size and domain specificity: size of the model training dataset and its relevance to the domain you want to embed. Larger or more domain-specific data generally produces better in-domain embeddings.
* Inference performance: embedding lookup speed and end-to-end latency. This is a particularly important consideration for large-scale production deployments.
* Customization: options for continued training on private data, or specialization of models for very specific domains. This can improve performance on unique vocabularies.

## How to get embeddings with Anthropic

Anthropic does not offer its own embedding model. One embeddings provider with a wide variety of models and capabilities is Voyage AI by MongoDB.

Voyage AI makes embedding models and rerankers. Its embedding models include general-purpose, multimodal, contextualized, and domain-specific models.

The rest of this guide is for Voyage AI, but you should assess a variety of embeddings vendors to find the best fit for your specific use case.

## Available models

Voyage AI offers the following text embedding models:

**Latest generation**

| Model | Context length | Embedding dimension | Description |
| ----- | ----- | ----- | ----- |
| `voyage-4-large` | 32,000 | 1024 (default), 256, 512, 2048 | The best general-purpose and multilingual retrieval quality. See the [Voyage 4 blog post](https://blog.voyageai.com/2026/01/15/voyage-4/) for details. |
| `voyage-4` | 32,000 | 1024 (default), 256, 512, 2048 | Optimized for general-purpose and multilingual retrieval quality. Balances quality and efficiency. See the [Voyage 4 blog post](https://blog.voyageai.com/2026/01/15/voyage-4/) for details. |
| `voyage-4-lite` | 32,000 | 1024 (default), 256, 512, 2048 | Optimized for latency and cost. See the [Voyage 4 blog post](https://blog.voyageai.com/2026/01/15/voyage-4/) for details. |
| `voyage-code-4` | 32,000 | 1024 (default), 256, 512, 2048 | Optimized for **code** retrieval and agentic coding applications. See the [voyage-code-4 blog post](https://blog.voyageai.com/2026/08/13/voyage-code-4/) for details. |
| `voyage-4-nano` | 32,000 | 2048 (default), 256, 512, 1024 | Open-weight model (Apache 2.0 license) that you download from [Hugging Face](https://huggingface.co/voyageai/voyage-4-nano) and run yourself. Not available through the Atlas Embedding and Reranking API. See the [Voyage 4 blog post](https://blog.voyageai.com/2026/01/15/voyage-4/) for details. |

**Previous generation**

For each model’s lifecycle status and recommended replacement, see [Model deprecations, lifecycle states, and support](https://www.mongodb.com/docs/voyageai/models/lifecycle/) in the MongoDB documentation.

| Model | Context length | Embedding dimension | Description |
| ----- | ----- | ----- | ----- |
| `voyage-3-large` | 32,000 | 1024 (default), 256, 512, 2048 | Previous generation of `voyage-4-large`. See the [voyage-3-large blog post](https://blog.voyageai.com/2025/01/07/voyage-3-large/) for details. |
| `voyage-3.5` | 32,000 | 1024 (default), 256, 512, 2048 | Previous generation of `voyage-4`. See the [voyage-3.5 blog post](https://blog.voyageai.com/2025/05/20/voyage-3-5/) for details. |
| `voyage-3.5-lite` | 32,000 | 1024 (default), 256, 512, 2048 | Previous generation of `voyage-4-lite`. See the [voyage-3.5 blog post](https://blog.voyageai.com/2025/05/20/voyage-3-5/) for details. |
| `voyage-code-3` | 32,000 | 1024 (default), 256, 512, 2048 | Previous generation of `voyage-code-4`. See the [voyage-code-3 blog post](https://blog.voyageai.com/2024/12/04/voyage-code-3/) for details. |
| `voyage-finance-2` | 32,000 | 1024 | Optimized for **finance** retrieval and RAG. See the [voyage-finance-2 blog post](https://blog.voyageai.com/2024/06/03/domain-specific-embeddings-finance-edition-voyage-finance-2/) for details. |
| `voyage-law-2` | 16,000 | 1024 | Optimized for **legal** retrieval and RAG. See the [voyage-law-2 blog post](https://blog.voyageai.com/2024/04/15/domain-specific-embeddings-and-retrieval-legal-edition-voyage-law-2/) for details. |

Additionally, Voyage AI offers the following multimodal embedding models. Call these models with `multimodal_embed()` instead of `embed()`:

| Model | Context length | Embedding dimension | Description |
| ----- | ----- | ----- | ----- |
| `voyage-multimodal-3.5` | 32,000 | 1024 (default), 256, 512, 2048 | Rich multimodal embedding model that can vectorize interleaved text, images, and videos. Includes video support as the first production-grade video embedding model. See the [voyage-multimodal-3.5 blog post](https://blog.voyageai.com/2026/01/15/voyage-multimodal-3-5/) for details. |
| `voyage-multimodal-3` | 32,000 | 1024 | Previous generation of `voyage-multimodal-3.5`. Vectorizes interleaved text and content-rich images, such as screenshots of PDFs, slides, tables, figures, and more. See the [voyage-multimodal-3 blog post](https://blog.voyageai.com/2024/11/12/voyage-multimodal-3/) for details. |

The following contextualized chunk embedding models produce chunk-level vectors that capture full document context without manual metadata augmentation. Call these models with `contextualized_embed()` instead of `embed()`:

| Model | Context length | Embedding dimension | Description |
| ----- | ----- | ----- | ----- |
| `voyage-context-4` | 120,000 | 1024 (default), 256, 512, 2048 | Contextualized chunk embeddings optimized for general-purpose and multilingual retrieval quality. See the [voyage-context-4 blog post](https://blog.voyageai.com/2026/06/29/voyage-context-4/) for details. |
| `voyage-context-3` | 120,000 | 1024 (default), 256, 512, 2048 | Previous generation of `voyage-context-4`. See the [voyage-context-3 blog post](https://blog.voyageai.com/2025/07/23/voyage-context-3/) for details. |

The 120,000-token limit applies when you set `enable_auto_chunking` to `true`. Otherwise, the total number of tokens across all inputs can’t exceed 32,000.

Voyage AI also offers rerankers, which take a query and a list of documents and return them ranked by relevance to the query. Call these models with `rerank()`:

| Model | Context length | Description |
| ----- | ----- | ----- |
| `rerank-3` | 32,000 | Highest accuracy. Recommended for most applications. See the [rerank-3 blog post](https://blog.voyageai.com/2026/09/30/rerank-3/) for details. |
| `rerank-3-lite` | 32,000 | Optimized for latency and cost. See the [rerank-3 blog post](https://blog.voyageai.com/2026/09/30/rerank-3/) for details. |
| `rerank-2.5` | 32,000 | Previous generation of `rerank-3`. See the [rerank-2.5 blog post](https://blog.voyageai.com/2025/08/11/rerank-2-5/) for details. |
| `rerank-2.5-lite` | 32,000 | Previous generation of `rerank-3-lite`. See the [rerank-2.5 blog post](https://blog.voyageai.com/2025/08/11/rerank-2-5/) for details. |

Need help deciding which model to use? See [Voyage AI embedding and reranking models overview](https://www.mongodb.com/docs/voyageai/models/) in the MongoDB documentation.

## Getting started with Voyage AI

To access Voyage AI models, create a model API key in MongoDB Atlas:

1. Sign up for a MongoDB Atlas account, or log in.
2. In your Atlas project, select **AI Model APIs** in the navigation bar, click **Create model API key**, name the key, and click **Create**.
3. Set the API key as an environment variable for convenience:

```bash
export VOYAGE_API_KEY="<your model API key>"
```

For more detail, see [Voyage AI quick start](https://www.mongodb.com/docs/voyageai/quickstart/) in the MongoDB documentation.

You can obtain the embeddings by using either the official [`voyageai` Python package](https://github.com/voyage-ai/voyageai-python) or HTTP requests, as described in the following sections. Voyage AI also has an official TypeScript client. To use it with a model API key from Atlas, set its `environment` option to `https://ai.mongodb.com/v1`, as described in [TypeScript client](https://www.mongodb.com/docs/voyageai/api-and-clients/#typescript-client) in the MongoDB documentation.

### Voyage AI Python library

Install the `voyageai` package using the following command. To use a model API key from Atlas, you need version 0.3.7 or later.

```bash
pip install -U voyageai
```

Then, you can create a client object and start using it to embed your texts:

```python
import voyageai

vo = voyageai.Client()
# This will automatically use the environment variable VOYAGE_API_KEY.
# Alternatively, you can use vo = voyageai.Client(api_key="<your model API key>")

texts = ["Sample text 1", "Sample text 2"]

result = vo.embed(texts, model="voyage-4", input_type="document")
print(result.embeddings[0])
print(result.embeddings[1])
```

`result.embeddings` is a list of two embedding vectors, each containing 1024 floating-point numbers. After running the preceding code, the two embeddings are printed on the screen:

```text
[-0.013131560757756233, 0.019828535616397858, ...]   # embedding for "Sample text 1"
[-0.0069352793507277966, 0.020878976210951805, ...]  # embedding for "Sample text 2"
```

When creating the embeddings, you can specify a few other arguments to the `embed()` function.

For more information on the Python package, see [Accessing Voyage AI models](https://www.mongodb.com/docs/voyageai/api-and-clients/) in the MongoDB documentation.

### Voyage AI HTTP API

You can also get embeddings by sending HTTP requests to the Atlas Embedding and Reranking API. For example, you can send an HTTP request through the `curl` command in a terminal:

```bash cURL
curl https://ai.mongodb.com/v1/embeddings \
  -H "Content-Type: application/json" \
  -H "Authorization: Bearer $VOYAGE_API_KEY" \
  -d '{
    "input": ["Sample text 1", "Sample text 2"],
    "model": "voyage-4",
    "input_type": "document"
  }'
```

The response is a JSON object containing the embeddings and the token usage:

```json
{
  "object": "list",
  "data": [
    {
      "object": "embedding",
      "embedding": [-0.013131560757756233, 0.019828535616397858 /* ... */],
      "index": 0
    },
    {
      "object": "embedding",
      "embedding": [-0.0069352793507277966, 0.020878976210951805 /* ... */],
      "index": 1
    }
  ],
  "model": "voyage-4",
  "usage": {
    "total_tokens": 10
  }
}
```

Model API keys from Atlas work with `ai.mongodb.com`, except keys scoped to a geography, which use that geography’s endpoint. If you have an API key from the Voyage AI platform instead, see [Migrate your applications to use the Atlas Embedding and Reranking API](https://www.mongodb.com/docs/voyageai/tutorials/migrate-to-atlas/) in the MongoDB documentation.

For the full request and response reference, see [Create text embeddings](https://www.mongodb.com/docs/api/doc/atlas-embedding-and-reranking-api/operation/operation-createembedding) in the Atlas Embedding and Reranking API documentation.

### AWS Marketplace

Voyage AI models are also available on AWS Marketplace through [MongoDB’s seller profile](https://aws.amazon.com/marketplace/seller-profile?id=c9032c7b-70dd-459f-834f-c1e23cf3d092). For instructions, see [Deploy Voyage AI models using AWS Marketplace](https://www.mongodb.com/docs/voyageai/management/aws-marketplace/) in the MongoDB documentation.

## Quickstart example

The following brief example shows how to use embeddings.

Suppose you have a small corpus of six documents to retrieve from:

```python
documents = [
    "The Mediterranean diet emphasizes fish, olive oil, and vegetables, believed to reduce chronic diseases.",
    "Photosynthesis in plants converts light energy into glucose and produces essential oxygen.",
    "20th-century innovations, from radios to smartphones, centered on electronic advancements.",
    "Rivers provide water, irrigation, and habitat for aquatic species, vital for ecosystems.",
    "Apple's conference call to discuss fourth fiscal quarter results and business updates is scheduled for Thursday, November 2, 2023 at 2:00 p.m. PT / 5:00 p.m. ET.",
    "Shakespeare's works, like 'Hamlet' and 'A Midsummer Night's Dream,' endure in literature.",
]
```

First, use Voyage AI to convert each document into an embedding vector.

```python
import voyageai

vo = voyageai.Client()

# Embed the documents
doc_embds = vo.embed(documents, model="voyage-4", input_type="document").embeddings
```

The embeddings allow you to do semantic search / retrieval in the vector space. Consider the following example query:

```python
query = "When is Apple's conference call scheduled?"
```

Next, convert it into an embedding and conduct a nearest neighbor search to find the most relevant document based on the distance in the embedding space.

```python
import numpy as np

# Embed the query
query_embd = vo.embed([query], model="voyage-4", input_type="query").embeddings[0]

# Compute the similarity
# Voyage AI embeddings are normalized to length 1, so dot-product
# and cosine similarity are the same.
similarities = np.dot(doc_embds, query_embd)

retrieved_id = np.argmax(similarities)
print(documents[retrieved_id])
```

Note that `input_type="document"` and `input_type="query"` are used for embedding the document and query, respectively. For more about `input_type`, see [When and how should I use the input\_type parameter?](https://platform.claude.com/docs/en/build-with-claude/embeddings#faq) in the FAQ.

The output is the fifth document, which is indeed the most relevant to the query:

```text wrap
Apple's conference call to discuss fourth fiscal quarter results and business updates is scheduled for Thursday, November 2, 2023 at 2:00 p.m. PT / 5:00 p.m. ET.
```

If you are looking for a detailed set of recipes on how to do RAG with embeddings, including vector databases, see the [RAG recipe](https://platform.claude.com/cookbook/third-party-pinecone-rag-using-pinecone).

## FAQ

<AccordionGroup>
  <Accordion title="Why do Voyage AI embeddings have superior quality?">
    Embedding models rely on powerful neural networks to capture and compress semantic context, similar to generative models. Voyage AI’s team of experienced AI researchers optimizes every component of the embedding process, including:

    * Model architecture
    * Data collection
    * Loss functions
    * Optimizer selection

    Learn more about Voyage AI’s technical approach on the [Voyage AI blog](https://blog.voyageai.com/).
  </Accordion>

  <Accordion title="What embedding models are available and which should I use?">
    For general-purpose embedding, the recommended models are:

    * `voyage-4-large`: Best quality
    * `voyage-4-lite`: Lowest latency and cost
    * `voyage-4`: Balanced performance

    For retrieval, use the `input_type` parameter to specify whether the text is a query or document type.

    Domain-specific models:

    * Legal tasks: `voyage-law-2`
    * Code retrieval and agentic coding: `voyage-code-4`
    * Finance-related tasks: `voyage-finance-2`

    For chunk-level and document-level retrieval: `voyage-context-4`

    For text, images, and video: `voyage-multimodal-3.5`
  </Accordion>

  <Accordion title="Which similarity function should I use?">
    You can use Voyage AI embeddings with dot-product similarity, cosine similarity, or Euclidean distance. For an explanation of embedding similarity, see this [vector similarity guide](https://www.pinecone.io/learn/vector-similarity/).

    Voyage AI embeddings are normalized to length 1, which means that:

    * Cosine similarity is equivalent to dot-product similarity, although the latter can be computed more quickly.
    * Cosine similarity and Euclidean distance result in identical rankings.
  </Accordion>

  <Accordion title="What is the relationship between characters, words, and tokens?">
    See [Tokenization](https://www.mongodb.com/docs/voyageai/tutorials/tokenization/) in the MongoDB documentation.
  </Accordion>

  <Accordion title="When and how should I use the input_type parameter?">
    For all retrieval tasks and use cases (for example, RAG), use the `input_type` parameter to specify whether the input text is a query or document. Do not omit `input_type` or set `input_type=None`. Specifying whether input text is a query or document can create better dense vector representations for retrieval, which can lead to better retrieval quality.

    When using the `input_type` parameter, special prompts are prepended to the input text prior to embedding. Specifically:

    > 📘 **Prompts associated with `input_type`**
    >
    > * For a query, the prompt is `"Represent the query for retrieving supporting documents: "`.
    >
    > * For a document, the prompt is `"Represent the document for retrieval: "`.
    >
    > * Example
    >
    >   * When `input_type="query"`, a query such as “When is Apple’s conference call scheduled?” will become “**Represent the query for retrieving supporting documents:** When is Apple’s conference call scheduled?”
    >   * When `input_type="document"`, a document such as “Apple’s conference call to discuss fourth fiscal quarter results and business updates is scheduled for Thursday, November 2, 2023 at 2:00 p.m. PT / 5:00 p.m. ET.” will become “**Represent the document for retrieval:** Apple’s conference call to discuss fourth fiscal quarter results and business updates is scheduled for Thursday, November 2, 2023 at 2:00 p.m. PT / 5:00 p.m. ET.”
  </Accordion>

  <Accordion title="What quantization options are available?">
    Quantization in embeddings converts high-precision values, such as 32-bit single-precision floating-point numbers, to lower-precision formats such as 8-bit integers or 1-bit binary values, reducing storage, memory, and costs by 4x and 32x, respectively. Supported Voyage AI models enable quantization by specifying the output data type with the `output_dtype` parameter:

    * `float`: Each returned embedding is a list of 32-bit (4-byte) single-precision floating-point numbers. This is the default and provides the highest precision / retrieval accuracy.
    * `int8` and `uint8`: Each returned embedding is a list of 8-bit (1-byte) integers ranging from -128 to 127 and 0 to 255, respectively.
    * `binary` and `ubinary`: Each returned embedding is a list of 8-bit integers that represent bit-packed, quantized single-bit embedding values: `int8` for `binary` and `uint8` for `ubinary`. The length of the returned list of integers is 1/8 of the actual dimension of the embedding. The binary type uses the offset binary method, as the following example shows.

    > **Binary quantization example**
    >
    > Consider the following eight embedding values: -0.03955078, 0.006214142, -0.07446289, -0.039001465, 0.0046463013, 0.00030612946, -0.08496094, and 0.03994751. With binary quantization, values less than or equal to zero will be quantized to a binary zero, and positive values to a binary one, resulting in the following binary sequence: 0, 1, 0, 0, 1, 1, 0, 1. These eight bits are then packed into a single 8-bit integer, 01001101 (with the leftmost bit as the most significant bit).
    >
    > * `ubinary`: The binary sequence is directly converted and represented as the unsigned integer (`uint8`) 77.
    > * `binary`: The binary sequence is represented as the signed integer (`int8`) -51, calculated using the offset binary method (77 - 128 = -51).

    For the models that support each data type, see [Create text embeddings](https://www.mongodb.com/docs/api/doc/atlas-embedding-and-reranking-api/operation/operation-createembedding) in the Atlas Embedding and Reranking API documentation.
  </Accordion>

  <Accordion title="How can I truncate Matryoshka embeddings?">
    Matryoshka learning creates embeddings with coarse-to-fine representations within a single vector. Voyage AI models that support multiple output dimensions, such as `voyage-code-4`, generate such Matryoshka embeddings. To get shorter vectors from the API, pass `output_dimension` (for example, `output_dimension=256`). To shorten vectors you already stored, truncate them by keeping the leading subset of dimensions, then normalize them again. For example, the following Python code demonstrates how to truncate 1024-dimensional vectors to 256 dimensions:

    ```python
    import voyageai
    import numpy as np


    def embd_normalize(v: np.ndarray) -> np.ndarray:
        """
        Normalize the rows of a 2D numpy array to unit vectors by dividing each row by its Euclidean
        norm. Raises a ValueError if any row has a norm of zero to prevent division by zero.
        """
        row_norms = np.linalg.norm(v, axis=1, keepdims=True)
        if np.any(row_norms == 0):
            raise ValueError("Cannot normalize rows with a norm of zero.")
        return v / row_norms


    vo = voyageai.Client()

    # Generate voyage-code-4 vectors, which by default are 1024-dimensional floating-point numbers
    embd = vo.embed(["Sample text 1", "Sample text 2"], model="voyage-code-4").embeddings

    # Set shorter dimension
    short_dim = 256

    # Resize and normalize vectors to shorter dimension
    resized_embd = embd_normalize(np.array(embd)[:, :short_dim]).tolist()
    ```
  </Accordion>
</AccordionGroup>

## Pricing

For the most up-to-date pricing details, see [Model pricing](https://www.mongodb.com/docs/voyageai/management/billing/#model-pricing) in the MongoDB documentation.