---
title: Fast mode
url: https://platform.claude.com/docs/en/build-with-claude/fast-mode
description: Get up to 2.5x higher output tokens per second from supported Claude models.
featureMetadata:
  betaHeader: fast-mode-2026-02-01
  zdr:
    eligibility: eligible
    note: Restrictions apply to [Covered Models](https://platform.claude.com/docs/en/manage-claude/api-and-data-retention#model-specific-data-retention-requirements). Same Messages API endpoint with faster inference. ZDR applies regardless of speed setting.
  supportedModels:
    - claude-fable-5-2
    - claude-mythos-5-2
    - claude-opus-5-6
    - claude-opus-5-5
    - claude-opus-5
  supportedPlatforms:
    Claude API: stable
    Claude Models on Google Cloud (Anthropic managed): stable
    Claude Models on Google Cloud (Google managed): stable
    Microsoft Foundry:
      availability: stable
      note: On Microsoft Foundry, fast mode has its own model IDs, which end in `-fast`. Send requests to a deployment of the fast mode model, and leave out `speed`.
  details:
    - Fast mode's status depends on the model. Some models also need the `fast-mode-2026-02-01` beta header in Messages API requests. See [Availability of fast mode](https://platform.claude.com/docs/en/build-with-claude/fast-mode#feature-availability).
---

**API support**: Usage differs by product.

* **Messages API**: Set `speed: "fast"` on the request.
* **Managed Agents**: Set `speed: "fast"` on the agent’s model object.

Fast mode delivers up to 2.5x higher output tokens per second at premium pricing. Set `speed: "fast"` on your request to opt in.

Fast mode is available for Claude Fable 5.2, Claude Mythos 5.2, and Claude Opus 5.5. For Claude Opus 5.6, it’s available on Claude Models on Google Cloud (Anthropic managed) and Claude Models on Google Cloud (Google managed). It’s in research preview for Claude Opus 5. [Availability](https://platform.claude.com/docs/en/build-with-claude/fast-mode#feature-availability) lists the platforms for each model.

## How fast mode works

Fast mode runs the same model with a faster inference configuration. There is no change to intelligence or capabilities.

* Up to 2.5x higher output tokens per second compared to standard speed
* Speed benefits apply to output tokens per second (OTPS), not time to first token (TTFT)
* Compatible with [Streaming messages](https://platform.claude.com/docs/en/build-with-claude/streaming), where the OTPS gain is most visible

## Basic usage

Choose a model that [Availability](https://platform.claude.com/docs/en/build-with-claude/fast-mode#feature-availability) lists for your platform, and check there whether it needs a beta header. Then, set the speed on your request:

<CodeGroup>
  ```bash cURL
  curl https://api.anthropic.com/v1/messages \
    -H "x-api-key: $ANTHROPIC_API_KEY" \
    -H "anthropic-version: 2026-10-21" \
    -H "content-type: application/json" \
    -d '{
      "model": "claude-opus-5-5",
      "max_tokens": 4096,
      "speed": "fast",
      "messages": [{
        "role": "user",
        "content": "Refactor this module to use dependency injection"
      }]
    }'
  ```

  ```bash CLI
  ant messages create <<'YAML'
  model: claude-opus-5-5
  max_tokens: 4096
  speed: fast
  messages:
    - role: user
      content: Refactor this module to use dependency injection
  YAML
  ```

  ```python Python
  client = anthropic.Anthropic()

  response = client.messages.create(
      model="claude-opus-5-5",
      max_tokens=4096,
      speed="fast",
      messages=[
          {"role": "user", "content": "Refactor this module to use dependency injection"}
      ],
  )

  for block in response.content:
      if block.type == "text":
          print(block.text)
  ```

  ```typescript TypeScript
  const client = new Anthropic();

  const response = await client.messages.create({
    model: "claude-opus-5-5",
    max_tokens: 4096,
    speed: "fast",
    messages: [
      {
        role: "user",
        content: "Refactor this module to use dependency injection"
      }
    ]
  });

  const textBlock = response.content.find((block) => block.type === "text");
  console.log(textBlock?.text);
  ```

  ```csharp C#
  AnthropicClient client = new();

  var response = await client.Messages.Create(new MessageCreateParams
  {
      Model = Model.ClaudeOpus5_5,
      MaxTokens = 4096,
      Speed = Speed.Fast,
      Messages = [
          new UserMessageParam { Content = "Refactor this module to use dependency injection" }
      ],
  });

  foreach (var block in response.Content)
  {
      if (block.TryPickText(out var textBlock))
      {
          Console.WriteLine(textBlock.Text);
      }
  }
  ```

  ```go Go
  client := anthropic.NewClient()

  response, err := client.Messages.New(context.TODO(), anthropic.MessageNewParams{
  	Model:     anthropic.ModelClaudeOpus5_5,
  	MaxTokens: 4096,
  	Speed:     anthropic.MessageNewParamsSpeedFast,
  	Messages: []anthropic.MessageParam{
  		anthropic.NewUserMessage(anthropic.NewTextBlock("Refactor this module to use dependency injection")),
  	},
  })
  if err != nil {
  	log.Fatal(err)
  }
  for _, block := range response.Content {
  	if textBlock, ok := block.AsAny().(anthropic.TextBlock); ok {
  		fmt.Println(textBlock.Text)
  	}
  }
  ```

  ```java Java
  AnthropicClient client = AnthropicOkHttpClient.fromEnv();

  Message response = client.messages().create(
      MessageCreateParams.builder()
          .model(Model.CLAUDE_OPUS_5_5)
          .maxTokens(4096L)
          .speed(MessageCreateParams.Speed.FAST)
          .addUserMessage("Refactor this module to use dependency injection")
          .build());

  response.content().stream()
      .flatMap(block -> block.text().stream())
      .forEach(textBlock -> IO.println(textBlock.text()));
  ```

  ```php PHP
  $client = new Client();

  $response = $client->messages->create(
      model: Model::CLAUDE_OPUS_5_5,
      maxTokens: 4096,
      speed: 'fast',
      messages: [
          ['role' => 'user', 'content' => 'Refactor this module to use dependency injection'],
      ],
  );

  foreach ($response->content as $block) {
      if ($block instanceof \Anthropic\Messages\TextBlock) {
          echo $block->text, PHP_EOL;
      }
  }
  ```

  ```ruby Ruby
  client = Anthropic::Client.new

  response = client.messages.create(
    model: Anthropic::Model::CLAUDE_OPUS_5_5,
    max_tokens: 4096,
    speed: "fast",
    messages: [{ role: "user", content: "Refactor this module to use dependency injection" }]
  )

  response.content.each do |block|
    puts block.text if block.is_a?(Anthropic::Models::TextBlock)
  end
  ```

  ```rust Rust
  let client = Client::from_env()?;

  let question = MessageParam::user("Refactor this module to use dependency injection");
  let params = MessageCreateParams::builder()
      .model(Model::ClaudeOpus5_5)
      .max_tokens(4096)
      .messages([question])
      .speed(Speed::Fast)
      .build();
  let response = client.messages().create(params).await?;
  println!("{}", response.text());
  ```
</CodeGroup>

### Fast mode on Microsoft Foundry

On [Claude in Microsoft Foundry](https://platform.claude.com/docs/en/build-with-claude/claude-in-microsoft-foundry), fast mode has its own model IDs, and the deployment sets the speed. Send fast mode requests to a deployment of the fast mode model, and leave out `speed`:

| Model | Fast mode model ID |
| ----- | ----- |
| Claude Fable 5.2 | `claude-fable-5-2-fast` |
| Claude Mythos 5.2 | `claude-mythos-5-2-fast` |
| Claude Opus 5.5 | `claude-opus-5-5-fast` |

A deployment returns an error for a `speed` value it does not support, even if the model supports that speed. For example, a `claude-opus-5-5` deployment rejects `"fast"`, so use `claude-opus-5-5-fast` instead.

## Rate limits

Fast mode has a dedicated rate limit that is separate from standard rate limits. When you exceed your fast mode rate limit, the API returns a `429` error with a `retry-after` header that says when capacity is available. On [Claude Models on Google Cloud (Google managed)](https://platform.claude.com/docs/en/build-with-claude/claude-models-on-google-cloud/google-managed#rate-limits), Google Cloud manages rate limits and quotas.

Claude Fable 5.2, Claude Mythos 5.2, and Claude Opus 5.5 have a default fast mode rate limit. The default limit applies in the Start, Build, and Scale [usage tiers](https://platform.claude.com/docs/en/api/rate-limits). You don’t need to request fast mode access for these models. Organizations in the Evaluation tier can use fast mode with these models once they move to the Start, Build, or Scale tier.

Claude Opus 5.6 and Claude Opus 5.5 share one fast mode rate limit on [platforms where both have fast mode](https://platform.claude.com/docs/en/build-with-claude/fast-mode#feature-availability).

The response includes headers that indicate your fast mode rate limit status:

| Header | Description |
| ----- | ----- |
| `anthropic-fast-input-tokens-limit` | Maximum fast mode input tokens per minute |
| `anthropic-fast-input-tokens-remaining` | Remaining fast mode input tokens |
| `anthropic-fast-input-tokens-reset` | Time when the fast mode input token limit resets |
| `anthropic-fast-output-tokens-limit` | Maximum fast mode output tokens per minute |
| `anthropic-fast-output-tokens-remaining` | Remaining fast mode output tokens |
| `anthropic-fast-output-tokens-reset` | Time when the fast mode output token limit resets |

To see your fast mode rate limits, go to the [Rate limits](https://platform.claude.com/spending/rate-limits) page in the Claude Console.

Fast mode also has its own [ramp limits](https://platform.claude.com/docs/en/api/rate-limits#ramp-limits). After a sharp increase in fast mode usage, requests can return a `429` error even while you’re under your fast mode rate limit.

## Checking which speed was used

The response `usage` object includes a `speed` field that shows whether the request ran at `"fast"` or `"standard"` speed:

<CodeGroup>
  ```bash cURL
  curl https://api.anthropic.com/v1/messages \
    -H "x-api-key: $ANTHROPIC_API_KEY" \
    -H "anthropic-version: 2026-10-21" \
    -H "content-type: application/json" \
    -d '{
      "model": "claude-opus-5-5",
      "max_tokens": 1024,
      "speed": "fast",
      "messages": [{"role": "user", "content": "Hello"}]
    }'
  ```

  ```bash CLI
  ant messages create <<'YAML'
  model: claude-opus-5-5
  max_tokens: 1024
  speed: fast
  messages:
    - role: user
      content: Hello
  YAML
  ```

  ```python Python
  client = anthropic.Anthropic()

  response = client.messages.create(
      model="claude-opus-5-5",
      max_tokens=1024,
      speed="fast",
      messages=[{"role": "user", "content": "Hello"}],
  )

  print(response.usage.speed)  # "fast" or "standard"
  ```

  ```typescript TypeScript
  const client = new Anthropic();

  const response = await client.messages.create({
    model: "claude-opus-5-5",
    max_tokens: 1024,
    speed: "fast",
    messages: [{ role: "user", content: "Hello" }]
  });

  console.log(response.usage.speed); // "fast" or "standard"
  ```

  ```csharp C#
  AnthropicClient client = new();

  var response = await client.Messages.Create(new MessageCreateParams
  {
      Model = Model.ClaudeOpus5_5,
      MaxTokens = 1024,
      Speed = Speed.Fast,
      Messages = [new UserMessageParam { Content = "Hello" }],
  });

  Console.WriteLine(response.Usage.Speed);  // "fast" or "standard"
  ```

  ```go Go
  client := anthropic.NewClient()

  response, err := client.Messages.New(context.TODO(), anthropic.MessageNewParams{
  	Model:     anthropic.ModelClaudeOpus5_5,
  	MaxTokens: 1024,
  	Speed:     anthropic.MessageNewParamsSpeedFast,
  	Messages: []anthropic.MessageParam{
  		anthropic.NewUserMessage(anthropic.NewTextBlock("Hello")),
  	},
  })
  if err != nil {
  	log.Fatal(err)
  }
  fmt.Println(response.Usage.Speed) // "fast" or "standard"
  ```

  ```java Java
  AnthropicClient client = AnthropicOkHttpClient.fromEnv();

  MessageCreateParams params = MessageCreateParams.builder()
      .model(Model.CLAUDE_OPUS_5_5)
      .maxTokens(1024L)
      .speed(MessageCreateParams.Speed.FAST)
      .addUserMessage("Hello")
      .build();

  Message response = client.messages().create(params);
  IO.println(response.usage().speed().orElseThrow());  // "fast" or "standard"
  ```

  ```php PHP
  $client = new Client();

  $response = $client->messages->create(
      model: Model::CLAUDE_OPUS_5_5,
      maxTokens: 1024,
      speed: 'fast',
      messages: [['role' => 'user', 'content' => 'Hello']],
  );

  echo $response->usage->speed;  // "fast" or "standard"
  ```

  ```ruby Ruby
  client = Anthropic::Client.new

  response = client.messages.create(
    model: Anthropic::Model::CLAUDE_OPUS_5_5,
    max_tokens: 1024,
    speed: "fast",
    messages: [{ role: "user", content: "Hello" }]
  )

  puts(response.usage.speed)  # "fast" or "standard"
  ```

  ```rust Rust
  let client = Client::from_env()?;

  let question = MessageParam::user("Hello");
  let params = MessageCreateParams::builder()
      .model(Model::ClaudeOpus5_5)
      .max_tokens(1024)
      .messages([question])
      .speed(Speed::Fast)
      .build();
  let response = client.messages().create(params).await?;

  if let Some(speed) = response.usage.speed {
      println!("{speed}"); // "fast" or "standard"
  }
  ```
</CodeGroup>

```json Output
{
  "id": "msg_01XFDUDYJgAACzvnptvVoYEL",
  "type": "message",
  "role": "assistant",
  // ...
  "usage": {
    "input_tokens": 8,
    "output_tokens": 12,
    "speed": "fast"
  }
}
```

A request with `speed: "fast"` can have these outcomes:

* **Supported model:** When the request runs at fast speed, `usage.speed` is `"fast"`.
* **Unsupported model:** A request to a [model that doesn’t support fast mode](https://platform.claude.com/docs/en/build-with-claude/fast-mode#feature-availability) returns an error.
* **Limits or capacity exceeded:** A request that exceeds fast mode’s rate limits, ramp limits, or capacity returns a `429` or `529` error.
* **Claude Opus 4.6 with the beta header:** Claude Opus 4.6 doesn’t support fast mode. Instead of returning an error, a request with the `fast-mode-2026-02-01` beta header succeeds but runs at standard speed, and `usage.speed` shows `"standard"`. On Claude Models on Google Cloud (Anthropic managed), the request returns a `400` error even with the header.

To track fast mode usage and costs across your organization, see the [Usage and Cost Analytics API](https://platform.claude.com/docs/en/manage-claude/usage-cost-analytics-api).

## Retries and fallbacks

### Automatic retries

The SDK automatically retries fast mode `429` errors up to two times by default (configurable with `max_retries` (typescript, php: `maxRetries`; java: `.maxRetries()`; csharp: `MaxRetries`; go: `option.WithMaxRetries()`; rust: `.max_retries()`)). Before each retry, it waits for the delay in the `retry-after` header. Because fast mode rate limits use continuous token replenishment, their `retry-after` delay is typically short, and requests succeed once capacity is available.

### Falling back to standard speed

If you’d prefer to fall back to standard speed rather than wait for fast mode capacity, catch the rate limit error and retry without `speed: "fast"`. On Claude in Microsoft Foundry, the deployment sets the speed, so retry on a deployment of the standard model instead. Set `max_retries` (typescript, php: `maxRetries`; java: `.maxRetries()`; csharp: `MaxRetries`; go: `option.WithMaxRetries()`; rust: `.max_retries()`) to `0` on the initial fast request to skip automatic retries and fail immediately on rate limit errors.

<Note>
  Falling back from fast to standard speed results in a [prompt cache](https://platform.claude.com/docs/en/build-with-claude/prompt-caching) miss. Requests at different speeds do not share cached prefixes.
</Note>

If Claude refuses a fast mode request, [Fallback with fast mode](https://platform.claude.com/docs/en/build-with-claude/refusals-and-fallback/reference/fast-mode) shows how to fall back at standard speed.

Because setting `max_retries` (typescript, php: `maxRetries`; java: `.maxRetries()`; csharp: `MaxRetries`; go: `option.WithMaxRetries()`; rust: `.max_retries()`) to `0` also disables retries for other transient errors (overloaded, internal server errors), the following examples resend the request after those errors.

<CodeGroup exclude="shell:cURL, shell:CLI">
  ```python Python
  client = anthropic.Anthropic()


  def create_message_with_fast_fallback(max_retries=0, max_attempts=3, **params):
      try:
          return client.with_options(max_retries=max_retries).messages.create(**params)
      except anthropic.RateLimitError:
          if params.get("speed") == "fast":
              del params["speed"]
              return create_message_with_fast_fallback(max_retries=max_retries, **params)
          raise
      except (
          anthropic.APIStatusError,
          anthropic.APIConnectionError,
      ) as error:
          if isinstance(error, anthropic.APIStatusError) and error.status_code < 500:
              raise
          if max_attempts > 1:
              return create_message_with_fast_fallback(
                  max_retries=max_retries, max_attempts=max_attempts - 1, **params
              )
          raise


  message = create_message_with_fast_fallback(
      model="claude-opus-5-5",
      max_tokens=1024,
      messages=[{"role": "user", "content": "Hello"}],
      speed="fast",
      max_retries=0,
  )
  ```

  ```typescript TypeScript
  const client = new Anthropic();

  async function createMessageWithFastFallback(
    params: Anthropic.MessageCreateParamsNonStreaming,
    requestOptions?: Anthropic.RequestOptions,
    maxAttempts: number = 3
  ): Promise<Anthropic.Message> {
    try {
      return await client.messages.create(params, requestOptions);
    } catch (e) {
      if (e instanceof Anthropic.RateLimitError && params.speed === "fast") {
        const { speed, ...rest } = params;
        return createMessageWithFastFallback(rest);
      }
      if (
        e instanceof Anthropic.InternalServerError ||
        e instanceof Anthropic.APIConnectionError
      ) {
        if (maxAttempts > 1) {
          return createMessageWithFastFallback(params, undefined, maxAttempts - 1);
        }
      }
      throw e;
    }
  }

  const message = await createMessageWithFastFallback(
    {
      model: "claude-opus-5-5",
      max_tokens: 1024,
      messages: [{ role: "user", content: "Hello" }],
      speed: "fast"
    },
    { maxRetries: 0 }
  );
  ```

  ```csharp C#
  AnthropicClient client = new();

  async Task<Message> CreateMessageWithFastFallback(
      MessageCreateParams parameters,
      int? maxRetries = null,
      int maxAttempts = 3)
  {
      try
      {
          var requestClient = maxRetries is int retries
              ? client.WithOptions(options => options with { MaxRetries = retries })
              : client;
          return await requestClient.Messages.Create(parameters);
      }
      catch (AnthropicRateLimitException)
      {
          if (parameters.Speed is not null)
          {
              return await CreateMessageWithFastFallback(
                  parameters with { Speed = null });
          }
          throw;
      }
      catch (Anthropic5xxException)
      {
          if (maxAttempts > 1)
          {
              return await CreateMessageWithFastFallback(
                  parameters, maxAttempts: maxAttempts - 1);
          }
          throw;
      }
  }

  var message = await CreateMessageWithFastFallback(
      new MessageCreateParams
      {
          Model = Model.ClaudeOpus5_5,
          MaxTokens = 1024,
          Messages = [new UserMessageParam { Content = "Hello" }],
          Speed = Speed.Fast,
      },
      maxRetries: 0);
  ```

  ```go Go
  func createMessageWithFastFallback(
  	ctx context.Context,
  	client *anthropic.Client,
  	params anthropic.MessageNewParams,
  	maxAttempts int,
  	opts ...option.RequestOption,
  ) (*anthropic.Message, error) {
  	message, err := client.Messages.New(ctx, params, opts...)
  	if err != nil {
  		var apierr *anthropic.Error
  		if errors.As(err, &apierr) && apierr.StatusCode == 429 && params.Speed != "" {
  			params.Speed = ""
  			return createMessageWithFastFallback(ctx, client, params, maxAttempts)
  		}
  		if (errors.As(err, &apierr) && apierr.StatusCode >= 500) || !errors.As(err, &apierr) {
  			if maxAttempts > 1 {
  				return createMessageWithFastFallback(ctx, client, params, maxAttempts-1)
  			}
  		}
  		return nil, err
  	}
  	return message, nil
  }

  func main() {
  	client := anthropic.NewClient()
  	message, err := createMessageWithFastFallback(
  		context.TODO(),
  		&client,
  		anthropic.MessageNewParams{
  			Model:     anthropic.ModelClaudeOpus5_5,
  			MaxTokens: 1024,
  			Messages: []anthropic.MessageParam{
  				anthropic.NewUserMessage(anthropic.NewTextBlock("Hello")),
  			},
  			Speed: anthropic.MessageNewParamsSpeedFast,
  		},
  		3,
  		option.WithMaxRetries(0),
  	)
  	if err != nil {
  		panic(err)
  	}
  	fmt.Println(message)
  }
  ```

  ```java Java
  import com.anthropic.errors.InternalServerException;
  import com.anthropic.errors.RateLimitException;
  // ...
  // Disable SDK auto-retry so the fallback logic that follows handles it
  AnthropicClient client =
      AnthropicOkHttpClient.builder()
          .fromEnv()
          .maxRetries(0)
          .build();

  Message createMessageWithFastFallback(
          MessageCreateParams params, int maxAttempts) {
      try {
          return client.messages().create(params);
      } catch (RateLimitException e) {
          if (params.speed().isPresent()) {
              MessageCreateParams retryParams = params.toBuilder()
                  .speed(Optional.empty())
                  .build();
              return createMessageWithFastFallback(retryParams, maxAttempts);
          }
          throw e;
      } catch (InternalServerException e) {
          if (maxAttempts > 1) {
              return createMessageWithFastFallback(params, maxAttempts - 1);
          }
          throw e;
      }
  }

  void main() {
      Message message = createMessageWithFastFallback(
          MessageCreateParams.builder()
              .model(Model.CLAUDE_OPUS_5_5)
              .maxTokens(1024L)
              .addUserMessage("Hello")
              .speed(MessageCreateParams.Speed.FAST)
              .build(),
          3);
      message.content().stream()
          .flatMap(block -> block.text().stream())
          .forEach(textBlock -> IO.println(textBlock.text()));
  }
  ```

  ```php PHP
  use Anthropic\Core\Exceptions\APIConnectionException;
  use Anthropic\Core\Exceptions\InternalServerException;
  use Anthropic\Core\Exceptions\RateLimitException;
  use Anthropic\Messages\Model;
  use Anthropic\RequestOptions;

  $client = new Client();

  function createMessageWithFastFallback(
      Client $client,
      array $params,
      ?RequestOptions $requestOptions = null,
      int $maxAttempts = 3,
  ) {
      try {
          return $client->messages->create(
              ...$params,
              requestOptions: $requestOptions,
          );
      } catch (RateLimitException $e) {
          if (isset($params['speed'])) {
              unset($params['speed']);
              return createMessageWithFastFallback($client, $params);
          }
          throw $e;
      } catch (InternalServerException | APIConnectionException $e) {
          if ($maxAttempts > 1) {
              return createMessageWithFastFallback(
                  $client, $params, maxAttempts: $maxAttempts - 1
              );
          }
          throw $e;
      }
  }

  $message = createMessageWithFastFallback(
      $client,
      [
          'model' => Model::CLAUDE_OPUS_5_5,
          'maxTokens' => 1024,
          'messages' => [['role' => 'user', 'content' => 'Hello']],
          'speed' => 'fast',
      ],
      RequestOptions::with(maxRetries: 0),
  );
  ```

  ```ruby Ruby
  client = Anthropic::Client.new

  def create_message_with_fast_fallback(client, request_options: {}, max_attempts: 3, **params)
    client.messages.create(**params, request_options: request_options)
  rescue Anthropic::Errors::RateLimitError
    raise unless params[:speed] == "fast"
    params.delete(:speed)
    create_message_with_fast_fallback(client, **params)
  rescue Anthropic::Errors::InternalServerError, Anthropic::Errors::APIConnectionError
    raise unless max_attempts > 1
    create_message_with_fast_fallback(client, max_attempts: max_attempts - 1, **params)
  end

  message = create_message_with_fast_fallback(
    client,
    model: Anthropic::Model::CLAUDE_OPUS_5_5,
    max_tokens: 1024,
    messages: [{ role: "user", content: "Hello" }],
    speed: "fast",
    request_options: { max_retries: 0 }
  )
  ```

  ```rust Rust
  async fn create_message_with_fast_fallback(
      client: &Client,
      mut params: MessageCreateParams,
      mut max_attempts: u32,
  ) -> anthropic::Result<Message> {
      loop {
          let is_fast = params.speed == Nullable::Some(Speed::Fast);
          let max_retries = if is_fast { 0 } else { 2 };
          let call = client.messages().create(&params).max_retries(max_retries);
          match call.await {
              Ok(message) => return Ok(message),
              Err(CallError::Api(error)) if error.kind() == ApiErrorKind::RateLimit && is_fast => {
                  params.speed = Nullable::Unset;
              }
              Err(CallError::Api(error)) if error.status().is_server_error() && max_attempts > 1 => {
                  max_attempts -= 1;
              }
              Err(CallError::Connection(_) | CallError::Timeout(_)) if max_attempts > 1 => {
                  max_attempts -= 1;
              }
              Err(error) => return Err(error.into()),
          }
      }
  }

  #[tokio::main]
  async fn main() -> anthropic::Result<()> {
      let client = Client::from_env()?;

      let question = MessageParam::user("Hello");
      let params = MessageCreateParams::builder()
          .model(Model::ClaudeOpus5_5)
          .max_tokens(1024)
          .messages([question])
          .speed(Speed::Fast)
          .build();
      let message = create_message_with_fast_fallback(&client, params, 3).await?;
      Ok(())
  }
  ```
</CodeGroup>

## Considerations

* **Batch API:** Fast mode is not available with the [Batch API](https://platform.claude.com/docs/en/build-with-claude/batch-processing).
* **Priority Tier:** Fast mode is not available with a [Priority Tier](https://platform.claude.com/docs/en/api/service-tiers) commitment.

## Pricing

Fast mode is priced at a multiplier on standard rates across the full context window, including requests over 200k input tokens:

| Model | Input | Output |
| ----- | ----- | ----- |
| Claude Fable 5.2 | $16 USD / MTok | $80 USD / MTok |
| Claude Mythos 5.2 | $16 USD / MTok | $80 USD / MTok |
| Claude Opus 5.6 | $8 USD / MTok | $40 USD / MTok |
| Claude Opus 5.5 | $8 USD / MTok | $40 USD / MTok |
| Claude Opus 5 | $10 USD / MTok | $50 USD / MTok |

[Prompt caching multipliers](https://platform.claude.com/docs/en/about-claude/pricing#prompt-caching) and the [data residency multiplier](https://platform.claude.com/docs/en/about-claude/pricing#data-residency-pricing) apply on top of fast mode prices. For complete pricing details, see the [Pricing](https://platform.claude.com/docs/en/about-claude/pricing#fast-mode-pricing) page.

On Claude Models on Google Cloud (Google managed), Google Cloud sets fast mode prices. For those prices, see [Cloud platform pricing](https://platform.claude.com/docs/en/about-claude/pricing#cloud-platform-pricing).

## Availability

Fast mode is available or in research preview on select models and eligible for zero data retention and HIPAA readiness.

### API support

To access fast mode on Claude Opus 5, contact your account manager.

* **[Messages API](https://platform.claude.com/docs/en/build-with-claude/working-with-messages)**: Set `speed: "fast"` on the request.
* **[Managed Agents](https://platform.claude.com/docs/en/managed-agents/overview)**: Set `speed: "fast"` on the agent’s model object.

#### Claude API

| API | Status | Models |
| ----- | ----- | ----- |
| [Messages API](https://platform.claude.com/docs/en/build-with-claude/working-with-messages) | Available | [Claude Fable 5.2](https://platform.claude.com/docs/en/models/fable-5-2/overview), [Claude Mythos 5.2](https://platform.claude.com/docs/en/models/mythos-5-2/overview), [Claude Opus 5.5](https://platform.claude.com/docs/en/models/opus-5-5/overview) |
| [Messages API](https://platform.claude.com/docs/en/build-with-claude/working-with-messages) | Research preview | [Claude Opus 5](https://platform.claude.com/docs/en/models/opus-5/overview) |
| [Managed Agents](https://platform.claude.com/docs/en/managed-agents/overview) | Available | Claude Opus 5.5 |
| [Managed Agents](https://platform.claude.com/docs/en/managed-agents/overview) | Research preview | Claude Opus 5 |

#### [Claude Models on Google Cloud (Anthropic managed)](https://platform.claude.com/docs/en/build-with-claude/claude-models-on-google-cloud/anthropic-managed)

| API | Status | Models |
| ----- | ----- | ----- |
| [Messages API](https://platform.claude.com/docs/en/build-with-claude/working-with-messages) | Available | Claude Fable 5.2, Claude Mythos 5.2, [Claude Opus 5.6](https://platform.claude.com/docs/en/models/opus-5-6/overview), Claude Opus 5.5 |
| [Managed Agents](https://platform.claude.com/docs/en/managed-agents/overview) | Available | Claude Opus 5.6, Claude Opus 5.5 |

#### [Claude Models on Google Cloud (Google managed)](https://platform.claude.com/docs/en/build-with-claude/claude-models-on-google-cloud/google-managed)

| API | Status | Models |
| ----- | ----- | ----- |
| [Messages API](https://platform.claude.com/docs/en/build-with-claude/working-with-messages) | Available | Claude Fable 5.2, Claude Mythos 5.2, Claude Opus 5.6 |

#### [Microsoft Foundry (hosted on Azure)](https://platform.claude.com/docs/en/build-with-claude/claude-in-microsoft-foundry)

| API | Status | Models |
| ----- | ----- | ----- |
| [Messages API](https://platform.claude.com/docs/en/build-with-claude/working-with-messages) | Available<sup>1</sup> | Claude Opus 5.5 |

1. On Microsoft Foundry, fast mode has its own model IDs, which end in `-fast`. Send requests to a deployment of the fast mode model, and leave out `speed`.

#### [Microsoft Foundry (hosted on Anthropic)](https://platform.claude.com/docs/en/build-with-claude/claude-in-microsoft-foundry)

| API | Status | Models |
| ----- | ----- | ----- |
| [Messages API](https://platform.claude.com/docs/en/build-with-claude/working-with-messages) | Available<sup>1</sup> | Claude Fable 5.2, Claude Mythos 5.2 |

1. On Microsoft Foundry, fast mode has its own model IDs, which end in `-fast`. Send requests to a deployment of the fast mode model, and leave out `speed`.

### Required beta headers

[Beta headers overview](https://platform.claude.com/docs/en/api/beta-headers)

Beta headers allow you to access experimental features and new model capabilities before they become part of the standard API.

| Header | APIs | Models |
| ----- | ----- | ----- |
| `fast-mode-2026-02-01` | [Messages API](https://platform.claude.com/docs/en/build-with-claude/working-with-messages) | Claude Opus 5 |

### Data handling

[Data handling overview](https://platform.claude.com/docs/en/manage-claude/api-and-data-retention#feature-eligibility)

| Item | Zero data retention | HIPAA |
| ----- | ----- | ----- |
| Status | Eligible (restrictions apply to [Covered Models](https://platform.claude.com/docs/en/manage-claude/api-and-data-retention#model-specific-data-retention-requirements)) | Eligible |
| Details | Same Messages API endpoint with faster inference. ZDR applies regardless of speed setting. | — |

Applicable endpoints:

* `/v1/messages` with `speed: "fast"`

## Next steps

<CardGroup cols={2}>
  <Card title="Structured outputs" icon="code-brackets" href="https://platform.claude.com/docs/en/build-with-claude/structured-outputs">
    Get validated JSON results from agent workflows.
  </Card>

  <Card title="Pricing" icon="calculator" href="https://platform.claude.com/docs/en/about-claude/pricing#fast-mode-pricing">
    Learn about Anthropic’s pricing structure for models and features.
  </Card>

  <Card title="Effort" icon="gauge" href="https://platform.claude.com/docs/en/build-with-claude/effort">
    Control how many tokens Claude uses when responding with the effort parameter, trading off between response thoroughness and token efficiency.
  </Card>

  <Card title="Streaming messages" icon="arrow-right" href="https://platform.claude.com/docs/en/build-with-claude/streaming">
    Stream Messages API responses incrementally with server-sent events, including text, tool use, and extended thinking deltas.
  </Card>
</CardGroup>