---
title: Multilingual support
url: https://platform.claude.com/docs/en/build-with-claude/multilingual-support
description: Claude excels at tasks across multiple languages, maintaining strong cross-lingual performance relative to English.
featureMetadata:
  status: stable
  supportedModels:
    - claude-fable-5-2
    - claude-mythos-5-2
    - claude-fable-5-1
    - claude-mythos-5-1
    - claude-fable-5
    - claude-mythos-5
    - claude-mythos-preview
    - claude-opus-5-6
    - claude-opus-5-5
    - claude-opus-5
    - claude-sonnet-5-6
    - claude-sonnet-5-5
    - claude-sonnet-5
    - claude-haiku-5-5
    - claude-haiku-4-5-20251001
    - claude-opus-4-8
    - claude-opus-4-7
    - claude-opus-4-6
    - claude-sonnet-4-6
    - claude-opus-4-5-20251101
  supportedPlatforms:
    Claude API: stable
    Amazon Bedrock: stable
    Amazon Bedrock (bedrock-runtime): stable
    Claude Platform on AWS: stable
    Claude Models on Google Cloud (Anthropic managed): stable
    Claude Models on Google Cloud (Google managed): stable
    Microsoft Foundry: stable
---

## Overview

Claude demonstrates robust multilingual capabilities, with particularly strong performance in zero-shot tasks across languages.

Claude is capable in many languages beyond those benchmarked in the following table. Test with any languages relevant to your specific use cases.

## Performance data

The following table shows zero-shot scores for Claude models on [Global-MMLU](https://arxiv.org/abs/2412.03304), which extends the [MMLU (Massive Multitask Language Understanding)](https://en.wikipedia.org/wiki/MMLU) test set to 42 languages. Each score is a percentage of the same model’s English score:

| Language | Claude Fable 5.2 | Claude Opus 5.6 | Claude Sonnet 5.6 | Claude Haiku 5.5 |
| ----- | ----- | ----- | ----- | ----- |
| English | 100% | 100% | 100% | 100% |
| Spanish | 99.8% | 99.6% | 99.2% | 98.1% |
| Portuguese (Brazil) | 99.4% | 99.3% | 99.1% | 98.1% |
| Italian | 99.5% | 99.3% | 99.0% | 97.7% |
| French | 99.6% | 99.2% | 99.0% | 97.7% |
| Indonesian | 99.4% | 99.2% | 98.6% | 97.1% |
| German | 99.5% | 99.1% | 98.8% | 97.4% |
| Arabic | 99.6% | 99.2% | 98.7% | 96.6% |
| Chinese (Simplified) | 99.6% | 99.2% | 98.9% | 97.7% |
| Korean | 99.6% | 99.0% | 98.5% | 97.0% |
| Japanese | 99.5% | 99.0% | 98.7% | 97.4% |
| Hindi | 99.4% | 99.2% | 98.8% | 96.6% |
| Bengali | 99.2% | 98.8% | 98.0% | 95.4% |
| Swahili | 99.2% | 98.4% | 97.7% | 94.0% |
| Yoruba | 98.5% | 97.2% | 95.0% | 87.0% |

All scores use [adaptive thinking](https://platform.claude.com/docs/en/build-with-claude/thinking) at the `max` [effort level](https://platform.claude.com/docs/en/build-with-claude/effort). Scores exclude questions that safety classifiers blocked or that went unanswered. For each score in the table, at most 1.7 percent of the questions are excluded.

<Note>
  Use the table to compare languages within a model, not to rank models. Differences of less than about 1 percentage point are within measurement noise.
</Note>

***

## Set the response language

Claude infers the response language from the conversation, but for production applications you should state the target language explicitly. The most reliable place to do this is the system prompt, which keeps the instruction stable across every turn of a conversation.

<CodeGroup>
  ```bash cURL
  curl https://api.anthropic.com/v1/messages \
    -H "content-type: application/json" \
    -H "x-api-key: $ANTHROPIC_API_KEY" \
    -H "anthropic-version: 2026-10-21" \
    -d '{
      "model": "claude-opus-5-6",
      "max_tokens": 1024,
      "system": "Always respond in French, regardless of the language the user writes in.",
      "messages": [
        {"role": "user", "content": "How do I reset my password?"}
      ]
    }'
  ```

  ```bash CLI
  ant messages create \
    --model claude-opus-5-6 \
    --max-tokens 1024 \
    --system "Always respond in French, regardless of the language the user writes in." \
    --message '{role: user, content: "How do I reset my password?"}'
  ```

  ```python Python
  client = anthropic.Anthropic()

  message = client.messages.create(
      model="claude-opus-5-6",
      max_tokens=1024,
      system="Always respond in French, regardless of the language the user writes in.",
      messages=[{"role": "user", "content": "How do I reset my password?"}],
  )

  print(message.content)
  ```

  ```typescript TypeScript
  const client = new Anthropic();

  const message = await client.messages.create({
    model: "claude-opus-5-6",
    max_tokens: 1024,
    system: "Always respond in French, regardless of the language the user writes in.",
    messages: [{ role: "user", content: "How do I reset my password?" }]
  });

  console.log(message.content);
  ```

  ```csharp C#
  AnthropicClient client = new();

  var parameters = new MessageCreateParams
  {
      Model = Model.ClaudeOpus5_6,
      MaxTokens = 1024,
      System = "Always respond in French, regardless of the language the user writes in.",
      Messages = [new UserMessageParam { Content = "How do I reset my password?" }]
  };

  var message = await client.Messages.Create(parameters);
  Console.WriteLine(message);
  ```

  ```go Go
  client := anthropic.NewClient()

  message, err := client.Messages.New(context.TODO(), anthropic.MessageNewParams{
  	Model:     anthropic.ModelClaudeOpus5_6,
  	MaxTokens: 1024,
  	System: []anthropic.TextBlockParam{
  		{Text: "Always respond in French, regardless of the language the user writes in."},
  	},
  	Messages: []anthropic.MessageParam{
  		anthropic.NewUserMessage(anthropic.NewTextBlock("How do I reset my password?")),
  	},
  })
  if err != nil {
  	log.Fatal(err)
  }
  fmt.Println(message.Content)
  ```

  ```java Java
  AnthropicClient client = AnthropicOkHttpClient.fromEnv();

  MessageCreateParams params = MessageCreateParams.builder()
      .model(Model.CLAUDE_OPUS_5_6)
      .maxTokens(1024)
      .system("Always respond in French, regardless of the language the user writes in.")
      .addUserMessage("How do I reset my password?")
      .build();

  Message message = client.messages().create(params);
  System.out.println(message.content());
  ```

  ```php PHP
  $client = new Client();

  $message = $client->messages->create(
      maxTokens: 1024,
      messages: [
          ['role' => 'user', 'content' => 'How do I reset my password?']
      ],
      model: Model::CLAUDE_OPUS_5_6,
      system: 'Always respond in French, regardless of the language the user writes in.',
  );

  echo json_encode($message->content, JSON_PRETTY_PRINT), PHP_EOL;
  ```

  ```ruby Ruby
  client = Anthropic::Client.new

  message = client.messages.create(
    model: Anthropic::Model::CLAUDE_OPUS_5_6,
    max_tokens: 1024,
    system: "Always respond in French, regardless of the language the user writes in.",
    messages: [
      { role: "user", content: "How do I reset my password?" }
    ]
  )

  puts message.content
  ```

  ```rust Rust
  let client = Client::from_env()?;

  let question = MessageParam::user("How do I reset my password?");
  let params = MessageCreateParams::builder()
      .model(Model::ClaudeOpus5_6)
      .max_tokens(1024)
      .messages([question])
      .system("Always respond in French, regardless of the language the user writes in.")
      .build();
  let message = client.messages().create(params).await?;

  println!("{:#?}", message.content);
  ```
</CodeGroup>

If your application lets users pick a language at runtime, interpolate that choice into the system prompt rather than relying on Claude to infer it from the user’s message. To translate between two specific languages, name both: `Translate the user's message from German to Korean. Respond with only the translation.`

***

## Best practices

When working with multilingual content:

1. **Provide clear language context:** Although Claude can detect the target language automatically, explicitly stating the input and output languages you want improves reliability. For enhanced fluency, you can prompt Claude to use “idiomatic speech as if it were a native speaker.”
2. **Use native scripts:** Submit text in its native script rather than transliteration for optimal results.
3. **Consider cultural context:** Effective communication often requires cultural and regional awareness beyond pure translation.

Also follow the general guidance in [Prompt engineering overview](https://platform.claude.com/docs/en/build-with-claude/prompt-engineering/overview) to further improve output quality.

***

## Language support considerations

* Claude processes input and generates output in most world languages that use standard Unicode characters.
* Performance varies by language, with particularly strong capabilities in widely spoken languages.
* Even in languages with fewer digital resources, Claude maintains meaningful capabilities.

## Next steps

<CardGroup cols={2}>
  <Card title="Prompt engineering overview" icon="edit" href="https://platform.claude.com/docs/en/build-with-claude/prompt-engineering/overview">
    Apply general prompting techniques to improve multilingual output quality.
  </Card>

  <Card title="Customer support agent" icon="headset" href="https://platform.claude.com/docs/en/about-claude/use-case-guides/customer-support-chat">
    Build a customer support chatbot. One chatbot can serve customers in many languages.
  </Card>

  <Card title="Models overview" icon="table" href="https://platform.claude.com/docs/en/models/overview">
    Compare model tiers to balance multilingual quality against cost and latency.
  </Card>

  <Card title="Define success criteria and build evaluations" icon="scales" href="https://platform.claude.com/docs/en/test-and-evaluate/develop-tests">
    Apply general evaluation methods to measure output quality in each language you support.
  </Card>
</CardGroup>

## Availability

Multilingual support is available on every model.

### API support

* **[Messages API](https://platform.claude.com/docs/en/build-with-claude/working-with-messages)**: Always on.
* **[Managed Agents](https://platform.claude.com/docs/en/managed-agents/overview)**: Always on.

#### Claude API, [Claude Platform on AWS](https://platform.claude.com/docs/en/build-with-claude/claude-platform-on-aws), [Claude Models on Google Cloud (Anthropic managed)](https://platform.claude.com/docs/en/build-with-claude/claude-models-on-google-cloud/anthropic-managed)

| API | Status | Models |
| ----- | ----- | ----- |
| [Messages API](https://platform.claude.com/docs/en/build-with-claude/working-with-messages) | Available | [All models](https://platform.claude.com/docs/en/models/overview) |
| [Managed Agents](https://platform.claude.com/docs/en/managed-agents/overview) | Available | All models |

#### [Amazon Bedrock](https://platform.claude.com/docs/en/build-with-claude/claude-in-amazon-bedrock), [Amazon Bedrock (bedrock-runtime)](https://platform.claude.com/docs/en/build-with-claude/claude-on-amazon-bedrock-legacy), [Claude Models on Google Cloud (Google managed)](https://platform.claude.com/docs/en/build-with-claude/claude-models-on-google-cloud/google-managed), [Microsoft Foundry](https://platform.claude.com/docs/en/build-with-claude/claude-in-microsoft-foundry)

| API | Status | Models |
| ----- | ----- | ----- |
| [Messages API](https://platform.claude.com/docs/en/build-with-claude/working-with-messages) | Available | All models |