---
title: Search results
url: https://platform.claude.com/docs/en/build-with-claude/search-results
description: Get natural citations for RAG applications by providing search results with source attribution
featureMetadata:
  status: stable
  zdr:
    eligibility: eligible
    note: Restrictions apply to [Covered Models](https://platform.claude.com/docs/en/manage-claude/api-and-data-retention#model-specific-data-retention-requirements).
  supportedModels:
    - claude-fable-5-2
    - claude-mythos-5-2
    - claude-fable-5-1
    - claude-mythos-5-1
    - claude-fable-5
    - claude-mythos-5
    - claude-mythos-preview
    - claude-opus-5-6
    - claude-opus-5-5
    - claude-opus-5
    - claude-sonnet-5-6
    - claude-sonnet-5-5
    - claude-sonnet-5
    - claude-haiku-5-5
    - claude-haiku-4-5-20251001
    - claude-opus-4-8
    - claude-opus-4-7
    - claude-opus-4-6
    - claude-sonnet-4-6
    - claude-opus-4-5-20251101
  supportedPlatforms:
    Claude API: stable
    Amazon Bedrock: stable
    Amazon Bedrock (bedrock-runtime): stable
    Claude Platform on AWS: stable
    Claude Models on Google Cloud (Anthropic managed): stable
    Claude Models on Google Cloud (Google managed): stable
    Microsoft Foundry: stable
---

**API support**: Usage differs by product.

* **Messages API**: Send `search_result` blocks in a tool result or directly in a user message.
* **Managed Agents**: Accepted only in tool results. Set `citations.enabled` to `true` in each `search_result` block. `agent.message` events don’t include citations.

Search result content blocks let Claude cite your own content the same way it cites web search results: each citation carries the source and title you provided. Use them in RAG (Retrieval-Augmented Generation) applications where Claude needs to attribute answers to your documents.

## How it works

Search results can be provided in two ways:

1. **From tool calls:** Your custom tools return search results, which lets you build dynamic RAG applications.
2. **As top-level content:** You provide search results directly in user messages for pre-fetched or cached content.

In both cases, Claude cites the search results automatically when citations are enabled. No special prompting is needed: ask your question, and citations appear on the text blocks that draw on your content. However, if your prompt asks for only JSON, the response might contain few or no citations. To extract structured data with a citation for each value, see [Get structured data with citations](https://platform.claude.com/docs/en/build-with-claude/citations#get-structured-data-with-citations).

### Search result schema

Search results use the following structure:

```json
{
  "type": "search_result",
  "source": "https://example.com/article", // Required: Source URL or identifier
  "title": "Article Title", // Required: Title of the result
  "content": [
    // Required: Array of text blocks
    {
      "type": "text",
      "text": "The actual content of the search result..."
    }
  ],
  "citations": {
    // Optional: Citation configuration
    "enabled": true // Enable/disable citations for this result
  }
}
```

### Required fields

| Field | Type | Description |
| ----- | ----- | ----- |
| `type` | string | Must be `"search_result"` |
| `source` | string | The source of the content. Any stable string works: a URL, or an internal identifier such as `kb://article-1234` |
| `title` | string | A descriptive title for the search result |
| `content` | array | An array of text blocks containing the actual content |

### Optional fields

| Field | Type | Description |
| ----- | ----- | ----- |
| `citations` | object | Citation configuration with an `enabled` boolean field. Citations are disabled by default; every example on this page sets `"enabled": true` explicitly. All search results in a request must use the same setting (see [Citation control](https://platform.claude.com/docs/en/build-with-claude/search-results#citation-control)) |
| `cache_control` | object | Cache control settings (for example, `{"type": "ephemeral"}`) |

Each item in the `content` array must be a text block with:

* `type`: Must be `"text"`
* `text`: The actual text content (non-empty string)

Search results hold text only. Images and other media are not supported inside the `content` array.

## Method 1: Search results from tool calls

Returning search results from your custom tools lets you build dynamic RAG applications: tools fetch content at runtime, and Claude cites it in the response. The following example forces the tool call with [`tool_choice`](https://platform.claude.com/docs/en/agents-and-tools/tool-use/define-tools#forcing-tool-use), so the retrieval step runs every time.

### Example: Knowledge base tool

<CodeGroup exclude="shell">
  <CodeGroupItem language="cURL">
    The tool-calling flow needs search logic in your application, which needs more than a single shell command. Use the Anthropic SDK for the full flow. For the raw request shape of a tool conversation with search results, see [Combining both methods](https://platform.claude.com/docs/en/build-with-claude/search-results#combining-both-methods). To provide search results directly in user messages, see [Method 2: Search results as top-level content](https://platform.claude.com/docs/en/build-with-claude/search-results#method-2-search-results-as-top-level-content).
  </CodeGroupItem>

  <CodeGroupItem language="CLI">
    The tool-calling flow needs search logic in your application, which needs more than a single shell command. Use the Anthropic SDK for the full flow. For the raw request shape of a tool conversation with search results, see [Combining both methods](https://platform.claude.com/docs/en/build-with-claude/search-results#combining-both-methods). To provide search results directly in user messages, see [Method 2: Search results as top-level content](https://platform.claude.com/docs/en/build-with-claude/search-results#method-2-search-results-as-top-level-content).
  </CodeGroupItem>

  ```python Python
  from anthropic.types import (
      MessageParam,
      TextBlockParam,
      SearchResultBlockParam,
      ToolResultBlockParam,
  )

  client = Anthropic()

  # Define a knowledge base search tool
  knowledge_base_tool = {
      "name": "search_knowledge_base",
      "description": "Search the company knowledge base for information",
      "input_schema": {
          "type": "object",
          "properties": {"query": {"type": "string", "description": "The search query"}},
          "required": ["query"],
      },
  }


  # Function to handle the tool call
  def search_knowledge_base(query):
      # Your search logic here
      # Returns search results in the correct format
      return [
          SearchResultBlockParam(
              type="search_result",
              source="https://docs.company.com/product-guide",
              title="Product Configuration Guide",
              content=[
                  TextBlockParam(
                      type="text",
                      text="To configure the product, navigate to Settings > Configuration. The default timeout is 30 seconds, but can be adjusted between 10-120 seconds based on your needs.",
                  )
              ],
              citations={"enabled": True},
          ),
          SearchResultBlockParam(
              type="search_result",
              source="https://docs.company.com/troubleshooting",
              title="Troubleshooting Guide",
              content=[
                  TextBlockParam(
                      type="text",
                      text="If you encounter timeout errors, first check the configuration settings. Common causes include network latency and incorrect timeout values.",
                  )
              ],
              citations={"enabled": True},
          ),
      ]


  # Build up the conversation in a list, starting with the user's question
  messages: list[MessageParam] = [
      {"role": "user", "content": "How do I configure the timeout settings?"}
  ]

  # Create a message with the tool
  response = client.messages.create(
      model="claude-opus-5",
      max_tokens=1024,
      tools=[knowledge_base_tool],
      tool_choice={
          "type": "tool",
          "name": "search_knowledge_base",
          "disable_parallel_tool_use": True,
      },
      messages=messages,
  )

  # When Claude calls the tool, provide the search results.
  # The tool_use block is not always first: iterate to find it.
  tool_use = next((block for block in response.content if block.type == "tool_use"), None)
  if tool_use is not None:
      tool_result = search_knowledge_base(tool_use.input["query"])

      # Append Claude's turn, then the tool result, to the running conversation
      messages.append({"role": "assistant", "content": response.content})
      messages.append(
          {
              "role": "user",
              "content": [
                  ToolResultBlockParam(
                      type="tool_result",
                      tool_use_id=tool_use.id,
                      content=tool_result,  # Search results go here
                  )
              ],
          }
      )

      # Send the tool result back
      final_response = client.messages.create(
          model="claude-opus-5",
          max_tokens=1024,
          messages=messages,
      )
      print(final_response)
  ```

  ```typescript TypeScript
  const client = new Anthropic();

  // Define a knowledge base search tool
  const knowledgeBaseTool: Anthropic.Tool = {
    name: "search_knowledge_base",
    description: "Search the company knowledge base for information",
    input_schema: {
      type: "object" as const,
      properties: {
        query: {
          type: "string",
          description: "The search query"
        }
      },
      required: ["query"]
    }
  };

  // Function to handle the tool call
  function searchKnowledgeBase(query: string) {
    // Your search logic here
    // Returns search results in the correct format
    return [
      {
        type: "search_result" as const,
        source: "https://docs.company.com/product-guide",
        title: "Product Configuration Guide",
        content: [
          {
            type: "text" as const,
            text: "To configure the product, navigate to Settings > Configuration. The default timeout is 30 seconds, but can be adjusted between 10-120 seconds based on your needs."
          }
        ],
        citations: { enabled: true }
      },
      {
        type: "search_result" as const,
        source: "https://docs.company.com/troubleshooting",
        title: "Troubleshooting Guide",
        content: [
          {
            type: "text" as const,
            text: "If you encounter timeout errors, first check the configuration settings. Common causes include network latency and incorrect timeout values."
          }
        ],
        citations: { enabled: true }
      }
    ];
  }

  // Build up the conversation in a list, starting with the user's question
  const messages: Anthropic.MessageParam[] = [
    { role: "user", content: "How do I configure the timeout settings?" }
  ];

  // Create a message with the tool
  const response = await client.messages.create({
    model: "claude-opus-5",
    max_tokens: 1024,
    tools: [knowledgeBaseTool],
    tool_choice: {
      type: "tool",
      name: "search_knowledge_base",
      disable_parallel_tool_use: true
    },
    messages
  });

  // Handle tool use and provide results.
  // The tool_use block is not always first: find it in the content array.
  const toolUse = response.content.find((block) => block.type === "tool_use");
  if (toolUse) {
    const input = toolUse.input as { query: string };
    const toolResult = searchKnowledgeBase(input.query);

    // Append Claude's turn, then the tool result, to the running conversation
    messages.push({ role: "assistant", content: response.content });
    messages.push({
      role: "user",
      content: [
        {
          type: "tool_result" as const,
          tool_use_id: toolUse.id,
          content: toolResult // Search results go here
        }
      ]
    });

    // Send the tool result back
    const finalResponse = await client.messages.create({
      model: "claude-opus-5",
      max_tokens: 1024,
      messages
    });
    console.log(finalResponse);
  }
  ```

  ```csharp C#
  AnthropicClient client = new();

  var tools = new List<ToolUnion>
  {
      new ToolUnion(new Tool()
      {
          Name = "search_knowledge_base",
          Description = "Search the company knowledge base for information",
          InputSchema = new InputSchema()
          {
              Properties = new Dictionary<string, JsonElement>
              {
                  ["query"] = JsonSerializer.SerializeToElement(new { type = "string", description = "The search query" }),
              },
              Required = ["query"],
          },
      }),
  };

  // Function to handle the tool call
  static List<Block> SearchKnowledgeBase(string query)
  {
      // Your search logic here
      // Returns search results in the correct format
      return
      [
          new SearchResultBlockParam
          {
              Source = "https://docs.company.com/product-guide",
              Title = "Product Configuration Guide",
              Content = [new() { Text = "To configure the product, navigate to Settings > Configuration. The default timeout is 30 seconds, but can be adjusted between 10-120 seconds based on your needs." }],
              Citations = new() { Enabled = true },
          },
          new SearchResultBlockParam
          {
              Source = "https://docs.company.com/troubleshooting",
              Title = "Troubleshooting Guide",
              Content = [new() { Text = "If you encounter timeout errors, first check the configuration settings. Common causes include network latency and incorrect timeout values." }],
              Citations = new() { Enabled = true },
          },
      ];
  }

  // Build up the conversation in a list, starting with the user's question
  List<MessageParam> messages = [new UserMessageParam { Content = "How do I configure the timeout settings?" }];

  // Create a message with the tool
  var response = await client.Messages.Create(new()
  {
      Model = Model.ClaudeOpus5,
      MaxTokens = 1024,
      Tools = tools,
      ToolChoice = new ToolChoiceTool
      {
          Name = "search_knowledge_base",
          DisableParallelToolUse = true,
      },
      Messages = messages,
  });

  // When Claude calls the tool, provide the search results.
  // The tool_use block is not always first: find the first one.
  foreach (var block in response.Content)
  {
      if (block.TryPickToolUse(out var toolUse))
      {
          var query = toolUse.Input["query"].GetString() ?? "";
          var toolResults = SearchKnowledgeBase(query);

          // Append Claude's turn, then the tool result, to the running conversation
          messages.Add(new AssistantMessageParam { Content = response.Content.Select(contentBlock => new ContentBlockParam(contentBlock.Json)).ToList() });
          messages.Add(new UserMessageParam
          {
              Content = new MessageContentParam(
                  [new ContentBlockParam(new ToolResultBlockParam() { ToolUseID = toolUse.ID, Content = new ToolResultBlockParamContent(toolResults) })]
              ),
          });

          // Send the tool result back
          var finalResponse = await client.Messages.Create(new()
          {
              Model = Model.ClaudeOpus5,
              MaxTokens = 1024,
              Messages = messages,
          });
          Console.WriteLine(finalResponse);
          break;
      }
  }
  ```

  ```go Go
  	client := anthropic.NewClient()

  	knowledgeBaseTool := anthropic.ToolUnionParam{
  		OfTool: &anthropic.ToolParam{
  			Name:        "search_knowledge_base",
  			Description: anthropic.String("Search the company knowledge base for information"),
  			InputSchema: anthropic.ToolInputSchemaParam{
  				Properties: map[string]any{
  					"query": map[string]any{
  						"type":        "string",
  						"description": "The search query",
  					},
  				},
  				Required: []string{"query"},
  			},
  		},
  	}

  	// Build up the conversation in a slice, starting with the user's question
  	messages := []anthropic.MessageParam{
  		anthropic.NewUserMessage(anthropic.NewTextBlock("How do I configure the timeout settings?")),
  	}

  	response, err := client.Messages.New(context.TODO(), anthropic.MessageNewParams{
  		Model:     anthropic.ModelClaudeOpus5,
  		MaxTokens: 1024,
  		Tools:     []anthropic.ToolUnionParam{knowledgeBaseTool},
  		ToolChoice: anthropic.ToolChoiceUnionParam{
  			OfTool: &anthropic.ToolChoiceToolParam{
  				Name:                   "search_knowledge_base",
  				DisableParallelToolUse: anthropic.Bool(true),
  			},
  		},
  		Messages: messages,
  	})
  	if err != nil {
  		log.Fatal(err)
  	}

  	// The tool_use block is not always first: find it in the content list
  	var toolUse *anthropic.ToolUseBlock
  	for _, block := range response.Content {
  		if variant, ok := block.AsAny().(anthropic.ToolUseBlock); ok {
  			toolUse = &variant
  			break
  		}
  	}

  	if toolUse != nil {
  		var input struct {
  			Query string `json:"query"`
  		}
  		if err := json.Unmarshal(toolUse.Input, &input); err != nil {
  			log.Fatal(err)
  		}
  		toolResults := searchKnowledgeBase(input.Query)

  		// Append Claude's turn, then the tool result, to the running conversation
  		messages = append(messages, response.ToParam())
  		messages = append(messages, anthropic.NewUserMessage(anthropic.ContentBlockParamUnion{
  			OfToolResult: &anthropic.ToolResultBlockParam{
  				ToolUseID: toolUse.ID,
  				Content:   toolResults,
  			},
  		}))

  		// Send the tool result back
  		finalResponse, err := client.Messages.New(context.TODO(), anthropic.MessageNewParams{
  			Model:     anthropic.ModelClaudeOpus5,
  			MaxTokens: 1024,
  			Messages:  messages,
  		})
  		if err != nil {
  			log.Fatal(err)
  		}
  		fmt.Println(finalResponse)
  	}
  // ...
  func searchKnowledgeBase(query string) []anthropic.ToolResultBlockParamContentUnion {
  	return []anthropic.ToolResultBlockParamContentUnion{
  		{OfSearchResult: &anthropic.SearchResultBlockParam{
  			Content: []anthropic.TextBlockParam{
  				{Text: "To configure the product, navigate to Settings > Configuration. The default timeout is 30 seconds, but can be adjusted between 10-120 seconds based on your needs."},
  			},
  			Source:    "https://docs.company.com/product-guide",
  			Title:     "Product Configuration Guide",
  			Citations: anthropic.CitationsConfigParam{Enabled: anthropic.Bool(true)},
  		}},
  		{OfSearchResult: &anthropic.SearchResultBlockParam{
  			Content: []anthropic.TextBlockParam{
  				{Text: "If you encounter timeout errors, first check the configuration settings. Common causes include network latency and incorrect timeout values."},
  			},
  			Source:    "https://docs.company.com/troubleshooting",
  			Title:     "Troubleshooting Guide",
  			Citations: anthropic.CitationsConfigParam{Enabled: anthropic.Bool(true)},
  		}},
  	}
  }
  ```

  ```java Java
  import com.anthropic.models.messages.ContentBlockParam;
  import com.anthropic.models.messages.CitationsConfigParam;
  // ...
  import com.anthropic.models.messages.MessageParam;
  import com.anthropic.models.messages.Model;
  import com.anthropic.models.messages.SearchResultBlockParam;
  import com.anthropic.models.messages.TextBlockParam;
  import com.anthropic.models.messages.Tool;
  import com.anthropic.models.messages.ToolChoice;
  import com.anthropic.models.messages.ToolChoiceTool;
  import com.anthropic.models.messages.ToolResultBlockParam;
  import com.anthropic.core.JsonValue;
  // ...

  void main() {
      AnthropicClient client = AnthropicOkHttpClient.fromEnv();

      Tool knowledgeBaseTool = Tool.builder()
          .name("search_knowledge_base")
          .description("Search the company knowledge base for information")
          .inputSchema(Tool.InputSchema.builder()
              .properties(JsonValue.from(Map.of(
                  "query", Map.of(
                      "type", "string",
                      "description", "The search query"
                  )
              )))
              .putAdditionalProperty("required", JsonValue.from(List.of("query")))
              .build())
          .build();

      // Build up the conversation in a list, starting with the user's question
      List<MessageParam> messages = new ArrayList<>();
      messages.add(MessageParam.ofUser("How do I configure the timeout settings?"));

      MessageCreateParams params = MessageCreateParams.builder()
          .model(Model.CLAUDE_OPUS_5)
          .maxTokens(1024L)
          .addTool(knowledgeBaseTool)
          .toolChoice(ToolChoice.ofTool(ToolChoiceTool.builder()
              .name("search_knowledge_base")
              .disableParallelToolUse(true)
              .build()))
          .messages(messages)
          .build();

      Message response = client.messages().create(params);

      // The tool_use block is not always first: find it in the content list
      response.content().stream()
          .flatMap(contentBlock -> contentBlock.toolUse().stream())
          .findFirst()
          .ifPresent(toolUse -> {
              Map<String, JsonValue> input =
                  (Map<String, JsonValue>) toolUse._input().asObject().get();
              List<ToolResultBlockParam.Content.Block> toolResult = searchKnowledgeBase(
                  input.get("query").asStringOrThrow()
              );

              // Append Claude's turn, then the tool result, to the running conversation.
              // Rebuilding only the tool_use block would drop any other content blocks Claude
              // returned, for example leading text when the tool call is not forced.
              messages.add(response.toParam());
              messages.add(MessageParam.ofUserOfContentBlockParams(List.of(
                  ContentBlockParam.ofToolResult(
                      ToolResultBlockParam.builder()
                          .toolUseId(toolUse.id())
                          .contentOfBlocks(toolResult)
                          .build()
                  )
              )));

              // Send the tool result back
              MessageCreateParams finalParams = MessageCreateParams.builder()
                  .model(Model.CLAUDE_OPUS_5)
                  .maxTokens(1024L)
                  .messages(messages)
                  .build();

              Message finalResponse = client.messages().create(finalParams);
              System.out.println(finalResponse);
          });
  }

  static List<ToolResultBlockParam.Content.Block> searchKnowledgeBase(String query) {
      return List.of(
          ToolResultBlockParam.Content.Block.ofSearchResult(
              SearchResultBlockParam.builder()
                  .source("https://docs.company.com/product-guide")
                  .title("Product Configuration Guide")
                  .content(List.of(
                      TextBlockParam.builder()
                          .text("To configure the product, navigate to Settings > Configuration. The default timeout is 30 seconds, but can be adjusted between 10-120 seconds based on your needs.")
                          .build()
                  ))
                  .citations(CitationsConfigParam.builder()
                      .enabled(true)
                      .build())
                  .build()
          ),
          ToolResultBlockParam.Content.Block.ofSearchResult(
              SearchResultBlockParam.builder()
                  .source("https://docs.company.com/troubleshooting")
                  .title("Troubleshooting Guide")
                  .content(List.of(
                      TextBlockParam.builder()
                          .text("If you encounter timeout errors, first check the configuration settings. Common causes include network latency and incorrect timeout values.")
                          .build()
                  ))
                  .citations(CitationsConfigParam.builder()
                      .enabled(true)
                      .build())
                  .build()
          )
      );
  }
  ```

  ```php PHP
  $client = new Client();

  $knowledgeBaseTool = [
      'name' => 'search_knowledge_base',
      'description' => 'Search the company knowledge base for information',
      'input_schema' => [
          'type' => 'object',
          'properties' => [
              'query' => [
                  'type' => 'string',
                  'description' => 'The search query'
              ]
          ],
          'required' => ['query']
      ]
  ];

  function searchKnowledgeBase($query)
  {
      return [
          [
              'type' => 'search_result',
              'source' => 'https://docs.company.com/product-guide',
              'title' => 'Product Configuration Guide',
              'content' => [
                  [
                      'type' => 'text',
                      'text' => 'To configure the product, navigate to Settings > Configuration. The default timeout is 30 seconds, but can be adjusted between 10-120 seconds based on your needs.'
                  ]
              ],
              'citations' => ['enabled' => true]
          ],
          [
              'type' => 'search_result',
              'source' => 'https://docs.company.com/troubleshooting',
              'title' => 'Troubleshooting Guide',
              'content' => [
                  [
                      'type' => 'text',
                      'text' => 'If you encounter timeout errors, first check the configuration settings. Common causes include network latency and incorrect timeout values.'
                  ]
              ],
              'citations' => ['enabled' => true]
          ]
      ];
  }

  // Build up the conversation in a list, starting with the user's question
  $messages = [
      ['role' => 'user', 'content' => 'How do I configure the timeout settings?']
  ];

  $response = $client->messages->create(
      maxTokens: 1024,
      messages: $messages,
      model: 'claude-opus-5',
      toolChoice: [
          'type' => 'tool',
          'name' => 'search_knowledge_base',
          'disableParallelToolUse' => true,
      ],
      tools: [$knowledgeBaseTool],
  );

  $toolUseBlock = null;
  foreach ($response->content as $block) {
      if ($block->type === 'tool_use') {
          $toolUseBlock = $block;
          break;
      }
  }

  if ($toolUseBlock !== null) {
      $toolResult = searchKnowledgeBase($toolUseBlock->input['query']);

      // Append Claude's turn, then the tool result, to the running conversation
      $messages[] = ['role' => 'assistant', 'content' => $response->content];
      $messages[] = [
          'role' => 'user',
          'content' => [
              [
                  'type' => 'tool_result',
                  'tool_use_id' => $toolUseBlock->id,
                  'content' => $toolResult
              ]
          ]
      ];

      // Send the tool result back
      $finalResponse = $client->messages->create(
          maxTokens: 1024,
          messages: $messages,
          model: 'claude-opus-5',
      );
      echo $finalResponse;
  } else {
      echo $response;
  }
  ```

  ```ruby Ruby
  client = Anthropic::Client.new

  knowledge_base_tool = {
    name: "search_knowledge_base",
    description: "Search the company knowledge base for information",
    input_schema: {
      type: "object",
      properties: {
        query: { type: "string", description: "The search query" }
      },
      required: ["query"]
    }
  }

  def search_knowledge_base(query)
    [
      {
        type: "search_result",
        source: "https://docs.company.com/product-guide",
        title: "Product Configuration Guide",
        content: [
          {
            type: "text",
            text: "To configure the product, navigate to Settings > Configuration. The default timeout is 30 seconds, but can be adjusted between 10-120 seconds based on your needs."
          }
        ],
        citations: { enabled: true }
      },
      {
        type: "search_result",
        source: "https://docs.company.com/troubleshooting",
        title: "Troubleshooting Guide",
        content: [
          {
            type: "text",
            text: "If you encounter timeout errors, first check the configuration settings. Common causes include network latency and incorrect timeout values."
          }
        ],
        citations: { enabled: true }
      }
    ]
  end

  # Build up the conversation in a list, starting with the user's question
  messages = [
    { role: "user", content: "How do I configure the timeout settings?" }
  ]

  response = client.messages.create(
    model: "claude-opus-5",
    max_tokens: 1024,
    tools: [knowledge_base_tool],
    tool_choice: { type: "tool", name: "search_knowledge_base", disable_parallel_tool_use: true },
    messages: messages
  )

  # The tool_use block is not always first: find it in the content array
  tool_use = response.content.find { |block| block.type == :tool_use }

  if tool_use
    tool_result = search_knowledge_base(tool_use.input[:query])

    # Append Claude's turn, then the tool result, to the running conversation
    messages << { role: "assistant", content: response.content }
    messages << {
      role: "user",
      content: [
        {
          type: "tool_result",
          tool_use_id: tool_use.id,
          content: tool_result
        }
      ]
    }

    # Send the tool result back
    final_response = client.messages.create(
      model: "claude-opus-5",
      max_tokens: 1024,
      messages: messages
    )
    puts final_response
  end
  ```

  ```rust Rust
  // Define a knowledge base search tool
  // cargo add anthropic schemars serde --features anthropic/schemars,serde/derive
  #[derive(Deserialize, JsonSchema)]
  struct SearchKnowledgeBase {
      /// The search query
      query: String,
  }

  // Function to handle the tool call
  fn search_knowledge_base(query: &str) -> Vec<SearchResultBlockParam> {
      // Your search logic here
      // Returns search results in the correct format
      let text = "To configure the product, navigate to Settings > Configuration. The default \
          timeout is 30 seconds, but can be adjusted between 10-120 seconds based on your \
          needs.";
      let product_guide = SearchResultBlockParam::builder()
          .source("https://docs.company.com/product-guide")
          .title("Product Configuration Guide")
          .content([text])
          .citations(CitationsConfigParam::new().enabled(true))
          .build();

      let text = "If you encounter timeout errors, first check the configuration settings. \
          Common causes include network latency and incorrect timeout values.";
      let troubleshooting = SearchResultBlockParam::builder()
          .source("https://docs.company.com/troubleshooting")
          .title("Troubleshooting Guide")
          .content([text])
          .citations(CitationsConfigParam::new().enabled(true))
          .build();

      vec![product_guide, troubleshooting]
  }

  #[tokio::main]
  async fn main() -> anthropic::Result<()> {
      let client = Client::from_env()?;

      let knowledge_base_tool = Tool::for_type::<SearchKnowledgeBase>("search_knowledge_base")
          .description("Search the company knowledge base for information");

      // Create a message with the tool
      let question = MessageParam::user("How do I configure the timeout settings?");
      let params = MessageCreateParams::builder()
          .model(Model::ClaudeOpus5)
          .max_tokens(1024)
          .messages([question.clone()])
          .add_tool(knowledge_base_tool)
          .tool_choice(ToolChoiceTool::new("search_knowledge_base").disable_parallel_tool_use(true))
          .build();
      let response = client.messages().create(params).await?;

      // When Claude calls the tool, provide the search results.
      let tool_use = response.tool_uses().next();
      if let Some(call) = tool_use {
          let SearchKnowledgeBase { query } = call.parse_input()?;
          let tool_result = call.result(search_knowledge_base(&query));

          // Send Claude's turn back, then the tool result
          let messages = [question, response.into(), MessageParam::user([tool_result])];
          let params = MessageCreateParams::builder()
              .model(Model::ClaudeOpus5)
              .max_tokens(1024)
              .messages(messages)
              .build();
          let final_response = client.messages().create(params).await?;
          println!("{final_response:#?}");
      }
      Ok(())
  }
  ```
</CodeGroup>

## Method 2: Search results as top-level content

You can also provide search results directly in user messages. This is useful for:

* Pre-fetched content from your search infrastructure
* Cached search results from previous queries
* Content from external search services
* Testing and development

### Example: Direct search results

<CodeGroup>
  ```bash cURL
  curl https://api.anthropic.com/v1/messages \
    -H "x-api-key: $ANTHROPIC_API_KEY" \
    -H "anthropic-version: 2026-10-21" \
    -H "content-type: application/json" \
    -d '{
      "model": "claude-opus-5-6",
      "max_tokens": 1024,
      "messages": [
        {
          "role": "user",
          "content": [
            {
              "type": "search_result",
              "source": "https://docs.company.com/api-reference",
              "title": "API Reference - Authentication",
              "content": [
                {
                  "type": "text",
                  "text": "All API requests must include an API key in the Authorization header. Keys can be generated from the dashboard. Rate limits: 1000 requests per hour for standard tier, 10000 for premium."
                }
              ],
              "citations": {
                "enabled": true
              }
            },
            {
              "type": "search_result",
              "source": "https://docs.company.com/quickstart",
              "title": "Getting Started Guide",
              "content": [
                {
                  "type": "text",
                  "text": "To get started: 1) Sign up for an account, 2) Generate an API key from the dashboard, 3) Install our SDK, 4) Initialize the client with your API key."
                }
              ],
              "citations": {
                "enabled": true
              }
            },
            {
              "type": "text",
              "text": "Based on these search results, how do I authenticate API requests and what are the rate limits?"
            }
          ]
        }
      ]
    }'
  ```

  ```bash CLI
  ant messages create <<'YAML'
  model: claude-opus-5-6
  max_tokens: 1024
  messages:
    - role: user
      content:
        - type: search_result
          source: https://docs.company.com/api-reference
          title: API Reference - Authentication
          content:
            - type: text
              text: >-
                All API requests must include an API key in the Authorization
                header. Keys can be generated from the dashboard. Rate limits:
                1000 requests per hour for standard tier, 10000 for premium.
          citations:
            enabled: true
        - type: search_result
          source: https://docs.company.com/quickstart
          title: Getting Started Guide
          content:
            - type: text
              text: >-
                To get started: 1) Sign up for an account, 2) Generate an API
                key from the dashboard, 3) Install our SDK, 4) Initialize the
                client with your API key.
          citations:
            enabled: true
        - type: text
          text: >-
            Based on these search results, how do I authenticate API requests
            and what are the rate limits?
  YAML
  ```

  ```python Python
  from anthropic.types import TextBlockParam, SearchResultBlockParam

  client = Anthropic()

  # Provide search results directly in the user message
  response = client.messages.create(
      model="claude-opus-5-6",
      max_tokens=1024,
      messages=[
          {
              "role": "user",
              "content": [
                  SearchResultBlockParam(
                      type="search_result",
                      source="https://docs.company.com/api-reference",
                      title="API Reference - Authentication",
                      content=[
                          TextBlockParam(
                              type="text",
                              text="All API requests must include an API key in the Authorization header. Keys can be generated from the dashboard. Rate limits: 1000 requests per hour for standard tier, 10000 for premium.",
                          )
                      ],
                      citations={"enabled": True},
                  ),
                  SearchResultBlockParam(
                      type="search_result",
                      source="https://docs.company.com/quickstart",
                      title="Getting Started Guide",
                      content=[
                          TextBlockParam(
                              type="text",
                              text="To get started: 1) Sign up for an account, 2) Generate an API key from the dashboard, 3) Install our SDK, 4) Initialize the client with your API key.",
                          )
                      ],
                      citations={"enabled": True},
                  ),
                  TextBlockParam(
                      type="text",
                      text="Based on these search results, how do I authenticate API requests and what are the rate limits?",
                  ),
              ],
          }
      ],
  )

  print(response)
  ```

  ```typescript TypeScript
  const client = new Anthropic();

  // Provide search results directly in the user message
  const response = await client.messages.create({
    model: "claude-opus-5-6",
    max_tokens: 1024,
    messages: [
      {
        role: "user",
        content: [
          {
            type: "search_result" as const,
            source: "https://docs.company.com/api-reference",
            title: "API Reference - Authentication",
            content: [
              {
                type: "text" as const,
                text: "All API requests must include an API key in the Authorization header. Keys can be generated from the dashboard. Rate limits: 1000 requests per hour for standard tier, 10000 for premium."
              }
            ],
            citations: { enabled: true }
          },
          {
            type: "search_result" as const,
            source: "https://docs.company.com/quickstart",
            title: "Getting Started Guide",
            content: [
              {
                type: "text" as const,
                text: "To get started: 1) Sign up for an account, 2) Generate an API key from the dashboard, 3) Install our SDK, 4) Initialize the client with your API key."
              }
            ],
            citations: { enabled: true }
          },
          {
            type: "text" as const,
            text: "Based on these search results, how do I authenticate API requests and what are the rate limits?"
          }
        ]
      }
    ]
  });

  console.log(response);
  ```

  ```csharp C#
  AnthropicClient client = new();

  // Provide search results directly in the user message
  var response = await client.Messages.Create(new()
  {
      Model = Model.ClaudeOpus5_6,
      MaxTokens = 1024,
      Messages =
      [
          new UserMessageParam
          {
              Content = new MessageContentParam(
              [
                  new ContentBlockParam(new SearchResultBlockParam
                  {
                      Source = "https://docs.company.com/api-reference",
                      Title = "API Reference - Authentication",
                      Content = [new() { Text = "All API requests must include an API key in the Authorization header. Keys can be generated from the dashboard. Rate limits: 1000 requests per hour for standard tier, 10000 for premium." }],
                      Citations = new() { Enabled = true },
                  }),
                  new ContentBlockParam(new SearchResultBlockParam
                  {
                      Source = "https://docs.company.com/quickstart",
                      Title = "Getting Started Guide",
                      Content = [new() { Text = "To get started: 1) Sign up for an account, 2) Generate an API key from the dashboard, 3) Install our SDK, 4) Initialize the client with your API key." }],
                      Citations = new() { Enabled = true },
                  }),
                  new ContentBlockParam(new TextBlockParam { Text = "Based on these search results, how do I authenticate API requests and what are the rate limits?" }),
              ]),
          },
      ],
  });

  Console.WriteLine(response);
  ```

  ```go Go
  client := anthropic.NewClient()

  response, err := client.Messages.New(context.TODO(), anthropic.MessageNewParams{
  	Model:     anthropic.ModelClaudeOpus5_6,
  	MaxTokens: 1024,
  	Messages: []anthropic.MessageParam{
  		anthropic.NewUserMessage(
  			anthropic.ContentBlockParamUnion{OfSearchResult: &anthropic.SearchResultBlockParam{
  				Content: []anthropic.TextBlockParam{
  					{Text: "All API requests must include an API key in the Authorization header. Keys can be generated from the dashboard. Rate limits: 1000 requests per hour for standard tier, 10000 for premium."},
  				},
  				Source:    "https://docs.company.com/api-reference",
  				Title:     "API Reference - Authentication",
  				Citations: anthropic.CitationsConfigParam{Enabled: anthropic.Bool(true)},
  			}},
  			anthropic.ContentBlockParamUnion{OfSearchResult: &anthropic.SearchResultBlockParam{
  				Content: []anthropic.TextBlockParam{
  					{Text: "To get started: 1) Sign up for an account, 2) Generate an API key from the dashboard, 3) Install our SDK, 4) Initialize the client with your API key."},
  				},
  				Source:    "https://docs.company.com/quickstart",
  				Title:     "Getting Started Guide",
  				Citations: anthropic.CitationsConfigParam{Enabled: anthropic.Bool(true)},
  			}},
  			anthropic.NewTextBlock("Based on these search results, how do I authenticate API requests and what are the rate limits?"),
  		),
  	},
  })
  if err != nil {
  	log.Fatal(err)
  }
  fmt.Println(response)
  ```

  ```java Java
  import com.anthropic.models.messages.ContentBlockParam;
  import com.anthropic.models.messages.CitationsConfigParam;
  // ...
  import com.anthropic.models.messages.SearchResultBlockParam;
  import com.anthropic.models.messages.TextBlockParam;
  // ...

  void main() {
      AnthropicClient client = AnthropicOkHttpClient.fromEnv();

      MessageCreateParams params = MessageCreateParams.builder()
          .model(Model.CLAUDE_OPUS_5_6)
          .maxTokens(1024L)
          .addUserMessageOfContentBlockParams(List.of(
              ContentBlockParam.ofSearchResult(
                  SearchResultBlockParam.builder()
                      .source("https://docs.company.com/api-reference")
                      .title("API Reference - Authentication")
                      .content(List.of(
                          TextBlockParam.builder()
                              .text("All API requests must include an API key in the Authorization header. Keys can be generated from the dashboard. Rate limits: 1000 requests per hour for standard tier, 10000 for premium.")
                              .build()
                      ))
                      .citations(CitationsConfigParam.builder()
                          .enabled(true)
                          .build())
                      .build()
              ),
              ContentBlockParam.ofSearchResult(
                  SearchResultBlockParam.builder()
                      .source("https://docs.company.com/quickstart")
                      .title("Getting Started Guide")
                      .content(List.of(
                          TextBlockParam.builder()
                              .text("To get started: 1) Sign up for an account, 2) Generate an API key from the dashboard, 3) Install our SDK, 4) Initialize the client with your API key.")
                              .build()
                      ))
                      .citations(CitationsConfigParam.builder()
                          .enabled(true)
                          .build())
                      .build()
              ),
              ContentBlockParam.ofText(
                  TextBlockParam.builder()
                      .text("Based on these search results, how do I authenticate API requests and what are the rate limits?")
                      .build()
              )
          ))
          .build();

      Message response = client.messages().create(params);
      System.out.println(response);
  }
  ```

  ```php PHP
  $client = new Client();

  $message = $client->messages->create(
      maxTokens: 1024,
      messages: [
          [
              'role' => 'user',
              'content' => [
                  [
                      'type' => 'search_result',
                      'source' => 'https://docs.company.com/api-reference',
                      'title' => 'API Reference - Authentication',
                      'content' => [
                          [
                              'type' => 'text',
                              'text' => 'All API requests must include an API key in the Authorization header. Keys can be generated from the dashboard. Rate limits: 1000 requests per hour for standard tier, 10000 for premium.'
                          ]
                      ],
                      'citations' => ['enabled' => true]
                  ],
                  [
                      'type' => 'search_result',
                      'source' => 'https://docs.company.com/quickstart',
                      'title' => 'Getting Started Guide',
                      'content' => [
                          [
                              'type' => 'text',
                              'text' => 'To get started: 1) Sign up for an account, 2) Generate an API key from the dashboard, 3) Install our SDK, 4) Initialize the client with your API key.'
                          ]
                      ],
                      'citations' => ['enabled' => true]
                  ],
                  [
                      'type' => 'text',
                      'text' => 'Based on these search results, how do I authenticate API requests and what are the rate limits?'
                  ]
              ]
          ]
      ],
      model: Model::CLAUDE_OPUS_5_6,
  );

  echo json_encode($message, JSON_PRETTY_PRINT);
  ```

  ```ruby Ruby
  client = Anthropic::Client.new

  message = client.messages.create(
    model: Anthropic::Model::CLAUDE_OPUS_5_6,
    max_tokens: 1024,
    messages: [
      {
        role: "user",
        content: [
          {
            type: "search_result",
            source: "https://docs.company.com/api-reference",
            title: "API Reference - Authentication",
            content: [
              {
                type: "text",
                text: "All API requests must include an API key in the Authorization header. Keys can be generated from the dashboard. Rate limits: 1000 requests per hour for standard tier, 10000 for premium."
              }
            ],
            citations: { enabled: true }
          },
          {
            type: "search_result",
            source: "https://docs.company.com/quickstart",
            title: "Getting Started Guide",
            content: [
              {
                type: "text",
                text: "To get started: 1) Sign up for an account, 2) Generate an API key from the dashboard, 3) Install our SDK, 4) Initialize the client with your API key."
              }
            ],
            citations: { enabled: true }
          },
          {
            type: "text",
            text: "Based on these search results, how do I authenticate API requests and what are the rate limits?"
          }
        ]
      }
    ]
  )

  puts message
  ```

  ```rust Rust
  let client = Client::from_env()?;

  let text = "All API requests must include an API key in the Authorization header. Keys can \
      be generated from the dashboard. Rate limits: 1000 requests per hour for standard tier, \
      10000 for premium.";
  let api_reference = SearchResultBlockParam::builder()
      .source("https://docs.company.com/api-reference")
      .title("API Reference - Authentication")
      .content([text])
      .citations(CitationsConfigParam::new().enabled(true))
      .build();

  let text = "To get started: 1) Sign up for an account, 2) Generate an API key from the \
      dashboard, 3) Install our SDK, 4) Initialize the client with your API key.";
  let quickstart = SearchResultBlockParam::builder()
      .source("https://docs.company.com/quickstart")
      .title("Getting Started Guide")
      .content([text])
      .citations(CitationsConfigParam::new().enabled(true))
      .build();

  // Provide search results directly in the user message
  let prompt = "Based on these search results, how do I authenticate API requests and what are \
      the rate limits?";
  let question = MessageParam::user([
      api_reference.into(),
      quickstart.into(),
      ContentBlockParam::text(prompt),
  ]);
  let params = MessageCreateParams::builder()
      .model(Model::ClaudeOpus5_6)
      .max_tokens(1024)
      .messages([question])
      .build();
  let response = client.messages().create(params).await?;
  println!("{response:#?}");
  ```
</CodeGroup>

## Claude’s response with citations

Regardless of how search results are provided, Claude automatically includes citations when using information from them:

```json
{
  "role": "assistant",
  "content": [
    {
      "type": "text",
      "text": "All API requests must include an API key in the Authorization header. Keys can be generated from the dashboard.",
      "citations": [
        {
          "type": "search_result_location",
          "cited_text": "All API requests must include an API key in the Authorization header. Keys can be generated from the dashboard. Rate limits: 1000 requests per hour for standard tier, 10000 for premium.",
          "source": "https://docs.company.com/api-reference",
          "title": "API Reference - Authentication",
          "search_result_index": 0,
          "start_block_index": 0,
          "end_block_index": 1
        }
      ]
    },
    {
      "type": "text",
      "text": "\n\nTo set this up from scratch, you'll need to "
    },
    {
      "type": "text",
      "text": "sign up for an account, generate an API key from the dashboard, install the SDK, and initialize the client with your API key.",
      "citations": [
        {
          "type": "search_result_location",
          "cited_text": "To get started: 1) Sign up for an account, 2) Generate an API key from the dashboard, 3) Install our SDK, 4) Initialize the client with your API key.",
          "source": "https://docs.company.com/quickstart",
          "title": "Getting Started Guide",
          "search_result_index": 1,
          "start_block_index": 0,
          "end_block_index": 1
        }
      ]
    }
  ]
}
```

### Citation fields

Each citation includes:

| Field | Type | Description |
| ----- | ----- | ----- |
| `type` | string | Always `"search_result_location"` for search result citations |
| `source` | string | The source from the original search result |
| `title` | string or null | The title from the original search result |
| `cited_text` | string | The full text of the cited block(s), concatenated. Equals the contents of `content[start_block_index:end_block_index]` joined together. Not counted toward output tokens. |
| `search_result_index` | integer | 0-based index of the cited search result among all `search_result` blocks in the request, in the order they appear (across all messages and tool results). |
| `start_block_index` | integer | 0-based index of the first cited block in the search result’s `content` array. |
| `end_block_index` | integer | Exclusive end index of the cited block range in the search result’s `content` array. Always greater than `start_block_index`. |

The block indices identify a slice of the search result’s `content` array, and `cited_text` is the full text of that slice. The text block is the minimal citable unit: Claude cites whole blocks, not substrings within a block. To get finer-grained citations, split your search result content into smaller blocks (see [Multiple content blocks](https://platform.claude.com/docs/en/build-with-claude/search-results#multiple-content-blocks)).

## Multiple content blocks

Search results can contain multiple text blocks in the `content` array:

```json
{
  "type": "search_result",
  "source": "https://docs.company.com/api-guide",
  "title": "API Documentation",
  "content": [
    {
      "type": "text",
      "text": "Authentication: All API requests require an API key."
    },
    {
      "type": "text",
      "text": "Rate Limits: The API allows 1000 requests per hour per key."
    },
    {
      "type": "text",
      "text": "Error Handling: The API returns standard HTTP status codes."
    }
  ],
  "citations": { "enabled": true }
}
```

A citation referencing the rate limits block looks like:

```json
{
  "type": "search_result_location",
  "cited_text": "Rate Limits: The API allows 1000 requests per hour per key.",
  "source": "https://docs.company.com/api-guide",
  "title": "API Documentation",
  "search_result_index": 0,
  "start_block_index": 1,
  "end_block_index": 2
}
```

When this search result is cited, `start_block_index` and `end_block_index` identify which of these blocks the citation covers, and `cited_text` contains exactly those blocks’ text. Splitting content into smaller, focused blocks gives Claude finer citation boundaries; combining content into one block means every citation returns the full text. This is the same model used by [custom content documents](https://platform.claude.com/docs/en/build-with-claude/citations#custom-content-documents) in the Citations feature.

## Advanced usage

### Combining both methods

You can mix both methods in the same conversation. Claude cites from either source, and `search_result_index` counts all `search_result` blocks in request order, regardless of source.

The following example replays a complete conversation. The first user message carries a pre-fetched search result, the assistant turn calls a knowledge base tool, and the tool result returns a second search result. Claude’s answer cites both sources:

<CodeGroup>
  ```bash cURL
  curl https://api.anthropic.com/v1/messages \
    -H "x-api-key: $ANTHROPIC_API_KEY" \
    -H "anthropic-version: 2026-10-21" \
    -H "content-type: application/json" \
    -d '{
      "model": "claude-opus-5-6",
      "max_tokens": 1024,
      "tools": [
        {
          "name": "search_knowledge_base",
          "description": "Search the company knowledge base for information",
          "input_schema": {
            "type": "object",
            "properties": {
              "query": {"type": "string", "description": "The search query"}
            },
            "required": ["query"]
          }
        }
      ],
      "messages": [
        {
          "role": "user",
          "content": [
            {
              "type": "search_result",
              "source": "https://docs.company.com/overview",
              "title": "Product Overview",
              "content": [
                {
                  "type": "text",
                  "text": "Acme Dashboard is a monitoring tool for distributed systems. It supports real-time alerting and custom metric dashboards."
                }
              ],
              "citations": {"enabled": true}
            },
            {
              "type": "text",
              "text": "What does Acme Dashboard do, and what plans is it available on?"
            }
          ]
        },
        {
          "role": "assistant",
          "content": [
            {
              "type": "text",
              "text": "Let me check the pricing information."
            },
            {
              "type": "tool_use",
              "id": "toolu_01A09q90qw90lq917835lq9",
              "name": "search_knowledge_base",
              "input": {"query": "Acme Dashboard pricing plans"}
            }
          ]
        },
        {
          "role": "user",
          "content": [
            {
              "type": "tool_result",
              "tool_use_id": "toolu_01A09q90qw90lq917835lq9",
              "content": [
                {
                  "type": "search_result",
                  "source": "https://docs.company.com/pricing",
                  "title": "Pricing Plans",
                  "content": [
                    {
                      "type": "text",
                      "text": "Acme Dashboard is available on the Starter plan at $10 per user per month and the Enterprise plan with custom pricing."
                    }
                  ],
                  "citations": {"enabled": true}
                }
              ]
            }
          ]
        }
      ]
    }'
  ```

  ```bash CLI
  ant messages create <<'YAML'
  model: claude-opus-5-6
  max_tokens: 1024
  tools:
    - name: search_knowledge_base
      description: Search the company knowledge base for information
      input_schema:
        type: object
        properties:
          query:
            type: string
            description: The search query
        required: [query]
  messages:
    - role: user
      content:
        - type: search_result
          source: https://docs.company.com/overview
          title: Product Overview
          content:
            - type: text
              text: >-
                Acme Dashboard is a monitoring tool for distributed systems.
                It supports real-time alerting and custom metric dashboards.
          citations:
            enabled: true
        - type: text
          text: What does Acme Dashboard do, and what plans is it available on?
    - role: assistant
      content:
        - type: text
          text: Let me check the pricing information.
        - type: tool_use
          id: toolu_01A09q90qw90lq917835lq9
          name: search_knowledge_base
          input:
            query: Acme Dashboard pricing plans
    - role: user
      content:
        - type: tool_result
          tool_use_id: toolu_01A09q90qw90lq917835lq9
          content:
            - type: search_result
              source: https://docs.company.com/pricing
              title: Pricing Plans
              content:
                - type: text
                  text: >-
                    Acme Dashboard is available on the Starter plan at $10 per
                    user per month and the Enterprise plan with custom pricing.
              citations:
                enabled: true
  YAML
  ```

  ```python Python
  from anthropic.types import (
      SearchResultBlockParam,
      TextBlockParam,
      ToolResultBlockParam,
      ToolUseBlockParam,
  )

  client = Anthropic()

  knowledge_base_tool = {
      "name": "search_knowledge_base",
      "description": "Search the company knowledge base for information",
      "input_schema": {
          "type": "object",
          "properties": {"query": {"type": "string", "description": "The search query"}},
          "required": ["query"],
      },
  }

  # Replay a conversation that provides search results both ways: the first
  # user message carries a pre-fetched result, and the tool result returns another
  response = client.messages.create(
      model="claude-opus-5-6",
      max_tokens=1024,
      tools=[knowledge_base_tool],
      messages=[
          {
              "role": "user",
              "content": [
                  SearchResultBlockParam(
                      type="search_result",
                      source="https://docs.company.com/overview",
                      title="Product Overview",
                      content=[
                          TextBlockParam(
                              type="text",
                              text="Acme Dashboard is a monitoring tool for distributed systems. It supports real-time alerting and custom metric dashboards.",
                          )
                      ],
                      citations={"enabled": True},
                  ),
                  TextBlockParam(
                      type="text",
                      text="What does Acme Dashboard do, and what plans is it available on?",
                  ),
              ],
          },
          {
              "role": "assistant",
              "content": [
                  TextBlockParam(
                      type="text", text="Let me check the pricing information."
                  ),
                  ToolUseBlockParam(
                      type="tool_use",
                      id="toolu_01A09q90qw90lq917835lq9",
                      name="search_knowledge_base",
                      input={"query": "Acme Dashboard pricing plans"},
                  ),
              ],
          },
          {
              "role": "user",
              "content": [
                  ToolResultBlockParam(
                      type="tool_result",
                      tool_use_id="toolu_01A09q90qw90lq917835lq9",
                      content=[
                          SearchResultBlockParam(
                              type="search_result",
                              source="https://docs.company.com/pricing",
                              title="Pricing Plans",
                              content=[
                                  TextBlockParam(
                                      type="text",
                                      text="Acme Dashboard is available on the Starter plan at $10 per user per month and the Enterprise plan with custom pricing.",
                                  )
                              ],
                              citations={"enabled": True},
                          )
                      ],
                  )
              ],
          },
      ],
  )

  print(response)
  ```

  ```typescript TypeScript
  const client = new Anthropic();

  const knowledgeBaseTool: Anthropic.Tool = {
    name: "search_knowledge_base",
    description: "Search the company knowledge base for information",
    input_schema: {
      type: "object" as const,
      properties: {
        query: { type: "string", description: "The search query" }
      },
      required: ["query"]
    }
  };

  // Replay a conversation that provides search results both ways: the first
  // user message carries a pre-fetched result, and the tool result returns another
  const response = await client.messages.create({
    model: "claude-opus-5-6",
    max_tokens: 1024,
    tools: [knowledgeBaseTool],
    messages: [
      {
        role: "user",
        content: [
          {
            type: "search_result" as const,
            source: "https://docs.company.com/overview",
            title: "Product Overview",
            content: [
              {
                type: "text" as const,
                text: "Acme Dashboard is a monitoring tool for distributed systems. It supports real-time alerting and custom metric dashboards."
              }
            ],
            citations: { enabled: true }
          },
          {
            type: "text" as const,
            text: "What does Acme Dashboard do, and what plans is it available on?"
          }
        ]
      },
      {
        role: "assistant",
        content: [
          { type: "text" as const, text: "Let me check the pricing information." },
          {
            type: "tool_use" as const,
            id: "toolu_01A09q90qw90lq917835lq9",
            name: "search_knowledge_base",
            input: { query: "Acme Dashboard pricing plans" }
          }
        ]
      },
      {
        role: "user",
        content: [
          {
            type: "tool_result" as const,
            tool_use_id: "toolu_01A09q90qw90lq917835lq9",
            content: [
              {
                type: "search_result" as const,
                source: "https://docs.company.com/pricing",
                title: "Pricing Plans",
                content: [
                  {
                    type: "text" as const,
                    text: "Acme Dashboard is available on the Starter plan at $10 per user per month and the Enterprise plan with custom pricing."
                  }
                ],
                citations: { enabled: true }
              }
            ]
          }
        ]
      }
    ]
  });

  console.log(response);
  ```

  ```csharp C#
  AnthropicClient client = new();

  // Replay a conversation that provides search results both ways: the first
  // user message carries a pre-fetched result, and the tool result returns another
  var response = await client.Messages.Create(new()
  {
      Model = Model.ClaudeOpus5_6,
      MaxTokens = 1024,
      Tools =
      [
          new ToolUnion(new Tool()
          {
              Name = "search_knowledge_base",
              Description = "Search the company knowledge base for information",
              InputSchema = new InputSchema()
              {
                  Properties = new Dictionary<string, JsonElement>
                  {
                      ["query"] = JsonSerializer.SerializeToElement(new { type = "string", description = "The search query" }),
                  },
                  Required = ["query"],
              },
          }),
      ],
      Messages =
      [
          new UserMessageParam
          {
              Content = new MessageContentParam(
              [
                  new ContentBlockParam(new SearchResultBlockParam
                  {
                      Source = "https://docs.company.com/overview",
                      Title = "Product Overview",
                      Content = [new() { Text = "Acme Dashboard is a monitoring tool for distributed systems. It supports real-time alerting and custom metric dashboards." }],
                      Citations = new() { Enabled = true },
                  }),
                  new ContentBlockParam(new TextBlockParam { Text = "What does Acme Dashboard do, and what plans is it available on?" }),
              ]),
          },
          new AssistantMessageParam
          {
              Content = new MessageContentParam(
              [
                  new ContentBlockParam(new TextBlockParam { Text = "Let me check the pricing information." }),
                  new ContentBlockParam(new ToolUseBlockParam
                  {
                      ID = "toolu_01A09q90qw90lq917835lq9",
                      Name = "search_knowledge_base",
                      Input = new Dictionary<string, JsonElement>
                      {
                          ["query"] = JsonSerializer.SerializeToElement("Acme Dashboard pricing plans"),
                      },
                  }),
              ]),
          },
          new UserMessageParam
          {
              Content = new MessageContentParam(
              [
                  new ContentBlockParam(new ToolResultBlockParam()
                  {
                      ToolUseID = "toolu_01A09q90qw90lq917835lq9",
                      Content = new ToolResultBlockParamContent(
                      [
                          new SearchResultBlockParam
                          {
                              Source = "https://docs.company.com/pricing",
                              Title = "Pricing Plans",
                              Content = [new() { Text = "Acme Dashboard is available on the Starter plan at $10 per user per month and the Enterprise plan with custom pricing." }],
                              Citations = new() { Enabled = true },
                          },
                      ]),
                  }),
              ]),
          },
      ],
  });

  Console.WriteLine(response);
  ```

  ```go Go
  client := anthropic.NewClient()

  knowledgeBaseTool := anthropic.ToolUnionParam{
  	OfTool: &anthropic.ToolParam{
  		Name:        "search_knowledge_base",
  		Description: anthropic.String("Search the company knowledge base for information"),
  		InputSchema: anthropic.ToolInputSchemaParam{
  			Properties: map[string]any{
  				"query": map[string]any{"type": "string", "description": "The search query"},
  			},
  			Required: []string{"query"},
  		},
  	},
  }

  // Replay a conversation that provides search results both ways: the first
  // user message carries a pre-fetched result, and the tool result returns another
  response, err := client.Messages.New(context.TODO(), anthropic.MessageNewParams{
  	Model:     anthropic.ModelClaudeOpus5_6,
  	MaxTokens: 1024,
  	Tools:     []anthropic.ToolUnionParam{knowledgeBaseTool},
  	Messages: []anthropic.MessageParam{
  		anthropic.NewUserMessage(
  			anthropic.ContentBlockParamUnion{OfSearchResult: &anthropic.SearchResultBlockParam{
  				Content: []anthropic.TextBlockParam{
  					{Text: "Acme Dashboard is a monitoring tool for distributed systems. It supports real-time alerting and custom metric dashboards."},
  				},
  				Source:    "https://docs.company.com/overview",
  				Title:     "Product Overview",
  				Citations: anthropic.CitationsConfigParam{Enabled: anthropic.Bool(true)},
  			}},
  			anthropic.NewTextBlock("What does Acme Dashboard do, and what plans is it available on?"),
  		),
  		anthropic.NewAssistantMessage(
  			anthropic.NewTextBlock("Let me check the pricing information."),
  			anthropic.ContentBlockParamUnion{OfToolUse: &anthropic.ToolUseBlockParam{
  				ID:    "toolu_01A09q90qw90lq917835lq9",
  				Name:  "search_knowledge_base",
  				Input: map[string]any{"query": "Acme Dashboard pricing plans"},
  			}},
  		),
  		anthropic.NewUserMessage(
  			anthropic.ContentBlockParamUnion{OfToolResult: &anthropic.ToolResultBlockParam{
  				ToolUseID: "toolu_01A09q90qw90lq917835lq9",
  				Content: []anthropic.ToolResultBlockParamContentUnion{
  					{OfSearchResult: &anthropic.SearchResultBlockParam{
  						Content: []anthropic.TextBlockParam{
  							{Text: "Acme Dashboard is available on the Starter plan at $10 per user per month and the Enterprise plan with custom pricing."},
  						},
  						Source:    "https://docs.company.com/pricing",
  						Title:     "Pricing Plans",
  						Citations: anthropic.CitationsConfigParam{Enabled: anthropic.Bool(true)},
  					}},
  				},
  			}},
  		),
  	},
  })
  if err != nil {
  	log.Fatal(err)
  }
  fmt.Println(response)
  ```

  ```java Java
  import com.anthropic.core.JsonValue;
  import com.anthropic.models.messages.CitationsConfigParam;
  import com.anthropic.models.messages.ContentBlockParam;
  // ...
  import com.anthropic.models.messages.SearchResultBlockParam;
  import com.anthropic.models.messages.TextBlockParam;
  import com.anthropic.models.messages.Tool;
  import com.anthropic.models.messages.ToolResultBlockParam;
  import com.anthropic.models.messages.ToolUseBlockParam;
  // ...

  void main() {
      AnthropicClient client = AnthropicOkHttpClient.fromEnv();

      Tool knowledgeBaseTool = Tool.builder()
          .name("search_knowledge_base")
          .description("Search the company knowledge base for information")
          .inputSchema(Tool.InputSchema.builder()
              .properties(JsonValue.from(Map.of(
                  "query", Map.of("type", "string", "description", "The search query")
              )))
              .putAdditionalProperty("required", JsonValue.from(List.of("query")))
              .build())
          .build();

      // Replay a conversation that provides search results both ways: the first
      // user message carries a pre-fetched result, and the tool result returns another
      MessageCreateParams params = MessageCreateParams.builder()
          .model(Model.CLAUDE_OPUS_5_6)
          .maxTokens(1024L)
          .addTool(knowledgeBaseTool)
          .addUserMessageOfContentBlockParams(List.of(
              ContentBlockParam.ofSearchResult(SearchResultBlockParam.builder()
                  .source("https://docs.company.com/overview")
                  .title("Product Overview")
                  .content(List.of(TextBlockParam.builder()
                      .text("Acme Dashboard is a monitoring tool for distributed systems. It supports real-time alerting and custom metric dashboards.")
                      .build()))
                  .citations(CitationsConfigParam.builder()
                      .enabled(true)
                      .build())
                  .build()),
              ContentBlockParam.ofText(TextBlockParam.builder()
                  .text("What does Acme Dashboard do, and what plans is it available on?")
                  .build())
          ))
          .addAssistantMessageOfContentBlockParams(List.of(
              ContentBlockParam.ofText(TextBlockParam.builder()
                  .text("Let me check the pricing information.")
                  .build()),
              ContentBlockParam.ofToolUse(ToolUseBlockParam.builder()
                  .id("toolu_01A09q90qw90lq917835lq9")
                  .name("search_knowledge_base")
                  .input(JsonValue.from(Map.of("query", "Acme Dashboard pricing plans")))
                  .build())
          ))
          .addUserMessageOfContentBlockParams(List.of(
              ContentBlockParam.ofToolResult(ToolResultBlockParam.builder()
                  .toolUseId("toolu_01A09q90qw90lq917835lq9")
                  .contentOfBlocks(List.of(
                      ToolResultBlockParam.Content.Block.ofSearchResult(SearchResultBlockParam.builder()
                          .source("https://docs.company.com/pricing")
                          .title("Pricing Plans")
                          .content(List.of(TextBlockParam.builder()
                              .text("Acme Dashboard is available on the Starter plan at $10 per user per month and the Enterprise plan with custom pricing.")
                              .build()))
                          .citations(CitationsConfigParam.builder()
                              .enabled(true)
                              .build())
                          .build())
                  ))
                  .build())
          ))
          .build();

      Message response = client.messages().create(params);
      System.out.println(response);
  }
  ```

  ```php PHP
  $client = new Client();

  $knowledgeBaseTool = [
      'name' => 'search_knowledge_base',
      'description' => 'Search the company knowledge base for information',
      'input_schema' => [
          'type' => 'object',
          'properties' => [
              'query' => ['type' => 'string', 'description' => 'The search query']
          ],
          'required' => ['query']
      ]
  ];

  // Replay a conversation that provides search results both ways: the first
  // user message carries a pre-fetched result, and the tool result returns another
  $response = $client->messages->create(
      maxTokens: 1024,
      tools: [$knowledgeBaseTool],
      messages: [
          [
              'role' => 'user',
              'content' => [
                  [
                      'type' => 'search_result',
                      'source' => 'https://docs.company.com/overview',
                      'title' => 'Product Overview',
                      'content' => [
                          [
                              'type' => 'text',
                              'text' => 'Acme Dashboard is a monitoring tool for distributed systems. It supports real-time alerting and custom metric dashboards.'
                          ]
                      ],
                      'citations' => ['enabled' => true]
                  ],
                  [
                      'type' => 'text',
                      'text' => 'What does Acme Dashboard do, and what plans is it available on?'
                  ]
              ]
          ],
          [
              'role' => 'assistant',
              'content' => [
                  ['type' => 'text', 'text' => 'Let me check the pricing information.'],
                  [
                      'type' => 'tool_use',
                      'id' => 'toolu_01A09q90qw90lq917835lq9',
                      'name' => 'search_knowledge_base',
                      'input' => ['query' => 'Acme Dashboard pricing plans']
                  ]
              ]
          ],
          [
              'role' => 'user',
              'content' => [
                  [
                      'type' => 'tool_result',
                      'tool_use_id' => 'toolu_01A09q90qw90lq917835lq9',
                      'content' => [
                          [
                              'type' => 'search_result',
                              'source' => 'https://docs.company.com/pricing',
                              'title' => 'Pricing Plans',
                              'content' => [
                                  [
                                      'type' => 'text',
                                      'text' => 'Acme Dashboard is available on the Starter plan at $10 per user per month and the Enterprise plan with custom pricing.'
                                  ]
                              ],
                              'citations' => ['enabled' => true]
                          ]
                      ]
                  ]
              ]
          ]
      ],
      model: Model::CLAUDE_OPUS_5_6,
  );

  echo json_encode($response, JSON_PRETTY_PRINT);
  ```

  ```ruby Ruby
  client = Anthropic::Client.new

  knowledge_base_tool = {
    name: "search_knowledge_base",
    description: "Search the company knowledge base for information",
    input_schema: {
      type: "object",
      properties: {
        query: { type: "string", description: "The search query" }
      },
      required: ["query"]
    }
  }

  # Replay a conversation that provides search results both ways: the first
  # user message carries a pre-fetched result, and the tool result returns another
  response = client.messages.create(
    model: Anthropic::Model::CLAUDE_OPUS_5_6,
    max_tokens: 1024,
    tools: [knowledge_base_tool],
    messages: [
      {
        role: "user",
        content: [
          {
            type: "search_result",
            source: "https://docs.company.com/overview",
            title: "Product Overview",
            content: [
              {
                type: "text",
                text: "Acme Dashboard is a monitoring tool for distributed systems. It supports real-time alerting and custom metric dashboards."
              }
            ],
            citations: { enabled: true }
          },
          {
            type: "text",
            text: "What does Acme Dashboard do, and what plans is it available on?"
          }
        ]
      },
      {
        role: "assistant",
        content: [
          { type: "text", text: "Let me check the pricing information." },
          {
            type: "tool_use",
            id: "toolu_01A09q90qw90lq917835lq9",
            name: "search_knowledge_base",
            input: { query: "Acme Dashboard pricing plans" }
          }
        ]
      },
      {
        role: "user",
        content: [
          {
            type: "tool_result",
            tool_use_id: "toolu_01A09q90qw90lq917835lq9",
            content: [
              {
                type: "search_result",
                source: "https://docs.company.com/pricing",
                title: "Pricing Plans",
                content: [
                  {
                    type: "text",
                    text: "Acme Dashboard is available on the Starter plan at $10 per user per month and the Enterprise plan with custom pricing."
                  }
                ],
                citations: { enabled: true }
              }
            ]
          }
        ]
      }
    ]
  )

  puts response
  ```

  ```rust Rust
  // cargo add anthropic schemars serde --features anthropic/schemars,serde/derive
  #[derive(Serialize, JsonSchema)]
  struct SearchKnowledgeBase {
      /// The search query
      query: String,
  }

  #[tokio::main]
  async fn main() -> anthropic::Result<()> {
      let client = Client::from_env()?;

      let knowledge_base_tool = Tool::for_type::<SearchKnowledgeBase>("search_knowledge_base")
          .description("Search the company knowledge base for information");

      let text = "Acme Dashboard is a monitoring tool for distributed systems. It supports \
          real-time alerting and custom metric dashboards.";
      let overview = SearchResultBlockParam::builder()
          .source("https://docs.company.com/overview")
          .title("Product Overview")
          .content([text])
          .citations(CitationsConfigParam::new().enabled(true))
          .build();

      let text = "Acme Dashboard is available on the Starter plan at $10 per user per month and \
          the Enterprise plan with custom pricing.";
      let pricing = SearchResultBlockParam::builder()
          .source("https://docs.company.com/pricing")
          .title("Pricing Plans")
          .content([text])
          .citations(CitationsConfigParam::new().enabled(true))
          .build();

      let input = SearchKnowledgeBase {
          query: "Acme Dashboard pricing plans".into(),
      };
      let tool_use_id = "toolu_01A09q90qw90lq917835lq9";
      let tool_use = ToolUseBlockParam::builder()
          .id(tool_use_id)
          .name("search_knowledge_base")
          .input(serde_json::to_value(input)?)
          .build();

      // Replay a conversation that provides search results both ways: the first
      // user message carries a pre-fetched result, and the tool result returns another
      let question = "What does Acme Dashboard do, and what plans is it available on?";
      let messages = [
          MessageParam::user([overview.into(), ContentBlockParam::text(question)]),
          MessageParam::assistant([
              ContentBlockParam::text("Let me check the pricing information."),
              tool_use.into(),
          ]),
          MessageParam::user([ContentBlockParam::tool_result(tool_use_id, [pricing])]),
      ];
      let params = MessageCreateParams::builder()
          .model(Model::ClaudeOpus5_6)
          .max_tokens(1024)
          .messages(messages)
          .add_tool(knowledge_base_tool)
          .build();
      let response = client.messages().create(params).await?;
      println!("{response:#?}");
      Ok(())
  }
  ```
</CodeGroup>

The response cites both sources. The pre-fetched result is `search_result_index: 0` and the tool-returned result is `search_result_index: 1`, matching the order the `search_result` blocks appear in the conversation:

```json
{
  "role": "assistant",
  "content": [
    {
      "type": "text",
      "text": "Here's what I found about Acme Dashboard:\n\n**What it does:** "
    },
    {
      "type": "text",
      "text": "Acme Dashboard is a monitoring tool for distributed systems. It supports real-time alerting and custom metric dashboards.",
      "citations": [
        {
          "type": "search_result_location",
          "cited_text": "Acme Dashboard is a monitoring tool for distributed systems. It supports real-time alerting and custom metric dashboards.",
          "source": "https://docs.company.com/overview",
          "title": "Product Overview",
          "search_result_index": 0,
          "start_block_index": 0,
          "end_block_index": 1
        }
      ]
    },
    {
      "type": "text",
      "text": "\n\n**Available plans:** "
    },
    {
      "type": "text",
      "text": "Acme Dashboard is available on the Starter plan at $10 per user per month and the Enterprise plan with custom pricing.",
      "citations": [
        {
          "type": "search_result_location",
          "cited_text": "Acme Dashboard is available on the Starter plan at $10 per user per month and the Enterprise plan with custom pricing.",
          "source": "https://docs.company.com/pricing",
          "title": "Pricing Plans",
          "search_result_index": 1,
          "start_block_index": 0,
          "end_block_index": 1
        }
      ]
    }
  ]
}
```

### Mixing with other content types

In user messages, `search_result` blocks can sit alongside any other content block. The Method 2 example pairs search results with a `text` question, and image or document blocks can join them the same way.

Tool results are stricter: if any block in a `tool_result` content array is a `search_result`, all of its blocks must be `search_result`. Mixing search results with other block types in the same tool result returns a validation error. To return supporting text alongside tool-sourced search results, include it as a text block inside one of the search results’ `content` arrays, where it also becomes citable.

### Cache control

Add `cache_control` on the search result block to cache it for reuse across requests. It sits alongside `citations` on the same block:

```json
{
  "type": "search_result",
  "source": "https://docs.company.com/guide",
  "title": "User Guide",
  "content": [{ "type": "text", "text": "..." }],
  "citations": { "enabled": true },
  "cache_control": { "type": "ephemeral" }
}
```

See [Prompt caching](https://platform.claude.com/docs/en/build-with-claude/prompt-caching) for minimum cacheable lengths and other requirements.

### Citation control

By default, citations are disabled for search results. You can enable citations by explicitly setting the `citations` configuration:

```json
{
  "type": "search_result",
  "source": "https://docs.company.com/guide",
  "title": "User Guide",
  "content": [{ "type": "text", "text": "Important documentation..." }],
  "citations": {
    "enabled": true // Enable citations for this result
  }
}
```

When `citations.enabled` is set to `true`, Claude attaches citation references to the text blocks that draw on the search result.

<Warning>
  Citations are all-or-nothing: either all search results in a request must have citations enabled, or all must have them disabled. Mixing search results with different citation settings results in an error.
</Warning>

## Best practices

### For tool-based search (Method 1)

* **Dynamic content:** Use for real-time searches and dynamic RAG applications
* **Error handling:** Return appropriate messages when searches fail
* **Result limits:** Return only the most relevant results to avoid context overflow

### For top-level search (Method 2)

* **Pre-fetched content:** Use when you already have search results
* **Batch processing:** Use for processing multiple search results at once
* **Testing:** Use for testing citation behavior with known content

### General best practices

1. **Structure results effectively:**

   * Use clear, permanent source URLs
   * Provide descriptive titles
   * Break long content into logical text blocks to give Claude finer citation boundaries

2. **Maintain consistency:**

   * Use consistent source formats across your application
   * Ensure titles accurately reflect content
   * Keep formatting consistent

3. **Handle errors gracefully:** when a search fails or returns nothing, return a plain text block describing the outcome (for example, `{"type": "text", "text": "No results found."}`) instead of raising an error: Claude explains the empty result to the user, and the conversation continues.

## Limitations

* Only text content is supported within search results (no images or other media).
* `search_result` blocks can only appear in user messages (including inside tool results). Assistant messages with search results are rejected.
* When the [web search tool](https://platform.claude.com/docs/en/agents-and-tools/tool-use/web-search-tool) is enabled in the same request, citations must be enabled on all `search_result` blocks.

## Next steps

<CardGroup cols={2}>
  <Card title="Streaming refusals" icon="lock" href="https://platform.claude.com/docs/en/test-and-evaluate/strengthen-guardrails/handle-streaming-refusals">
    Detect and handle refusal stop reasons in streaming responses, and retry refused requests on a fallback model.
  </Card>

  <Card title="Citations" icon="book" href="https://platform.claude.com/docs/en/build-with-claude/citations">
    Ground Claude’s responses in your source documents. Citations return the exact passages that support each claim, so you can verify answers and surface sources to your users.
  </Card>

  <Card title="Web search tool" icon="magnifying-glass" href="https://platform.claude.com/docs/en/agents-and-tools/tool-use/web-search-tool">
    Give Claude access to current web content with cited sources, optional dynamic filtering, and domain controls.
  </Card>

  <Card title="Messages API reference" icon="code" href="https://platform.claude.com/docs/en/api/messages/create">
    See the complete Messages API documentation, including content block types.
  </Card>

  <Card title="Prompt caching" icon="database" href="https://platform.claude.com/docs/en/build-with-claude/prompt-caching">
    Cache search results with `cache_control` to reduce cost and latency on repeated requests.
  </Card>
</CardGroup>

## Availability

Search results are available on every model and eligible for zero data retention and HIPAA readiness.

### API support

* **[Messages API](https://platform.claude.com/docs/en/build-with-claude/working-with-messages)**: Send `search_result` blocks in a tool result or directly in a user message.
* **[Managed Agents](https://platform.claude.com/docs/en/managed-agents/overview)**: Accepted only in tool results, such as a `user.custom_tool_result` event, not in `user.message` events. Each `search_result` block must include `citations`. Set `enabled` to `true`. Even so, `agent.message` events don’t include citations.

#### Claude API, [Claude Platform on AWS](https://platform.claude.com/docs/en/build-with-claude/claude-platform-on-aws), [Claude Models on Google Cloud (Anthropic managed)](https://platform.claude.com/docs/en/build-with-claude/claude-models-on-google-cloud/anthropic-managed)

| API | Status | Models |
| ----- | ----- | ----- |
| [Messages API](https://platform.claude.com/docs/en/build-with-claude/working-with-messages) | Available | [All models](https://platform.claude.com/docs/en/models/overview) |
| [Managed Agents](https://platform.claude.com/docs/en/managed-agents/overview) | Available | All models |

#### [Amazon Bedrock](https://platform.claude.com/docs/en/build-with-claude/claude-in-amazon-bedrock), [Amazon Bedrock (bedrock-runtime)](https://platform.claude.com/docs/en/build-with-claude/claude-on-amazon-bedrock-legacy), [Claude Models on Google Cloud (Google managed)](https://platform.claude.com/docs/en/build-with-claude/claude-models-on-google-cloud/google-managed), [Microsoft Foundry](https://platform.claude.com/docs/en/build-with-claude/claude-in-microsoft-foundry)

| API | Status | Models |
| ----- | ----- | ----- |
| [Messages API](https://platform.claude.com/docs/en/build-with-claude/working-with-messages) | Available | All models |

### Data handling

[Data handling overview](https://platform.claude.com/docs/en/manage-claude/api-and-data-retention#feature-eligibility)

| Item | Zero data retention | HIPAA |
| ----- | ----- | ----- |
| Status | Eligible (restrictions apply to [Covered Models](https://platform.claude.com/docs/en/manage-claude/api-and-data-retention#model-specific-data-retention-requirements)) | Eligible |

Applicable endpoints:

* `/v1/messages` with `search_results` source