---
title: Streaming messages
url: https://platform.claude.com/docs/en/build-with-claude/streaming
description: Stream Messages API responses incrementally with server-sent events, including text, tool use, and thinking deltas.
featureMetadata:
  status: stable
  supportedModels:
    - claude-fable-5-2
    - claude-mythos-5-2
    - claude-fable-5-1
    - claude-mythos-5-1
    - claude-fable-5
    - claude-mythos-5
    - claude-mythos-preview
    - claude-opus-5-6
    - claude-opus-5-5
    - claude-opus-5
    - claude-sonnet-5-6
    - claude-sonnet-5-5
    - claude-sonnet-5
    - claude-haiku-5-5
    - claude-haiku-4-5-20251001
    - claude-opus-4-8
    - claude-opus-4-7
    - claude-opus-4-6
    - claude-sonnet-4-6
    - claude-opus-4-5-20251101
  supportedPlatforms:
    Claude API: stable
    Amazon Bedrock: stable
    Amazon Bedrock (bedrock-runtime):
      availability: stable
      note: Amazon Bedrock's `bedrock-runtime` endpoint does not stream plain server-sent events.
    Claude Platform on AWS: stable
    Claude Models on Google Cloud (Anthropic managed): stable
    Claude Models on Google Cloud (Google managed): stable
    Microsoft Foundry: stable
---

When creating a Message, you can set `"stream": true` to incrementally stream the response using [server-sent events](https://developer.mozilla.org/en-US/Web/API/Server-sent%5Fevents/Using%5Fserver-sent%5Fevents) (SSE).

## Streaming with SDKs

The [Python SDK](https://github.com/anthropics/anthropic-sdk-python) and [TypeScript SDK](https://github.com/anthropics/anthropic-sdk-typescript) offer multiple ways of streaming. The [PHP SDK](https://github.com/anthropics/anthropic-sdk-php) provides streaming through `createStream()`. The Python SDK allows both sync and async streams. See the documentation in each SDK for details.

<CodeGroup exclude="shell:cURL">
  ```bash CLI
  ant messages create --stream \
    --model claude-opus-5-6 \
    --max-tokens 1024 \
    --message '{role: user, content: "Hello"}'
  ```

  ```python Python
  client = anthropic.Anthropic()

  with client.messages.stream(
      max_tokens=1024,
      messages=[{"role": "user", "content": "Hello"}],
      model="claude-opus-5-6",
  ) as stream:
      for text in stream.text_stream:
          print(text, end="", flush=True)
  ```

  ```typescript TypeScript
  const client = new Anthropic();

  await client.messages
    .stream({
      messages: [{ role: "user", content: "Hello" }],
      model: "claude-opus-5-6",
      max_tokens: 1024
    })
    .on("text", (text) => {
      console.log(text);
    });
  ```

  ```csharp C#
  AnthropicClient client = new();

  var parameters = new MessageCreateParams
  {
      Model = Model.ClaudeOpus5_6,
      MaxTokens = 1024,
      Messages = [new UserMessageParam { Content = "Hello" }]
  };

  await foreach (var msg in client.Messages.CreateStreaming(parameters))
  {
      Console.Write(msg);
  }
  ```

  ```go Go
  client := anthropic.NewClient()

  stream := client.Messages.NewStreaming(context.TODO(), anthropic.MessageNewParams{
  	Model:     anthropic.ModelClaudeOpus5_6,
  	MaxTokens: 1024,
  	Messages: []anthropic.MessageParam{
  		anthropic.NewUserMessage(anthropic.NewTextBlock("Hello")),
  	},
  })

  for stream.Next() {
  	event := stream.Current()
  	switch eventVariant := event.AsAny().(type) {
  	case anthropic.ContentBlockDeltaEvent:
  		switch deltaVariant := eventVariant.Delta.AsAny().(type) {
  		case anthropic.TextDelta:
  			fmt.Print(deltaVariant.Text)
  		}
  	}
  }
  if err := stream.Err(); err != nil {
  	log.Fatal(err)
  }
  ```

  ```java Java
  AnthropicClient client = AnthropicOkHttpClient.fromEnv();

  MessageCreateParams params = MessageCreateParams.builder()
      .model(Model.CLAUDE_OPUS_5_6)
      .maxTokens(1024L)
      .addUserMessage("Hello")
      .build();

  try (var streamResponse = client.messages().createStreaming(params)) {
      streamResponse.stream().forEach(event -> {
          event.contentBlockDelta().ifPresent(deltaEvent ->
              deltaEvent.delta().text().ifPresent(textDelta ->
                  System.out.print(textDelta.text())
              )
          );
      });
  }
  ```

  ```php PHP
  $client = new Client();

  $stream = $client->messages->createStream(
      maxTokens: 1024,
      messages: [
          ['role' => 'user', 'content' => 'Hello']
      ],
      model: Model::CLAUDE_OPUS_5_6,
  );

  foreach ($stream as $message) {
      echo $message;
  }
  ```

  ```ruby Ruby
  client = Anthropic::Client.new

  stream = client.messages.stream(
    model: Anthropic::Model::CLAUDE_OPUS_5_6,
    max_tokens: 1024,
    messages: [{ role: "user", content: "Hello" }]
  )

  stream.text.each { |text| print(text) }
  ```

  ```rust Rust
  let client = anthropic::Client::from_env()?;

  let question = MessageParam::user("Hello");
  let params = MessageCreateParams::new(Model::ClaudeOpus5_6, [question], 1024);

  let mut stream = client.messages().create_stream(params).await?;
  while let Some(event) = stream.try_next().await? {
      if let Some(text) = event.text_delta() {
          print!("{text}");
          stdout().flush()?;
      }
  }
  ```
</CodeGroup>

## Get the final message without handling events

If you don’t need to process text as it arrives, the SDK provides a way to use streaming internally while returning the complete `Message` object, identical to what `client.messages.create()` (go: `client.Messages.New()`; java, rust: `client.messages().create()`; csharp: `client.Messages.Create()`; php: `$client->messages->create()`) returns. This is especially useful for requests with large `max_tokens` values, where the SDK requires streaming to avoid HTTP timeouts.

<CodeGroup exclude="shell:cURL">
  ```bash CLI
  # This command emits one event on each line and does not
  # accumulate into a final Message. For long generations, stream the
  # raw events:
  ant messages create --stream --format jsonl <<'YAML'
  model: claude-opus-5-6
  max_tokens: 128000
  messages:
    - role: user
      content: Write a detailed analysis...
  YAML
  ```

  ```python Python
  client = anthropic.Anthropic()

  with client.messages.stream(
      max_tokens=128000,
      messages=[{"role": "user", "content": "Write a detailed analysis..."}],
      model="claude-opus-5-6",
  ) as stream:
      message = stream.get_final_message()

  for block in message.content:
      if block.type == "text":
          print(block.text)
  ```

  ```typescript TypeScript
  const client = new Anthropic();

  const stream = client.messages.stream({
    max_tokens: 128000,
    messages: [{ role: "user", content: "Write a detailed analysis..." }],
    model: "claude-opus-5-6"
  });

  const message = await stream.finalMessage();
  const textBlock = message.content.find((block) => block.type === "text");
  if (textBlock && textBlock.type === "text") {
    console.log(textBlock.text);
  }
  ```

  ```csharp C#
  AnthropicClient client = new();

  var parameters = new MessageCreateParams
  {
      Model = Model.ClaudeOpus5_6,
      MaxTokens = 128000,
      Messages = [new UserMessageParam { Content = "Write a detailed analysis..." }]
  };

  // To handle events as they arrive as well, pass a MessageContentAggregator to CollectAsync() instead.
  var message = await client.Messages.CreateStreaming(parameters).Aggregate();
  Console.WriteLine(message);
  ```

  ```go Go
  client := anthropic.NewClient()

  stream := client.Messages.NewStreaming(context.TODO(), anthropic.MessageNewParams{
  	Model:     anthropic.ModelClaudeOpus5_6,
  	MaxTokens: 128000,
  	Messages: []anthropic.MessageParam{
  		anthropic.NewUserMessage(anthropic.NewTextBlock("Write a detailed analysis...")),
  	},
  })

  message := anthropic.Message{}
  for stream.Next() {
  	event := stream.Current()
  	if err := message.Accumulate(event); err != nil {
  		log.Fatal(err)
  	}
  }
  if err := stream.Err(); err != nil {
  	log.Fatal(err)
  }

  for _, block := range message.Content {
  	if textBlock, ok := block.AsAny().(anthropic.TextBlock); ok {
  		fmt.Println(textBlock.Text)
  	}
  }
  ```

  ```java Java
  AnthropicClient client = AnthropicOkHttpClient.fromEnv();

  MessageCreateParams params = MessageCreateParams.builder()
      .model(Model.CLAUDE_OPUS_5_6)
      .maxTokens(128000L)
      .addUserMessage("Write a detailed analysis...")
      .build();

  MessageAccumulator accumulator = MessageAccumulator.create();
  try (var streamResponse = client.messages().createStreaming(params)) {
      streamResponse.stream().forEach(accumulator::accumulate);
  }

  Message message = accumulator.message();
  message.content().stream()
      .flatMap(block -> block.text().stream())
      .forEach(textBlock -> System.out.println(textBlock.text()));
  ```

  ```php PHP
  use Anthropic\Lib\Streaming\MessageAccumulator;

  $client = new Client();

  $stream = $client->messages->createStream(
      maxTokens: 128000,
      messages: [
          ['role' => 'user', 'content' => 'Write a detailed analysis...']
      ],
      model: 'claude-opus-5-6',
  );

  $accumulator = MessageAccumulator::forMessages();
  foreach ($stream as $event) {
      $accumulator->accumulate($event);
      // Call $accumulator->message() here for a snapshot of the message so far.
  }

  echo array_find($accumulator->message()->content, static fn ($block): bool => $block->type === 'text')->text;
  ```

  ```ruby Ruby
  client = Anthropic::Client.new

  message = client.messages.stream(
    model: Anthropic::Model::CLAUDE_OPUS_5_6,
    max_tokens: 128000,
    messages: [{ role: "user", content: "Write a detailed analysis..." }]
  ).accumulated_message

  message.content.each do |block|
    puts block.text if block.type == :text
  end
  ```

  ```rust Rust
  let client = anthropic::Client::from_env()?;

  let question = MessageParam::user("Write a detailed analysis...");
  let params = MessageCreateParams::new(Model::ClaudeOpus5_6, [question], 128_000);

  let stream = client.messages().create_stream(params).accumulate().await?;
  let message = stream.final_message().await?;
  println!("{}", message.text());
  ```
</CodeGroup>

With the SDK, the `.stream()` (java: `.createStreaming()`; csharp: `.CreateStreaming()`; go: `.NewStreaming()`; php: `->createStream()`; rust: `.create_stream()`) call keeps the HTTP connection alive with server-sent events. The SDK’s message-accumulation helper, `stream.get_final_message()` (typescript: `stream.finalMessage()`; ruby: `stream.accumulated_message`; csharp: `.Aggregate()`; go: `message.Accumulate()`; java, php: `MessageAccumulator`; rust: `.accumulate()`), then collects all events into the complete `Message` object.

## Event types

Each server-sent event includes a named event type and associated JSON data. Each event uses an SSE event name (for example, `event: message_stop`), and includes the matching event `type` in its data.

Each stream uses the following event flow:

1. `message_start`: contains a `Message` object with empty `content`. Under the [`thinking-binding-controls-2026-08-01`](https://platform.claude.com/docs/en/build-with-claude/preserved-thinking/prefix-checks#preserved-thinking-controls) beta header, this `Message` object also carries the `input_transformations` array. After a mid-stream [server-side fallback](https://platform.claude.com/docs/en/build-with-claude/refusals-and-fallback/server-side-fallback), the final `message_delta` event carries the array again with the serving model’s entries.
2. A series of content blocks, each of which has a `content_block_start`, any number of `content_block_delta` events, and a `content_block_stop` event. Each content block has an `index` that corresponds to its index in the final Message `content` array. Some blocks arrive whole, with no deltas: `redacted_thinking` blocks (unless you [ask for token estimates](https://platform.claude.com/docs/en/build-with-claude/thinking/reference/blocks#showing-progress)), server tool results such as `web_search_tool_result`, and the `fallback` block at each model boundary of a [server-side fallback](https://platform.claude.com/docs/en/build-with-claude/refusals-and-fallback/server-side-fallback).
3. One or more `message_delta` events, indicating top-level changes to the final `Message` object.
4. A final `message_stop` event.

<Warning>
  The token counts shown in the `usage` field of the `message_delta` event are *cumulative*.
</Warning>

If the request enables Resumable Messages, which are in beta, a `content_block_stop` event can have `incomplete: true`. That block isn’t part of the final `content`, so don’t parse its tool input or wait for its thinking signature. See [Stream events](https://platform.claude.com/docs/en/build-with-claude/resumption-responses#stream-events) in Resumable Messages responses and streams.

### Ping events

Event streams might also include any number of `ping` events.

### Error events

The API might occasionally send [errors](https://platform.claude.com/docs/en/api/errors) in the event stream. For example, during periods of high usage, you might receive an `overloaded_error`, which would normally correspond to an HTTP 529 in a non-streaming context:

```sse Example error
event: error
data: {"type": "error", "error": {"type": "overloaded_error", "message": "Overloaded"}}
```

If you use the SDK, your code doesn’t receive this event. The SDK ends the stream, and the code that reads the stream gets an error instead. To handle it, see [Handle an error in a stream](https://platform.claude.com/docs/en/api/handle-errors#handle-an-error-in-a-stream).

### Other events

In accordance with the [versioning policy](https://platform.claude.com/docs/en/api/versioning), new event types may be added, and your code should handle unknown event types gracefully.

## Content block delta types

Each `content_block_delta` event contains a `delta` of a type that updates the `content` block at a given `index`.

### Text delta

A `text` content block delta looks like:

```sse Text delta
event: content_block_delta
data: {"type": "content_block_delta","index": 0,"delta": {"type": "text_delta", "text": "ello frien"}}
```

### Input JSON delta

The deltas for `tool_use` content blocks correspond to updates for the `input` field of the block. To support maximum granularity, the deltas are *partial JSON strings*, whereas the final `tool_use.input` is always an *object*.

You can accumulate the string deltas and parse the JSON once you receive a `content_block_stop` event, by using a library such as [Pydantic](https://docs.pydantic.dev/latest/concepts/json/#partial-json-parsing) to do partial JSON parsing, or by using the SDK’s [streaming helpers](https://platform.claude.com/docs/en/build-with-claude/streaming#streaming-with-sdks). In the Python and TypeScript SDKs, these helpers also give you access to the parsed `input` incrementally, as it streams.

A `tool_use` content block delta looks like:

```sse Input JSON delta
event: content_block_delta
data: {"type": "content_block_delta","index": 1,"delta": {"type": "input_json_delta","partial_json": "{\"location\": \"San Fra"}}}
```

By default, the API buffers each key and value in `input` until it is complete. With tools, there might be delays between streaming events while the model generates a value. Once the API has a complete `input` key and value, it emits them as multiple `content_block_delta` events with chunked partial JSON.

The input of a [strict tool call](https://platform.claude.com/docs/en/agents-and-tools/tool-use/strict-tool-use#streaming-strict-tool-calls) might arrive all at once at the end of the call. The `tool_use` block can also stay open, with no `content_block_stop` event. No block follows an open block. Run tool calls only when the stop reason is `tool_use`.

### Thinking delta

When you [stream a response with thinking](https://platform.claude.com/docs/en/build-with-claude/thinking/reference/blocks#streaming), `thinking_delta` events carry the text of each thinking block’s `thinking` field:

```sse Thinking delta
event: content_block_delta
data: {"type": "content_block_delta", "index": 0, "delta": {"type": "thinking_delta", "thinking": "I need to find the GCD of 1071 and 462 using the Euclidean algorithm.\n\n1071 = 2 × 462 + 147"}}
```

Just before `content_block_stop`, a `signature_delta` event carries the signature that the API uses to verify the block’s integrity:

```sse Signature delta
event: content_block_delta
data: {"type": "content_block_delta", "index": 0, "delta": {"type": "signature_delta", "signature": "EqQBCgIYAhIM1gbcDa9GJwZA2b3hGgxBdjrkzLoky3dl1pkiMOYds..."}}
```

The [thinking display setting](https://platform.claude.com/docs/en/build-with-claude/thinking/reference/configuration#display-values) determines what text the thinking deltas carry:

* `"omitted"`: No text. This is the default on Claude 4.7 and later models and Claude Mythos Preview.
* `"summarized"`: A summary of Claude’s reasoning. Depending on the model, it streams while Claude thinks or [arrives after the reasoning ends](https://platform.claude.com/docs/en/build-with-claude/thinking/reference/blocks#summaries-that-dont-stream).
* `"updates"` (beta): Only the [progress updates](https://platform.claude.com/docs/en/build-with-claude/thinking/progress-updates) that some models write between tool calls.
* `"titles"` (beta): Short [thinking titles](https://platform.claude.com/docs/en/build-with-claude/thinking/titles) that say what Claude is working on, at most one in each delta.

With `"omitted"` or `"updates"`, a thinking block that holds reasoning still streams at least one `thinking_delta` with an empty `thinking` string, then its signature. A block that has text can also start with empty deltas.

## Full HTTP stream response

Use the [client SDKs](https://platform.claude.com/docs/en/cli-sdks-libraries/overview) when using streaming mode. However, if you are building a direct API integration, you need to handle these events yourself.

A stream response consists of:

1. A `message_start` event

2. Potentially multiple content blocks, each of which contains:

   * A `content_block_start` event
   * Potentially multiple `content_block_delta` events
   * A `content_block_stop` event

3. One or more `message_delta` events

4. A `message_stop` event

There might be `ping` events dispersed throughout the response as well. See [Event types](https://platform.claude.com/docs/en/build-with-claude/streaming#event-types) for more details on the format.

### Basic streaming request

<CodeGroup>
  ```bash cURL
  curl https://api.anthropic.com/v1/messages \
    -H "anthropic-version: 2026-10-21" \
    -H "content-type: application/json" \
    -H "x-api-key: $ANTHROPIC_API_KEY" \
    -d '{
      "model": "claude-opus-5-6",
      "messages": [{"role": "user", "content": "Hello"}],
      "max_tokens": 256,
      "stream": true
    }'
  ```

  ```bash CLI
  ant messages create --stream --format jsonl \
    --model claude-opus-5-6 \
    --max-tokens 256 \
    --message '{role: user, content: Hello}'
  ```

  ```python Python
  client = anthropic.Anthropic()

  with client.messages.stream(
      model="claude-opus-5-6",
      messages=[{"role": "user", "content": "Hello"}],
      max_tokens=256,
  ) as stream:
      for text in stream.text_stream:
          print(text, end="", flush=True)
  ```

  ```typescript TypeScript
  const client = new Anthropic();

  const stream = client.messages.stream({
    model: "claude-opus-5-6",
    messages: [{ role: "user", content: "Hello" }],
    max_tokens: 256
  });

  for await (const event of stream) {
    if (event.type === "content_block_delta" && event.delta.type === "text_delta") {
      process.stdout.write(event.delta.text);
    }
  }
  ```

  ```csharp C#
  AnthropicClient client = new();

  var parameters = new MessageCreateParams
  {
      Model = Model.ClaudeOpus5_6,
      MaxTokens = 256,
      Messages = [new UserMessageParam { Content = "Hello" }]
  };

  await foreach (var msg in client.Messages.CreateStreaming(parameters))
  {
      Console.Write(msg);
  }
  ```

  ```go Go
  client := anthropic.NewClient()

  stream := client.Messages.NewStreaming(context.TODO(), anthropic.MessageNewParams{
  	Model:     anthropic.ModelClaudeOpus5_6,
  	MaxTokens: 256,
  	Messages: []anthropic.MessageParam{
  		anthropic.NewUserMessage(anthropic.NewTextBlock("Hello")),
  	},
  })

  for stream.Next() {
  	event := stream.Current()
  	switch eventVariant := event.AsAny().(type) {
  	case anthropic.ContentBlockDeltaEvent:
  		switch deltaVariant := eventVariant.Delta.AsAny().(type) {
  		case anthropic.TextDelta:
  			fmt.Print(deltaVariant.Text)
  		}
  	}
  }
  if err := stream.Err(); err != nil {
  	log.Fatal(err)
  }
  ```

  ```java Java
  AnthropicClient client = AnthropicOkHttpClient.fromEnv();

  MessageCreateParams params = MessageCreateParams.builder()
      .model(Model.CLAUDE_OPUS_5_6)
      .maxTokens(256L)
      .addUserMessage("Hello")
      .build();

  try (var streamResponse = client.messages().createStreaming(params)) {
      streamResponse.stream().forEach(event -> {
          event.contentBlockDelta().ifPresent(deltaEvent ->
              deltaEvent.delta().text().ifPresent(textDelta ->
                  System.out.print(textDelta.text())
              )
          );
      });
  }
  ```

  ```php PHP
  $client = new Client();

  $stream = $client->messages->createStream(
      maxTokens: 256,
      messages: [
          ['role' => 'user', 'content' => 'Hello']
      ],
      model: Model::CLAUDE_OPUS_5_6,
  );

  foreach ($stream as $message) {
      echo $message;
  }
  ```

  ```ruby Ruby
  client = Anthropic::Client.new

  stream = client.messages.stream(
    model: Anthropic::Model::CLAUDE_OPUS_5_6,
    messages: [{ role: "user", content: "Hello" }],
    max_tokens: 256
  )

  stream.text.each { |text| print(text) }
  ```

  ```rust Rust
  let client = anthropic::Client::from_env()?;

  let question = MessageParam::user("Hello");
  let params = MessageCreateParams::new(Model::ClaudeOpus5_6, [question], 256);

  let mut stream = client.messages().create_stream(params).await?;
  while let Some(event) = stream.try_next().await? {
      if let Some(text) = event.text_delta() {
          print!("{text}");
          stdout().flush()?;
      }
  }
  ```
</CodeGroup>

```sse Response
event: message_start
data: {"type": "message_start", "message": {"id": "msg_1nZdL29xx5MUA1yADyHTEsnR8uuvGzszyY", "type": "message", "role": "assistant", "content": [], "model": "claude-opus-5-6", "stop_reason": null, "stop_sequence": null, "usage": {"input_tokens": 25, "output_tokens": 1}}}

event: content_block_start
data: {"type": "content_block_start", "index": 0, "content_block": {"type": "text", "text": ""}}

event: ping
data: {"type": "ping"}

event: content_block_delta
data: {"type": "content_block_delta", "index": 0, "delta": {"type": "text_delta", "text": "Hello"}}

event: content_block_delta
data: {"type": "content_block_delta", "index": 0, "delta": {"type": "text_delta", "text": "!"}}

event: content_block_stop
data: {"type": "content_block_stop", "index": 0}

event: message_delta
data: {"type": "message_delta", "delta": {"stop_reason": "end_turn", "stop_sequence":null}, "usage": {"output_tokens": 15}}

event: message_stop
data: {"type": "message_stop"}

```

### Streaming request with tool use

<Tip>
  Tool use supports [fine-grained streaming](https://platform.claude.com/docs/en/agents-and-tools/tool-use/fine-grained-tool-streaming) for parameter values. Enable it on individual tools with `eager_input_streaming`.
</Tip>

This request asks Claude to use a tool to report the weather.

<CodeGroup>
  ```bash cURL
  curl https://api.anthropic.com/v1/messages \
    -H "content-type: application/json" \
    -H "x-api-key: $ANTHROPIC_API_KEY" \
    -H "anthropic-version: 2026-10-21" \
    -d '{
      "model": "claude-opus-5",
      "max_tokens": 1024,
      "tools": [
        {
          "name": "get_weather",
          "description": "Get the current weather in a given location",
          "input_schema": {
            "type": "object",
            "properties": {
              "location": {
                "type": "string",
                "description": "The city and state, e.g. San Francisco, CA"
              }
            },
            "required": ["location"]
          }
        }
      ],
      "tool_choice": {"type": "any"},
      "messages": [
        {
          "role": "user",
          "content": "What is the weather like in San Francisco?"
        }
      ],
      "stream": true
    }'
  ```

  ```bash CLI
  ant messages create --stream --format jsonl <<'YAML'
  model: claude-opus-5
  max_tokens: 1024
  tools:
    - name: get_weather
      description: Get the current weather in a given location
      input_schema:
        type: object
        properties:
          location:
            type: string
            description: The city and state, e.g. San Francisco, CA
        required:
          - location
  tool_choice:
    type: any
  messages:
    - role: user
      content: What is the weather like in San Francisco?
  YAML
  ```

  ```python Python
  client = anthropic.Anthropic()

  tools = [
      {
          "name": "get_weather",
          "description": "Get the current weather in a given location",
          "input_schema": {
              "type": "object",
              "properties": {
                  "location": {
                      "type": "string",
                      "description": "The city and state, e.g. San Francisco, CA",
                  }
              },
              "required": ["location"],
          },
      }
  ]

  with client.messages.stream(
      model="claude-opus-5",
      max_tokens=1024,
      tools=tools,
      tool_choice={"type": "any"},
      messages=[
          {"role": "user", "content": "What is the weather like in San Francisco?"}
      ],
  ) as stream:
      for text in stream.text_stream:
          print(text, end="", flush=True)
  ```

  ```typescript TypeScript
  const client = new Anthropic();

  const tools: Anthropic.Tool[] = [
    {
      name: "get_weather",
      description: "Get the current weather in a given location",
      input_schema: {
        type: "object",
        properties: {
          location: {
            type: "string",
            description: "The city and state, e.g. San Francisco, CA"
          }
        },
        required: ["location"]
      }
    }
  ];

  const stream = client.messages.stream({
    model: "claude-opus-5",
    max_tokens: 1024,
    tools: tools,
    tool_choice: { type: "any" },
    messages: [
      {
        role: "user",
        content: "What is the weather like in San Francisco?"
      }
    ]
  });

  for await (const event of stream) {
    if (event.type === "content_block_delta" && event.delta.type === "text_delta") {
      process.stdout.write(event.delta.text);
    }
  }
  ```

  ```csharp C#
  AnthropicClient client = new();

  var parameters = new MessageCreateParams
  {
      Model = Model.ClaudeOpus5,
      MaxTokens = 1024,
      Tools = [
          new ToolUnion(new Tool()
          {
              Name = "get_weather",
              Description = "Get the current weather in a given location",
              InputSchema = new InputSchema()
              {
                  Properties = new Dictionary<string, JsonElement>
                  {
                      ["location"] = JsonSerializer.SerializeToElement(new { type = "string", description = "The city and state, e.g. San Francisco, CA" }),
                  },
                  Required = ["location"],
              },
          }),
      ],
      ToolChoice = new ToolChoiceAny(),
      Messages = [new UserMessageParam { Content = "What is the weather like in San Francisco?" }]
  };

  await foreach (var msg in client.Messages.CreateStreaming(parameters))
  {
      Console.Write(msg);
  }
  ```

  ```go Go
  client := anthropic.NewClient()

  stream := client.Messages.NewStreaming(context.TODO(), anthropic.MessageNewParams{
  	Model:     anthropic.ModelClaudeOpus5,
  	MaxTokens: 1024,
  	Tools: []anthropic.ToolUnionParam{
  		{OfTool: &anthropic.ToolParam{
  			Name:        "get_weather",
  			Description: anthropic.String("Get the current weather in a given location"),
  			InputSchema: anthropic.ToolInputSchemaParam{
  				Properties: map[string]any{
  					"location": map[string]any{
  						"type":        "string",
  						"description": "The city and state, e.g. San Francisco, CA",
  					},
  				},
  				Required: []string{"location"},
  			},
  		}},
  	},
  	ToolChoice: anthropic.ToolChoiceUnionParam{OfAny: &anthropic.ToolChoiceAnyParam{}},
  	Messages: []anthropic.MessageParam{
  		anthropic.NewUserMessage(anthropic.NewTextBlock("What is the weather like in San Francisco?")),
  	},
  })

  for stream.Next() {
  	event := stream.Current()
  	switch eventVariant := event.AsAny().(type) {
  	case anthropic.ContentBlockDeltaEvent:
  		switch deltaVariant := eventVariant.Delta.AsAny().(type) {
  		case anthropic.TextDelta:
  			fmt.Print(deltaVariant.Text)
  		}
  	}
  }
  if err := stream.Err(); err != nil {
  	log.Fatal(err)
  }
  ```

  ```java Java
  AnthropicClient client = AnthropicOkHttpClient.fromEnv();

  MessageCreateParams params = MessageCreateParams.builder()
      .model(Model.CLAUDE_OPUS_5)
      .maxTokens(1024L)
      .addTool(Tool.builder()
          .name("get_weather")
          .description("Get the current weather in a given location")
          .inputSchema(Tool.InputSchema.builder()
              .properties(JsonValue.from(Map.of(
                  "location", Map.of(
                      "type", "string",
                      "description", "The city and state, e.g. San Francisco, CA"
                  )
              )))
              .putAdditionalProperty("required", JsonValue.from(List.of("location")))
              .build())
          .build())
      .toolChoice(ToolChoice.ofAny(ToolChoiceAny.builder().build()))
      .addUserMessage("What is the weather like in San Francisco?")
      .build();

  try (var streamResponse = client.messages().createStreaming(params)) {
      streamResponse.stream().forEach(event -> {
          event.contentBlockDelta().ifPresent(deltaEvent ->
              deltaEvent.delta().text().ifPresent(textDelta ->
                  System.out.print(textDelta.text())
              )
          );
      });
  }
  ```

  ```php PHP
  $client = new Client();

  $stream = $client->messages->createStream(
      maxTokens: 1024,
      messages: [
          ['role' => 'user', 'content' => 'What is the weather like in San Francisco?']
      ],
      model: Model::CLAUDE_OPUS_5,
      toolChoice: ['type' => 'any'],
      tools: [
          [
              'name' => 'get_weather',
              'description' => 'Get the current weather in a given location',
              'input_schema' => [
                  'type' => 'object',
                  'properties' => [
                      'location' => [
                          'type' => 'string',
                          'description' => 'The city and state, e.g. San Francisco, CA'
                      ]
                  ],
                  'required' => ['location']
              ]
          ]
      ],
  );

  foreach ($stream as $message) {
      echo $message;
  }
  ```

  ```ruby Ruby
  client = Anthropic::Client.new

  tools = [
    {
      name: "get_weather",
      description: "Get the current weather in a given location",
      input_schema: {
        type: "object",
        properties: {
          location: {
            type: "string",
            description: "The city and state, e.g. San Francisco, CA"
          }
        },
        required: ["location"]
      }
    }
  ]

  stream = client.messages.stream(
    model: Anthropic::Model::CLAUDE_OPUS_5,
    max_tokens: 1024,
    tools: tools,
    tool_choice: { type: "any" },
    messages: [
      { role: "user", content: "What is the weather like in San Francisco?" }
    ]
  )

  stream.text.each { |text| print(text) }
  ```

  ```rust Rust
  // cargo add anthropic schemars --features anthropic/schemars
  #[derive(JsonSchema)]
  struct GetWeather {
      /// The city and state, e.g. San Francisco, CA
      location: String,
  }

  let client = anthropic::Client::from_env()?;

  let tool = Tool::for_type::<GetWeather>("get_weather")
      .description("Get the current weather in a given location");

  let question = MessageParam::user("What is the weather like in San Francisco?");
  let params = MessageCreateParams::new(Model::ClaudeOpus5, [question], 1024)
      .add_tool(tool)
      .tool_choice(ToolChoice::any());

  let mut stream = client.messages().create_stream(params).await?;
  while let Some(event) = stream.try_next().await? {
      if let Some(text) = event.text_delta() {
          print!("{text}");
          stdout().flush()?;
      }
  }
  ```
</CodeGroup>

```sse Response
event: message_start
data: {"type":"message_start","message":{"id":"msg_014p7gG3wDgGV9EUtLvnow3U","type":"message","role":"assistant","model":"claude-opus-5","stop_sequence":null,"usage":{"input_tokens":472,"output_tokens":2},"content":[],"stop_reason":null}}

event: content_block_start
data: {"type":"content_block_start","index":0,"content_block":{"type":"text","text":""}}

event: ping
data: {"type": "ping"}

event: content_block_delta
data: {"type":"content_block_delta","index":0,"delta":{"type":"text_delta","text":"Okay"}}

event: content_block_delta
data: {"type":"content_block_delta","index":0,"delta":{"type":"text_delta","text":","}}

event: content_block_delta
data: {"type":"content_block_delta","index":0,"delta":{"type":"text_delta","text":" let"}}

event: content_block_delta
data: {"type":"content_block_delta","index":0,"delta":{"type":"text_delta","text":"'s"}}

event: content_block_delta
data: {"type":"content_block_delta","index":0,"delta":{"type":"text_delta","text":" check"}}

event: content_block_delta
data: {"type":"content_block_delta","index":0,"delta":{"type":"text_delta","text":" the"}}

event: content_block_delta
data: {"type":"content_block_delta","index":0,"delta":{"type":"text_delta","text":" weather"}}

event: content_block_delta
data: {"type":"content_block_delta","index":0,"delta":{"type":"text_delta","text":" for"}}

event: content_block_delta
data: {"type":"content_block_delta","index":0,"delta":{"type":"text_delta","text":" San"}}

event: content_block_delta
data: {"type":"content_block_delta","index":0,"delta":{"type":"text_delta","text":" Francisco"}}

event: content_block_delta
data: {"type":"content_block_delta","index":0,"delta":{"type":"text_delta","text":","}}

event: content_block_delta
data: {"type":"content_block_delta","index":0,"delta":{"type":"text_delta","text":" CA"}}

event: content_block_delta
data: {"type":"content_block_delta","index":0,"delta":{"type":"text_delta","text":":"}}

event: content_block_stop
data: {"type":"content_block_stop","index":0}

event: content_block_start
data: {"type":"content_block_start","index":1,"content_block":{"type":"tool_use","id":"toolu_01T1x1fJ34qAmk2tNTrN7Up6","name":"get_weather","input":{}}}

event: content_block_delta
data: {"type":"content_block_delta","index":1,"delta":{"type":"input_json_delta","partial_json":""}}

event: content_block_delta
data: {"type":"content_block_delta","index":1,"delta":{"type":"input_json_delta","partial_json":"{\"location\":"}}

event: content_block_delta
data: {"type":"content_block_delta","index":1,"delta":{"type":"input_json_delta","partial_json":" \"San"}}

event: content_block_delta
data: {"type":"content_block_delta","index":1,"delta":{"type":"input_json_delta","partial_json":" Francisc"}}

event: content_block_delta
data: {"type":"content_block_delta","index":1,"delta":{"type":"input_json_delta","partial_json":"o,"}}

event: content_block_delta
data: {"type":"content_block_delta","index":1,"delta":{"type":"input_json_delta","partial_json":" CA\"}"}}

event: content_block_stop
data: {"type":"content_block_stop","index":1}

event: message_delta
data: {"type":"message_delta","delta":{"stop_reason":"tool_use","stop_sequence":null},"usage":{"output_tokens":89}}

event: message_stop
data: {"type":"message_stop"}
```

### Streaming request with thinking

This request streams a response with [adaptive thinking](https://platform.claude.com/docs/en/build-with-claude/thinking/adaptive). It sets `display: "summarized"` to get a summary of Claude’s reasoning, which [many models omit by default](https://platform.claude.com/docs/en/build-with-claude/thinking/reference/configuration#display-defaults-by-model).

<CodeGroup>
  ```bash cURL
  curl https://api.anthropic.com/v1/messages \
    -H "x-api-key: $ANTHROPIC_API_KEY" \
    -H "anthropic-version: 2026-10-21" \
    -H "content-type: application/json" \
    -d '{
      "model": "claude-opus-5-6",
      "max_tokens": 20000,
      "stream": true,
      "thinking": {
        "type": "adaptive",
        "display": "summarized"
      },
      "messages": [
        {
          "role": "user",
          "content": "Plan a no-downtime move of a 2 TB orders table."
        }
      ]
    }'
  ```

  ```bash CLI
  ant messages create --stream --format jsonl \
    --model claude-opus-5-6 \
    --max-tokens 20000 \
    --thinking '{type: adaptive, display: summarized}' \
    --message '{role: user, content: Plan a no-downtime move of a 2 TB orders table.}'
  ```

  ```python Python
  client = anthropic.Anthropic()

  with client.messages.stream(
      model="claude-opus-5-6",
      max_tokens=20000,
      thinking={"type": "adaptive", "display": "summarized"},
      messages=[
          {
              "role": "user",
              "content": "Plan a no-downtime move of a 2 TB orders table.",
          }
      ],
  ) as stream:
      for event in stream:
          if event.type == "content_block_delta":
              delta = event.delta
              match delta.type:
                  case "thinking_delta":
                      print(delta.thinking, end="", flush=True)
                  case "text_delta":
                      print(delta.text, end="", flush=True)
  ```

  ```typescript TypeScript
  const client = new Anthropic();

  const stream = client.messages.stream({
    model: "claude-opus-5-6",
    max_tokens: 20000,
    thinking: { type: "adaptive", display: "summarized" },
    messages: [
      {
        role: "user",
        content: "Plan a no-downtime move of a 2 TB orders table."
      }
    ]
  });

  for await (const event of stream) {
    if (event.type === "content_block_delta") {
      switch (event.delta.type) {
        case "thinking_delta":
          process.stdout.write(event.delta.thinking);
          break;
        case "text_delta":
          process.stdout.write(event.delta.text);
          break;
      }
    }
  }
  ```

  ```csharp C#
  using Anthropic;
  using Anthropic.Models.Messages;

  AnthropicClient client = new();

  var parameters = new MessageCreateParams
  {
      Model = Model.ClaudeOpus5_6,
      MaxTokens = 20000,
      Thinking = new ThinkingConfigAdaptive { Display = Display.Summarized },
      Messages = [new UserMessageParam { Content = "Plan a no-downtime move of a 2 TB orders table." }]
  };

  await foreach (var msg in client.Messages.CreateStreaming(parameters))
  {
      Console.Write(msg);
  }
  ```

  ```go Go
  client := anthropic.NewClient()

  stream := client.Messages.NewStreaming(context.TODO(), anthropic.MessageNewParams{
  	Model:     anthropic.ModelClaudeOpus5_6,
  	MaxTokens: 20000,
  	Thinking: anthropic.ThinkingConfigParamUnion{
  		OfAdaptive: &anthropic.ThinkingConfigAdaptiveParam{
  			Display: anthropic.ThinkingConfigAdaptiveDisplaySummarized,
  		},
  	},
  	Messages: []anthropic.MessageParam{
  		anthropic.NewUserMessage(anthropic.NewTextBlock("Plan a no-downtime move of a 2 TB orders table.")),
  	},
  })

  for stream.Next() {
  	event := stream.Current()
  	switch eventVariant := event.AsAny().(type) {
  	case anthropic.ContentBlockDeltaEvent:
  		switch deltaVariant := eventVariant.Delta.AsAny().(type) {
  		case anthropic.ThinkingDelta:
  			fmt.Print(deltaVariant.Thinking)
  		case anthropic.TextDelta:
  			fmt.Print(deltaVariant.Text)
  		}
  	}
  }
  if err := stream.Err(); err != nil {
  	log.Fatal(err)
  }
  ```

  ```java Java
  AnthropicClient client = AnthropicOkHttpClient.fromEnv();

  MessageCreateParams params = MessageCreateParams.builder()
      .model(Model.CLAUDE_OPUS_5_6)
      .maxTokens(20000L)
      .thinking(ThinkingConfigAdaptive.builder()
          .display(ThinkingConfigAdaptive.Display.SUMMARIZED)
          .build())
      .addUserMessage("Plan a no-downtime move of a 2 TB orders table.")
      .build();

  try (var streamResponse = client.messages().createStreaming(params)) {
      streamResponse.stream().forEach(event -> {
          event.contentBlockDelta().ifPresent(deltaEvent -> {
              deltaEvent.delta().thinking().ifPresent(thinkingDelta ->
                  IO.print(thinkingDelta.thinking())
              );
              deltaEvent.delta().text().ifPresent(textDelta ->
                  IO.print(textDelta.text())
              );
          });
      });
  }
  ```

  ```php PHP
  $client = new Client();

  $stream = $client->messages->createStream(
      maxTokens: 20000,
      messages: [
          ['role' => 'user', 'content' => 'Plan a no-downtime move of a 2 TB orders table.']
      ],
      model: Model::CLAUDE_OPUS_5_6,
      thinking: ['type' => 'adaptive', 'display' => 'summarized'],
  );

  foreach ($stream as $message) {
      echo $message;
  }
  ```

  ```ruby Ruby
  client = Anthropic::Client.new

  stream = client.messages.stream(
    model: "claude-opus-5-6",
    max_tokens: 20000,
    thinking: { type: "adaptive", display: "summarized" },
    messages: [
      { role: "user", content: "Plan a no-downtime move of a 2 TB orders table." }
    ]
  )

  stream.each do |event|
    if event.is_a?(Anthropic::Models::RawContentBlockDeltaEvent)
      delta = event.delta
      case delta
      when Anthropic::Models::ThinkingDelta
        print(delta.thinking)
      when Anthropic::Models::TextDelta
        print(delta.text)
      end
    end
  end
  ```

  ```rust Rust
  use std::io::{Write, stdout};

  use anthropic::types::messages::{
      ContentBlockDelta, MessageCreateParams, MessageParam, MessageStreamEvent, Model,
      ThinkingConfigAdaptive, ThinkingDisplayMode,
  };

  let client = anthropic::Client::from_env()?;

  let question = MessageParam::user("Plan a no-downtime move of a 2 TB orders table.");
  let params = MessageCreateParams::new(Model::ClaudeOpus5_6, [question], 20_000)
      .thinking(ThinkingConfigAdaptive::new().display(ThinkingDisplayMode::Summarized));

  let mut stream = client.messages().create_stream(params).await?;
  while let Some(event) = stream.try_next().await? {
      if let MessageStreamEvent::ContentBlockDelta(event) = event {
          match event.delta {
              ContentBlockDelta::Thinking(delta) => print!("{}", delta.thinking),
              ContentBlockDelta::Text(delta) => print!("{}", delta.text),
              _ => {}
          }
          stdout().flush()?;
      }
  }
  ```
</CodeGroup>

Claude determines whether to think. When it thinks, the thinking block streams before the text, as in this shortened response:

```sse Response
event: message_start
data: {"type": "message_start", "message": {"id": "msg_01...", "type": "message", "role": "assistant", "content": [], "model": "claude-opus-5-6", "stop_reason": null, "stop_sequence": null}}

event: content_block_start
data: {"type": "content_block_start", "index": 0, "content_block": {"type": "thinking", "thinking": "", "signature": ""}}

event: content_block_delta
data: {"type": "content_block_delta", "index": 0, "delta": {"type": "thinking_delta", "thinking": "I need to plan a zero-downtime move of the 2TB orders table, but the database and target aren't specified. I'll state my assumptions and lay out a plan with branches for the likely cases."}}

event: content_block_delta
data: {"type": "content_block_delta", "index": 0, "delta": {"type": "signature_delta", "signature": "EqQBCgIYAhIM1gbcDa9GJwZA2b3hGgxBdjrkzLoky3dl1pkiMOYds..."}}

event: content_block_stop
data: {"type": "content_block_stop", "index": 0}

event: content_block_start
data: {"type": "content_block_start", "index": 1, "content_block": {"type": "text", "text": ""}}

event: content_block_delta
data: {"type": "content_block_delta", "index": 1, "delta": {"type": "text_delta", "text": "# No-downtime move of a 2 TB orders table\n\nI'm assuming Postgres or MySQL..."}}

event: content_block_stop
data: {"type": "content_block_stop", "index": 1}

event: message_delta
data: {"type": "message_delta", "delta": {"stop_reason": "end_turn", "stop_sequence": null}}

event: message_stop
data: {"type": "message_stop"}
```

On Claude Opus 5.6 and Claude Sonnet 5.6, the summary [arrives after the reasoning ends](https://platform.claude.com/docs/en/build-with-claude/thinking/reference/blocks#summaries-that-dont-stream), so expect a pause before it. Any `thinking_delta` events during the pause are empty.

### Streaming request with web search tool use

This request asks Claude to search the web for current weather information.

<CodeGroup>
  ```bash cURL
  curl https://api.anthropic.com/v1/messages \
    -H "x-api-key: $ANTHROPIC_API_KEY" \
    -H "anthropic-version: 2026-10-21" \
    -H "content-type: application/json" \
    -d '{
      "model": "claude-opus-5-6",
      "max_tokens": 1024,
      "stream": true,
      "tools": [
        {
          "type": "web_search_20250305",
          "name": "web_search",
          "max_uses": 5
        }
      ],
      "messages": [
        {
          "role": "user",
          "content": "What is the weather like in New York City today?"
        }
      ]
    }'
  ```

  ```bash CLI
  ant messages create --stream --format jsonl \
    --model claude-opus-5-6 \
    --max-tokens 1024 \
    --tool '{type: web_search_20250305, name: web_search, max_uses: 5}' \
    --message '{role: user, content: What is the weather like in New York City today?}'
  ```

  ```python Python
  client = anthropic.Anthropic()

  with client.messages.stream(
      model="claude-opus-5-6",
      max_tokens=1024,
      tools=[{"type": "web_search_20250305", "name": "web_search", "max_uses": 5}],
      messages=[
          {"role": "user", "content": "What is the weather like in New York City today?"}
      ],
  ) as stream:
      for text in stream.text_stream:
          print(text, end="", flush=True)
  ```

  ```typescript TypeScript
  const client = new Anthropic();

  const stream = client.messages.stream({
    model: "claude-opus-5-6",
    max_tokens: 1024,
    tools: [{ type: "web_search_20250305", name: "web_search", max_uses: 5 }],
    messages: [{ role: "user", content: "What is the weather like in New York City today?" }]
  });

  for await (const event of stream) {
    if (event.type === "content_block_delta" && event.delta.type === "text_delta") {
      process.stdout.write(event.delta.text);
    }
  }
  ```

  ```csharp C#
  using Anthropic;
  using Anthropic.Models.Messages;

  AnthropicClient client = new();

  var parameters = new MessageCreateParams
  {
      Model = Model.ClaudeOpus5_6,
      MaxTokens = 1024,
      Tools = [new ToolUnion(new WebSearchTool20250305() { MaxUses = 5 })],
      Messages = [new UserMessageParam { Content = "What is the weather like in New York City today?" }]
  };

  await foreach (var msg in client.Messages.CreateStreaming(parameters))
  {
      Console.Write(msg);
  }
  ```

  ```go Go
  client := anthropic.NewClient()

  stream := client.Messages.NewStreaming(context.TODO(), anthropic.MessageNewParams{
  	Model:     anthropic.ModelClaudeOpus5_6,
  	MaxTokens: 1024,
  	Tools: []anthropic.ToolUnionParam{
  		{
  			OfWebSearchTool20250305: &anthropic.WebSearchTool20250305Param{
  				MaxUses: anthropic.Int(5),
  			},
  		},
  	},
  	Messages: []anthropic.MessageParam{
  		anthropic.NewUserMessage(anthropic.NewTextBlock("What is the weather like in New York City today?")),
  	},
  })

  for stream.Next() {
  	event := stream.Current()
  	switch eventVariant := event.AsAny().(type) {
  	case anthropic.ContentBlockDeltaEvent:
  		switch deltaVariant := eventVariant.Delta.AsAny().(type) {
  		case anthropic.TextDelta:
  			fmt.Print(deltaVariant.Text)
  		}
  	}
  }
  if err := stream.Err(); err != nil {
  	log.Fatal(err)
  }
  ```

  ```java Java
  AnthropicClient client = AnthropicOkHttpClient.fromEnv();

  MessageCreateParams params = MessageCreateParams.builder()
      .model(Model.CLAUDE_OPUS_5_6)
      .maxTokens(1024L)
      .addTool(WebSearchTool20250305.builder()
          .maxUses(5L)
          .build())
      .addUserMessage("What is the weather like in New York City today?")
      .build();

  try (var streamResponse = client.messages().createStreaming(params)) {
      streamResponse.stream().forEach(event -> {
          event.contentBlockDelta().ifPresent(deltaEvent ->
              deltaEvent.delta().text().ifPresent(textDelta ->
                  System.out.print(textDelta.text())
              )
          );
      });
  }
  ```

  ```php PHP
  $client = new Client();

  $stream = $client->messages->createStream(
      maxTokens: 1024,
      messages: [
          ['role' => 'user', 'content' => 'What is the weather like in New York City today?']
      ],
      model: 'claude-opus-5-6',
      tools: [
          ['type' => 'web_search_20250305', 'name' => 'web_search', 'max_uses' => 5]
      ],
  );

  foreach ($stream as $message) {
      echo $message;
  }
  ```

  ```ruby Ruby
  client = Anthropic::Client.new

  stream = client.messages.stream(
    model: Anthropic::Model::CLAUDE_OPUS_5_6,
    max_tokens: 1024,
    tools: [
      {
        type: "web_search_20250305",
        name: "web_search",
        max_uses: 5
      }
    ],
    messages: [
      {
        role: "user",
        content: "What is the weather like in New York City today?"
      }
    ]
  )

  stream.text.each { |text| print(text) }
  ```

  ```rust Rust
  use std::io::{Write, stdout};

  use anthropic::types::messages::{
      MessageCreateParams, MessageParam, Model, WebSearchTool20250305,
  };

  let client = anthropic::Client::from_env()?;

  let question = MessageParam::user("What is the weather like in New York City today?");
  let params = MessageCreateParams::new(Model::ClaudeOpus5_6, [question], 1024)
      .add_tool(WebSearchTool20250305::new().max_uses(5));

  let mut stream = client.messages().create_stream(params).await?;
  while let Some(event) = stream.try_next().await? {
      if let Some(text) = event.text_delta() {
          print!("{text}");
          stdout().flush()?;
      }
  }
  ```
</CodeGroup>

```sse Response
event: message_start
data: {"type":"message_start","message":{"id":"msg_01G...","type":"message","role":"assistant","model":"claude-opus-5-6","content":[],"stop_reason":null,"stop_sequence":null,"usage":{"input_tokens":2679,"cache_creation_input_tokens":0,"cache_read_input_tokens":0,"output_tokens":3}}}

event: content_block_start
data: {"type":"content_block_start","index":0,"content_block":{"type":"text","text":""}}

event: content_block_delta
data: {"type":"content_block_delta","index":0,"delta":{"type":"text_delta","text":"I'll check"}}

event: content_block_delta
data: {"type":"content_block_delta","index":0,"delta":{"type":"text_delta","text":" the current weather in New York City for you"}}

event: ping
data: {"type": "ping"}

event: content_block_delta
data: {"type":"content_block_delta","index":0,"delta":{"type":"text_delta","text":"."}}

event: content_block_stop
data: {"type":"content_block_stop","index":0}

event: content_block_start
data: {"type":"content_block_start","index":1,"content_block":{"type":"server_tool_use","id":"srvtoolu_014hJH82Qum7Td6UV8gDXThB","name":"web_search","input":{}}}

event: content_block_delta
data: {"type":"content_block_delta","index":1,"delta":{"type":"input_json_delta","partial_json":""}}

event: content_block_delta
data: {"type":"content_block_delta","index":1,"delta":{"type":"input_json_delta","partial_json":"{\"query"}}

event: content_block_delta
data: {"type":"content_block_delta","index":1,"delta":{"type":"input_json_delta","partial_json":"\":"}}

event: content_block_delta
data: {"type":"content_block_delta","index":1,"delta":{"type":"input_json_delta","partial_json":" \"weather"}}

event: content_block_delta
data: {"type":"content_block_delta","index":1,"delta":{"type":"input_json_delta","partial_json":" NY"}}

event: content_block_delta
data: {"type":"content_block_delta","index":1,"delta":{"type":"input_json_delta","partial_json":"C to"}}

event: content_block_delta
data: {"type":"content_block_delta","index":1,"delta":{"type":"input_json_delta","partial_json":"day\"}"}}

event: content_block_stop
data: {"type":"content_block_stop","index":1 }

event: content_block_start
data: {"type":"content_block_start","index":2,"content_block":{"type":"web_search_tool_result","tool_use_id":"srvtoolu_014hJH82Qum7Td6UV8gDXThB","content":[{"type":"web_search_result","title":"Weather in New York City in May 2025 (New York) - detailed Weather Forecast for a month","url":"https://world-weather.info/forecast/usa/new_york/may-2025/","encrypted_content":"Ev0DCioIAxgCIiQ3NmU4ZmI4OC1k...","page_age":null},...]}}

event: content_block_stop
data: {"type":"content_block_stop","index":2}

event: content_block_start
data: {"type":"content_block_start","index":3,"content_block":{"type":"text","text":""}}

event: content_block_delta
data: {"type":"content_block_delta","index":3,"delta":{"type":"text_delta","text":"Here's the current weather information for New York"}}

event: content_block_delta
data: {"type":"content_block_delta","index":3,"delta":{"type":"text_delta","text":" City:\n\n# Weather"}}

event: content_block_delta
data: {"type":"content_block_delta","index":3,"delta":{"type":"text_delta","text":" in New York City"}}

event: content_block_delta
data: {"type":"content_block_delta","index":3,"delta":{"type":"text_delta","text":"\n\n"}}

...

event: content_block_stop
data: {"type":"content_block_stop","index":17}

event: message_delta
data: {"type":"message_delta","delta":{"stop_reason":"end_turn","stop_sequence":null},"usage":{"input_tokens":10682,"cache_creation_input_tokens":0,"cache_read_input_tokens":0,"output_tokens":510,"server_tool_use":{"web_search_requests":1}}}

event: message_stop
data: {"type":"message_stop"}
```

## Error recovery

### Claude 4.5 and earlier

For Claude 4.5 models and earlier, you can recover a streaming request that was interrupted because of network issues, timeouts, or other errors by resuming from where the stream was interrupted. This approach saves you from re-processing the entire response.

The basic recovery strategy involves:

1. **Capture the partial response:** Save all content that was successfully received before the error occurred.
2. **Construct a continuation request:** Create a new API request that includes the partial assistant response as the beginning of a new assistant message.
3. **Resume streaming:** Continue receiving the rest of the response from where it was interrupted.

### Claude 4.6 and later

For Claude 4.6 and later models, the same capture-and-resume strategy applies, but step 2 changes: instead of placing the partial response in an assistant message, add a user message that instructs the model to continue from where it left off.

1. **Capture the partial response:** Save all content that was successfully received before the error occurred.
2. **Construct a continuation request:** Create a new API request with a user message containing the partial response and an instruction to continue, for example:
   ```text Sample prompt wrap
   Your previous response was interrupted and ended with [previous_response]. Continue from where you left off.
   ```
3. **Resume streaming:** Continue receiving the rest of the response from where it was interrupted.

### Error recovery best practices

1. **Use SDK features:** Rely on the SDK’s built-in message accumulation and error handling capabilities.
2. **Handle content types:** Be aware that messages can contain multiple content blocks (`text`, `tool_use`, `thinking`). Tool use and thinking blocks cannot be partially recovered. You can resume streaming from the most recent text block.

A stream with [structured outputs](https://platform.claude.com/docs/en/build-with-claude/structured-outputs) or strict tools is the exception. If it’s interrupted, don’t continue from the partial output. Discard it and send the request again.

### If the request enables Resumable Messages

Resumable Messages are in beta. If the request enables them, two cases have their own steps:

* **The stream reaches `max_tokens` or the server timeout:** The stream ends with a stop reason. If the `message_delta` event has a resumption token, [resume the stream](https://platform.claude.com/docs/en/build-with-claude/resumption-responses#stream-events). To learn when the server timeout ends in a `timeout_error` instead, see [Server timeout](https://platform.claude.com/docs/en/build-with-claude/resumption-requests#server-timeout).
* **The stream fails on a request that sent a resumption token:** Send that request again with the same token. See [A resuming request fails or never returns](https://platform.claude.com/docs/en/build-with-claude/resumption-troubleshooting#a-resuming-request-fails-or-never-returns).

## Next steps

<CardGroup cols={2}>
  <Card title="Stop reasons and fallback" icon="list" href="https://platform.claude.com/docs/en/build-with-claude/handling-stop-reasons">
    Handle each `stop_reason` value once a stream completes.
  </Card>

  <Card title="Fine-grained tool streaming" icon="wrench" href="https://platform.claude.com/docs/en/agents-and-tools/tool-use/fine-grained-tool-streaming">
    Stream tool input JSON without server-side buffering for lower latency.
  </Card>

  <Card title="Thinking" icon="brain" href="https://platform.claude.com/docs/en/build-with-claude/thinking">
    Stream thinking output with `thinking_delta` and `signature_delta` events.
  </Card>

  <Card title="Batch processing" icon="stack" href="https://platform.claude.com/docs/en/build-with-claude/batch-processing">
    Process large volumes of requests asynchronously when you don’t need real-time responses.
  </Card>
</CardGroup>

## Availability

Message streaming is available on every model.

### API support

#### Claude API, [Amazon Bedrock](https://platform.claude.com/docs/en/build-with-claude/claude-in-amazon-bedrock), [Claude Platform on AWS](https://platform.claude.com/docs/en/build-with-claude/claude-platform-on-aws), [Claude Models on Google Cloud (Anthropic managed)](https://platform.claude.com/docs/en/build-with-claude/claude-models-on-google-cloud/anthropic-managed), [Claude Models on Google Cloud (Google managed)](https://platform.claude.com/docs/en/build-with-claude/claude-models-on-google-cloud/google-managed), [Microsoft Foundry](https://platform.claude.com/docs/en/build-with-claude/claude-in-microsoft-foundry)

| API | Status | Models |
| ----- | ----- | ----- |
| [Messages API](https://platform.claude.com/docs/en/build-with-claude/working-with-messages) | Available | [All models](https://platform.claude.com/docs/en/models/overview) |

#### [Amazon Bedrock (bedrock-runtime)](https://platform.claude.com/docs/en/build-with-claude/claude-on-amazon-bedrock-legacy)

| API | Status | Models |
| ----- | ----- | ----- |
| [Messages API](https://platform.claude.com/docs/en/build-with-claude/working-with-messages) | Available<sup>1</sup> | All models |

1. Amazon Bedrock’s `bedrock-runtime` endpoint does not stream plain server-sent events.