---
title: Task budgets
url: https://platform.claude.com/docs/en/build-with-claude/task-budgets
description: Give Claude an advisory token budget for the full agentic loop to help the model self-regulate on long agentic tasks.
featureMetadata:
  status: beta
  betaHeader: task-budgets-2026-03-13
  supportedModels:
    - claude-fable-5-2
    - claude-mythos-5-2
    - claude-fable-5-1
    - claude-mythos-5-1
    - claude-fable-5
    - claude-mythos-5
    - claude-mythos-preview
    - claude-opus-5-6
    - claude-opus-5-5
    - claude-opus-5
    - claude-sonnet-5-6
    - claude-sonnet-5-5
    - claude-haiku-5-5
    - claude-opus-4-8
    - claude-opus-4-7
  supportedPlatforms:
    Claude API: beta
    Claude Platform on AWS: beta
    Claude Models on Google Cloud (Anthropic managed): beta
    Claude Models on Google Cloud (Google managed): beta
    Microsoft Foundry: beta
---

Task budgets let you tell Claude how many tokens it has for a full agentic loop, including thinking, tool calls, tool results, and output. The model receives a running countdown and uses it to prioritize work and finish gracefully as the budget is consumed.

## When to use task budgets

Task budgets work best for agentic workflows where Claude makes multiple tool calls and decisions before finalizing its output to await the next human response. Use them when:

* You want Claude to self-regulate token spend on long-horizon tasks.
* You have a predictable per-task cost or latency ceiling to enforce.
* You want the model to finish gracefully (summarize findings, report progress) as it approaches the budget rather than cutting off mid-action.

Task budgets complement the [effort parameter](https://platform.claude.com/docs/en/build-with-claude/effort): effort controls how thoroughly Claude reasons about each step, whereas task budgets cap the total work Claude can do across an agentic loop.

## Setting a task budget

Add `task_budget` to `output_config` and include the beta header:

<CodeGroup>
  ```bash cURL
  curl https://api.anthropic.com/v1/messages \
    -N \
    -H "x-api-key: $ANTHROPIC_API_KEY" \
    -H "anthropic-version: 2026-10-21" \
    -H "anthropic-beta: task-budgets-2026-03-13" \
    -H "content-type: application/json" \
    -d '{
      "model": "claude-opus-5-6",
      "max_tokens": 128000,
      "stream": true,
      "messages": [{
        "role": "user",
        "content": "Review the codebase and propose a refactor plan."
      }],
      "output_config": {
        "effort": "high",
        "task_budget": {"type": "tokens", "total": 64000}
      }
    }'
  ```

  ```bash CLI
  ant beta:messages create --beta task-budgets-2026-03-13 --stream <<'YAML'
  model: claude-opus-5-6
  max_tokens: 128000
  messages:
    - role: user
      content: Review the codebase and propose a refactor plan.
  output_config:
    effort: high
    task_budget:
      type: tokens
      total: 64000
  YAML
  ```

  ```python Python
  client = anthropic.Anthropic()

  with client.beta.messages.stream(
      model="claude-opus-5-6",
      max_tokens=128000,
      output_config={
          "effort": "high",
          "task_budget": {"type": "tokens", "total": 64000},
      },
      messages=[
          {"role": "user", "content": "Review the codebase and propose a refactor plan."}
      ],
      betas=["task-budgets-2026-03-13"],
  ) as stream:
      response = stream.get_final_message()

  print(response.usage)
  ```

  ```typescript TypeScript
  const client = new Anthropic();

  const stream = client.beta.messages.stream({
    model: "claude-opus-5-6",
    max_tokens: 128000,
    output_config: {
      effort: "high",
      task_budget: { type: "tokens", total: 64000 }
    },
    messages: [{ role: "user", content: "Review the codebase and propose a refactor plan." }],
    betas: ["task-budgets-2026-03-13"]
  });

  const response = await stream.finalMessage();
  console.log(response.usage);
  ```

  ```csharp C#

  var client = new AnthropicClient();

  var responseUpdates = client.Beta.Messages.CreateStreaming(new MessageCreateParams
  {
      Model = Messages::Model.ClaudeOpus5_6,
      MaxTokens = 128000,
      Messages = [new BetaUserMessageParam { Content = "Review the codebase and propose a refactor plan." }],
      OutputConfig = new BetaOutputConfig
      {
          Effort = Effort.High,
          TaskBudget = new BetaTokenTaskBudget { Total = 64000 },
      },
      Betas = ["task-budgets-2026-03-13"],
  });

  var response = await responseUpdates.Aggregate();
  Console.WriteLine(response.Usage);
  ```

  ```go Go
  client := anthropic.NewClient()

  stream := client.Beta.Messages.NewStreaming(context.TODO(), anthropic.BetaMessageNewParams{
  	Model:     anthropic.ModelClaudeOpus5_6,
  	MaxTokens: 128000,
  	Betas:     []anthropic.AnthropicBeta{"task-budgets-2026-03-13"},
  	Messages: []anthropic.BetaMessageParam{
  		anthropic.NewBetaUserMessage(anthropic.NewBetaTextBlock("Review the codebase and propose a refactor plan.")),
  	},
  	OutputConfig: anthropic.BetaOutputConfigParam{
  		Effort: anthropic.BetaOutputConfigEffortHigh,
  		TaskBudget: anthropic.BetaTokenTaskBudgetParam{
  			Total: 64000,
  		},
  	},
  })

  message := anthropic.BetaMessage{}
  for stream.Next() {
  	event := stream.Current()
  	if err := message.Accumulate(event); err != nil {
  		panic(err)
  	}
  }
  if stream.Err() != nil {
  	panic(stream.Err())
  }

  fmt.Printf("Usage: input_tokens=%d, output_tokens=%d\n", message.Usage.InputTokens, message.Usage.OutputTokens)
  ```

  ```java Java
  AnthropicClient client = AnthropicOkHttpClient.fromEnv();

  MessageCreateParams params = MessageCreateParams.builder()
      .model(Model.CLAUDE_OPUS_5_6)
      .maxTokens(128000L)
      .addUserMessage("Review the codebase and propose a refactor plan.")
      .outputConfig(BetaOutputConfig.builder()
          .effort(BetaOutputConfig.Effort.HIGH)
          .taskBudget(BetaTokenTaskBudget.builder()
              .total(64000L)
              .build())
          .build())
      .addBeta("task-budgets-2026-03-13")
      .build();

  BetaMessageAccumulator accumulator = BetaMessageAccumulator.create();
  try (StreamResponse<BetaRawMessageStreamEvent> stream =
          client.beta().messages().createStreaming(params)) {
      stream.stream().forEach(accumulator::accumulate);
  }

  BetaMessage response = accumulator.message();
  IO.println(response.usage());
  ```

  ```php PHP
  use Anthropic\Beta\Messages\BetaRawMessageDeltaEvent;
  use Anthropic\Messages\Model;

  $client = new Client();

  $stream = $client->beta->messages->createStream(
      model: Model::CLAUDE_OPUS_5_6,
      maxTokens: 128000,
      messages: [
          ['role' => 'user', 'content' => 'Review the codebase and propose a refactor plan.'],
      ],
      outputConfig: [
          'effort' => 'high',
          'taskBudget' => ['type' => 'tokens', 'total' => 64000],
      ],
      betas: ['task-budgets-2026-03-13'],
  );

  // The final message_delta event carries the cumulative token usage for the request.
  $usage = null;
  foreach ($stream as $event) {
      if ($event instanceof BetaRawMessageDeltaEvent) {
          $usage = $event->usage;
      }
  }

  echo $usage;
  ```

  ```ruby Ruby
  client = Anthropic::Client.new

  stream = client.beta.messages.stream(
    model: Anthropic::Model::CLAUDE_OPUS_5_6,
    max_tokens: 128_000,
    messages: [
      { role: "user", content: "Review the codebase and propose a refactor plan." }
    ],
    output_config: {
      effort: :high,
      task_budget: { type: :tokens, total: 64_000 }
    },
    betas: ["task-budgets-2026-03-13"]
  )

  response = stream.accumulated_message

  puts response.usage
  ```

  ```rust Rust
  let client = Client::from_env()?;

  let output_config = BetaOutputConfig::new()
      .effort(BetaEffortLevel::High)
      .task_budget(BetaTokenTaskBudget::new(64_000));
  let question = BetaMessageParam::user("Review the codebase and propose a refactor plan.");
  let params = MessageCreateParams::builder()
      .model(Model::ClaudeOpus5_6)
      .max_tokens(128_000)
      .messages([question])
      .output_config(output_config)
      .add_beta(AnthropicBeta::TaskBudgets2026_03_13)
      .build();

  let call = client.beta().messages().create_stream(params);
  let response = call.accumulate().await?.final_message().await?;
  println!("{:#?}", response.usage);
  ```
</CodeGroup>

The `task_budget` object has three fields:

* `type`: always `"tokens"`.
* `total`: the number of tokens Claude can spend across the agentic loop, including thinking, tool calls, tool results, and output.
* `remaining` (optional): the budget remainder carried over from a prior request. Defaults to `total` when omitted.

## How the budget countdown works

Claude receives a budget-countdown marker injected server-side throughout the conversation. The marker shows how many tokens remain in the current agentic loop and updates as the model generates thinking, tool calls, and output, and as it processes tool results. Claude uses this signal to pace itself and finish gracefully as the budget is consumed.

<Note>
  **The countdown is visible only to the model.** API responses do not include a remaining-budget field: there is no `task_budget` information in the response `usage` object, and the SDK has no accessor for it. To track spend client-side, sum token usage across the requests in your loop as shown in [Measure your current usage](https://platform.claude.com/docs/en/build-with-claude/task-budgets#measure-your-current-usage), or pass your own figure forward with `remaining` when [carrying a budget across compaction](https://platform.claude.com/docs/en/build-with-claude/task-budgets#carrying-a-budget-across-compaction-with-remaining).
</Note>

<Warning>
  **The countdown reflects tokens Claude has processed in the current agentic loop, not tokens you resend between requests.** If your client sends the full conversation history on every follow-up request, your client-side token count might differ from the budget Claude is tracking. If you also decrement `remaining` while resending full history, the model receives an under-reported budget and the countdown drops faster than it should, causing Claude to finish earlier than the budget actually allows. Set a generous budget and let the model self-regulate against the countdown rather than trying to mirror it client-side.
</Warning>

### What counts as a turn

The budget covers one agentic turn, also called an agentic loop: everything Claude does in response to one user message that carries no tool results. A turn can span several requests.

A user message that carries no tool results starts a new turn with a fresh budget. Today, the countdown still counts earlier turns’ history while it remains in the context. A common case is a follow-up after Claude has ended its turn, for example because the budget ran out:

```json
{ "role": "user", "content": "Continue." }
```

A user message that contains `tool_result` blocks continues the current turn, because your client is resolving tool calls that are part of that turn:

```json
{
  "role": "user",
  "content": [
    { "type": "tool_result", "tool_use_id": "toolu_01", "content": "<npm audit output>" }
  ]
}
```

That holds even when the message adds new content alongside the tool results:

```json
{
  "role": "user",
  "content": [
    { "type": "tool_result", "tool_use_id": "toolu_01", "content": "<npm audit output>" },
    { "type": "text", "text": "Also check the Dockerfile." }
  ]
}
```

Server-side [compaction](https://platform.claude.com/docs/en/build-with-claude/compaction-threshold) during a turn does not reset the budget: tokens the turn consumed before the compaction still count against it. Tokens from before the turn do not count, even when a compaction at the start of a turn summarizes them. Today, that exclusion applies only to the budget carried across a server-side compaction; earlier turns’ history still counts while it remains in the context.

### Worked example: budget counting across requests

The task budget counts what Claude **sees** (thinking, tool calls and results, and text), not what’s in your request payload. In an agentic loop your client resends the full conversation on every request, so the payload keeps growing, but the budget only decrements by what is new: the tokens Claude generates and the content it has not seen before. The following example is one [agentic turn](https://platform.claude.com/docs/en/build-with-claude/task-budgets#what-counts-as-a-turn) made of three requests: the first carries the user message, and the next two each resend the history with a tool result appended.

Consider a loop with `task_budget: {type: "tokens", total: 100000}` and a single `bash` tool.

**Request 1.** You send the initial request:

```json
{
  "messages": [
    { "role": "user", "content": "Audit this repo for security issues and report findings." }
  ]
}
```

Claude thinks, then emits a tool call and stops with `stop_reason: "tool_use"`:

```json
{
  "role": "assistant",
  "content": [
    {
      "type": "thinking",
      "thinking": "I'll start by listing dependencies to look for known-vulnerable packages..."
    },
    {
      "type": "tool_use",
      "id": "toolu_01",
      "name": "bash",
      "input": { "command": "cat package.json && npm audit --json" }
    }
  ]
}
```

Suppose this assistant message (thinking plus the tool call) totals 5,000 generated tokens. The countdown Claude received during generation ended near `remaining` ≈ 95,000.

**Request 2.** Your client runs the tool, then resends the full history with the tool result appended:

```json
{
  "messages": [
    { "role": "user", "content": "Audit this repo for security issues and report findings." },
    {
      "role": "assistant",
      "content": [
        { "type": "thinking", "thinking": "I'll start by listing dependencies..." },
        {
          "type": "tool_use",
          "id": "toolu_01",
          "name": "bash",
          "input": { "command": "cat package.json && npm audit --json" }
        }
      ]
    },
    {
      "role": "user",
      "content": [
        {
          "type": "tool_result",
          "tool_use_id": "toolu_01",
          "content": "<2,800 tokens of npm audit output>"
        }
      ]
    }
  ]
}
```

The resent messages from request 1 are not counted again, but the 2,800-token tool result is new content and counts against the budget. Claude spends another 4,000 tokens on thinking and a second tool call (`grep -rn "eval(" src/`). The countdown ends near `remaining` ≈ 88,200.

**Request 3.** Full history resent again with the second tool result (1,200 tokens of grep output) appended. Claude writes a 6,000-token final findings report and stops with `stop_reason: "end_turn"`. `remaining` ≈ 81,000.

Putting the three requests side by side makes the distinction between payload size and budget spend explicit:

| Request | Request payload (approx. input tokens you sent) | Tokens counted against budget this request | Budget `remaining` after |
| ----- | ----- | ----- | ----- |
| 1 | \~20 | 5,000 (thinking + `tool_use`) | \~95,000 |
| 2 | \~7,800 (messages from request 1 + tool result) | 6,800 (2,800 tool result + 4,000 thinking and `tool_use`) | \~88,200 |
| 3 | \~13,000 (full history + second tool result) | 7,200 (1,200 tool result + 6,000 `text`) | \~81,000 |
| **Total** | **\~20,820 sent across requests** | **19,000 counted against budget** | N/A |

Your client sent the original user message three times and the first assistant message twice, but each was counted once. The budget spent 19,000 of 100,000 tokens, even though the cumulative payload your client transmitted was larger and the prompt-cached input on requests 2 and 3 was larger still.

### Carrying a budget across compaction with `remaining`

If your own code compacts or rewrites the message history between requests (for example, by summarizing earlier messages), the server has no memory of how much budget was spent before compaction. Pass `remaining` on the next request so the countdown continues from where you left off rather than resetting to `total`:

<CodeGroup exclude="shell">
  ```python Python
  # Tokens spent before compaction, tracked client-side
  tokens_spent_so_far = 45000

  output_config = {
      "effort": "high",
      "task_budget": {
          "type": "tokens",
          "total": 128000,
          "remaining": 128000 - tokens_spent_so_far,
      },
  }
  ```

  ```typescript TypeScript
  // Tokens spent before compaction, tracked client-side
  const tokensSpentSoFar = 45000;

  const outputConfig = {
    effort: "high",
    task_budget: {
      type: "tokens",
      total: 128000,
      remaining: 128000 - tokensSpentSoFar
    }
  };
  ```

  ```csharp C#
  // Tokens spent before compaction, tracked client-side
  var tokensSpentSoFar = 45000;

  var outputConfig = new BetaOutputConfig
  {
      Effort = Effort.High,
      TaskBudget = new BetaTokenTaskBudget
      {
          Total = 128000,
          Remaining = 128000 - tokensSpentSoFar,
      },
  };
  ```

  ```go Go
  // Tokens spent before compaction, tracked client-side
  tokensSpentSoFar := int64(45000)

  outputConfig := anthropic.BetaOutputConfigParam{
  	Effort: anthropic.BetaOutputConfigEffortHigh,
  	TaskBudget: anthropic.BetaTokenTaskBudgetParam{
  		Total:     128000,
  		Remaining: anthropic.Int(128000 - tokensSpentSoFar),
  	},
  }
  ```

  ```java Java
  // Tokens spent before compaction, tracked client-side
  long tokensSpentSoFar = 45000;

  BetaOutputConfig outputConfig = BetaOutputConfig.builder()
      .effort(BetaOutputConfig.Effort.HIGH)
      .taskBudget(BetaTokenTaskBudget.builder()
          .total(128000L)
          .remaining(128000L - tokensSpentSoFar)
          .build())
      .build();
  ```

  ```php PHP
  // Tokens spent before compaction, tracked client-side
  $tokensSpentSoFar = 45000;

  $outputConfig = [
      'effort' => 'high',
      'taskBudget' => [
          'type' => 'tokens',
          'total' => 128000,
          'remaining' => 128000 - $tokensSpentSoFar,
      ],
  ];
  ```

  ```ruby Ruby
  # Tokens spent before compaction, tracked client-side
  tokens_spent_so_far = 45_000

  output_config = {
    effort: :high,
    task_budget: {
      type: :tokens,
      total: 128_000,
      remaining: 128_000 - tokens_spent_so_far
    }
  }
  ```

  ```rust Rust
  // Tokens spent before compaction, tracked client-side
  let tokens_spent_so_far = 45_000;

  let task_budget = BetaTokenTaskBudget::new(128_000).remaining(128_000 - tokens_spent_so_far);
  let output_config = BetaOutputConfig::new()
      .effort(BetaEffortLevel::High)
      .task_budget(task_budget);
  ```
</CodeGroup>

In this example, the tokens spent before compaction are the usage of all the messages you have removed from the history so far, measured as in [Measure your current usage](https://platform.claude.com/docs/en/build-with-claude/task-budgets#measure-your-current-usage). Leave out anything still present in the messages you send, including any summary you added, because the server counts those tokens itself. Update this figure only when you replace the history this way; don’t decrement it on each request. Pass the resulting `remaining` on every request, not only the one that compacts.

For loops that resend the full uncompacted history on every request, omit `remaining` and let the server track the countdown.

## Changing the budget mid-conversation

You can change the budget partway through a task, such as when the user asks for more work. On the next request, set a new `task_budget` (java, php: `taskBudget`; csharp, go: `TaskBudget`) in the top-level `output_config` (java, php: `outputConfig`; csharp, go: `OutputConfig`). The budget is part of the rendered prompt, so a changed value doesn’t match cache entries created under the old one (see [Prompt caching](https://platform.claude.com/docs/en/build-with-claude/prompt-caching)).

## Task budgets are advisory, not enforced

Task budgets are a **soft hint, not a hard cap**. Claude might occasionally exceed the budget if it is in the middle of an action that would be more disruptive to interrupt than to complete. The enforced limit on total output tokens is still `max_tokens`, which truncates the response with `stop_reason: "max_tokens"` when reached.

For a hard cap on cost or latency, combine task budgets with a reasonable `max_tokens` value:

* Use `task_budget` to give Claude a target to pace against.
* Use `max_tokens` as the absolute ceiling that prevents runaway generation.

Because `task_budget` spans the full agentic loop (potentially many requests) whereas `max_tokens` caps each individual request, the two values are independent; one is not required to be at or below the other.

<Warning>
  **A budget that is too small for the task can cause refusal-like behavior.** When Claude receives a budget that is clearly insufficient for the work being asked (for example, a 20,000-token budget for a multihour agentic coding task), it might decline to attempt the task at all, scope it down aggressively, or stop early with a partial result rather than start work it cannot complete. If you observe unexpected refusals or premature stops after setting a budget, raise the budget before debugging other parameters. Size budgets against your actual task-length distribution rather than a fixed default; see [Choosing a budget](https://platform.claude.com/docs/en/build-with-claude/task-budgets#choosing-a-budget).
</Warning>

## Choosing a budget

The right budget depends on how much work your agentic loop currently does. Rather than guessing, measure your existing token usage first and then tune from there.

### Measure your current usage

Run a representative sample of tasks **without** `task_budget` set and record the total tokens Claude spends for each task. For an agentic loop, sum `usage.output_tokens` across every request in the loop, plus the tokens of the tool results you append between requests:

<CodeGroup>
  ```bash cURL
  curl https://api.anthropic.com/v1/messages \
    -H "x-api-key: $ANTHROPIC_API_KEY" \
    -H "anthropic-version: 2026-10-21" \
    -H "content-type: application/json" \
    -d '{
      "model": "claude-opus-5-6",
      "max_tokens": 4096,
      "messages": [{
        "role": "user",
        "content": "Review the codebase and propose a refactor plan."
      }]
    }'
  ```

  ```bash CLI
  ant messages create <<'YAML'
  model: claude-opus-5-6
  max_tokens: 4096
  messages:
    - role: user
      content: Review the codebase and propose a refactor plan.
  YAML
  ```

  ```python Python
  client = anthropic.Anthropic()

  response = client.messages.create(
      model="claude-opus-5-6",
      max_tokens=4096,
      messages=[
          {"role": "user", "content": "Review the codebase and propose a refactor plan."}
      ],
  )

  # Sum output_tokens (text + thinking + tool calls) across every request in your loop.
  print(response.usage.output_tokens)
  ```

  ```typescript TypeScript
  const client = new Anthropic();

  const response = await client.messages.create({
    model: "claude-opus-5-6",
    max_tokens: 4096,
    messages: [{ role: "user", content: "Review the codebase and propose a refactor plan." }]
  });

  // Sum output_tokens (text + thinking + tool calls) across every request in your loop.
  console.log(response.usage.output_tokens);
  ```

  ```csharp C#

  var client = new AnthropicClient();

  var response = await client.Messages.Create(new MessageCreateParams
  {
      Model = Model.ClaudeOpus5_6,
      MaxTokens = 4096,
      Messages = [new UserMessageParam { Content = "Review the codebase and propose a refactor plan." }],
  });

  // Sum OutputTokens (text + thinking + tool calls) across every request in your loop.
  Console.WriteLine(response.Usage.OutputTokens);
  ```

  ```go Go
  client := anthropic.NewClient()

  response, err := client.Messages.New(context.TODO(), anthropic.MessageNewParams{
  	Model:     anthropic.ModelClaudeOpus5_6,
  	MaxTokens: 4096,
  	Messages: []anthropic.MessageParam{
  		anthropic.NewUserMessage(anthropic.NewTextBlock("Review the codebase and propose a refactor plan.")),
  	},
  })
  if err != nil {
  	log.Fatal(err)
  }

  // Sum OutputTokens (text + thinking + tool calls) across every request in your loop.
  fmt.Println(response.Usage.OutputTokens)
  ```

  ```java Java
  AnthropicClient client = AnthropicOkHttpClient.fromEnv();

  MessageCreateParams params = MessageCreateParams.builder()
      .model(Model.CLAUDE_OPUS_5_6)
      .maxTokens(4096L)
      .addUserMessage("Review the codebase and propose a refactor plan.")
      .build();

  Message response = client.messages().create(params);
  // Sum outputTokens (text + thinking + tool calls) across every request in your loop.
  IO.println(response.usage().outputTokens());
  ```

  ```php PHP
  $client = new Client();

  $response = $client->messages->create(
      model: Model::CLAUDE_OPUS_5_6,
      maxTokens: 4096,
      messages: [
          ['role' => 'user', 'content' => 'Review the codebase and propose a refactor plan.'],
      ],
  );

  // Sum outputTokens (text + thinking + tool calls) across every request in your loop.
  echo $response->usage->outputTokens . "\n";
  ```

  ```ruby Ruby
  client = Anthropic::Client.new

  response = client.messages.create(
    model: Anthropic::Model::CLAUDE_OPUS_5_6,
    max_tokens: 4096,
    messages: [
      { role: "user", content: "Review the codebase and propose a refactor plan." }
    ]
  )

  # Sum output_tokens (text + thinking + tool calls) across every request in your loop.
  puts response.usage.output_tokens
  ```

  ```rust Rust
  let client = Client::from_env()?;

  let question = MessageParam::user("Review the codebase and propose a refactor plan.");
  let params = MessageCreateParams::builder()
      .model(Model::ClaudeOpus5_6)
      .max_tokens(4096)
      .messages([question])
      .build();
  let response = client.messages().create(params).await?;

  // Sum output_tokens (text + thinking + tool calls) across every request in your loop.
  println!("{}", response.usage.output_tokens);
  ```
</CodeGroup>

Start with a budget at the 99th percentile of your per-task token spend. Check how Claude’s behavior changes, and then adjust the budget up or down.

The minimum accepted `task_budget.total` (java, php: `taskBudget.total`; csharp, go: `TaskBudget.Total`) is **20,000 tokens** on every [supported model](https://platform.claude.com/docs/en/build-with-claude/task-budgets#feature-availability). Smaller values return a 400 error.

## Interaction with other parameters

* **`max_tokens`:** Orthogonal to task budgets. `max_tokens` is a hard per-request cap on generated tokens, whereas `task_budget` is an advisory cap across the full agentic loop (potentially spanning many requests). At `xhigh` or `max` effort, set `max_tokens` to at least 64k to give Claude room to think and act on each request.
* **[Effort](https://platform.claude.com/docs/en/build-with-claude/effort):** Effort controls how deeply Claude reasons about each step. Task budgets control how much total work Claude does across an agentic loop. The two are complementary: effort tunes depth, and task budgets tune breadth.
* **[Adaptive thinking](https://platform.claude.com/docs/en/build-with-claude/thinking/adaptive):** Task budgets include thinking tokens in the count, so adaptive thinking scales down as the budget depletes.
* **[Prompt caching](https://platform.claude.com/docs/en/build-with-claude/prompt-caching):** The budget-countdown marker is injected server-side on each request, so it does not match across requests. If your client decrements `task_budget.remaining` on each follow-up request, the changed value invalidates any cache prefix that contains it. To preserve caching, set the budget once on the initial request and let the model self-regulate against the server-side countdown rather than mutating the budget client-side.

## Feature support

Use task budgets through the Messages API with a [supported model](https://platform.claude.com/docs/en/build-with-claude/task-budgets#feature-availability) and the `task-budgets-2026-03-13` [beta header](https://platform.claude.com/docs/en/api/beta-headers).

Task budgets aren’t available in [Claude Code](https://code.claude.com/docs/en/overview), [Cowork](https://claude.com/docs/cowork/overview), or [Claude Managed Agents](https://platform.claude.com/docs/en/managed-agents/overview). To cap spend in Managed Agents, use [session budgets](https://platform.claude.com/docs/en/managed-agents/budgets).

## Next steps

<CardGroup>
  <Card title="Effort" icon="gauge" href="https://platform.claude.com/docs/en/build-with-claude/effort">
    Control how thoroughly Claude reasons about each step of an agentic loop.
  </Card>

  <Card title="Adaptive thinking" icon="brain" href="https://platform.claude.com/docs/en/build-with-claude/thinking/adaptive">
    Let Claude determine when and how much to use extended thinking.
  </Card>

  <Card title="Compaction overview" icon="arrows-clockwise" href="https://platform.claude.com/docs/en/build-with-claude/compaction">
    Manage context in long-running conversations with server-side compaction.
  </Card>

  <Card title="Prompt caching" icon="database" href="https://platform.claude.com/docs/en/build-with-claude/prompt-caching">
    Reduce cost and latency on repeated prompts by caching prompt prefixes.
  </Card>
</CardGroup>

## Availability

Task budgets are in beta on select models.

### API support

* **[Messages API](https://platform.claude.com/docs/en/build-with-claude/working-with-messages)**: Advisory: set in `output_config.task_budget`. The API does not stop Claude at the budget.
* **[Managed Agents](https://platform.claude.com/docs/en/managed-agents/overview)**: Not available. Use [Session budgets](https://platform.claude.com/docs/en/managed-agents/budgets) instead.

#### Claude API

| API | Status | Models |
| ----- | ----- | ----- |
| [Messages API](https://platform.claude.com/docs/en/build-with-claude/working-with-messages) | Beta | [Claude Fable 5.2](https://platform.claude.com/docs/en/models/fable-5-2/overview), [Claude Mythos 5.2](https://platform.claude.com/docs/en/models/mythos-5-2/overview), [Claude Fable 5.1](https://platform.claude.com/docs/en/models/fable-5-1/overview), [Claude Mythos 5.1](https://platform.claude.com/docs/en/models/mythos-5-1/overview), [Claude Fable 5](https://platform.claude.com/docs/en/models/fable-5/overview), [Claude Mythos 5](https://platform.claude.com/docs/en/models/mythos-5/overview), Claude Mythos Preview, [Claude Opus 5.6](https://platform.claude.com/docs/en/models/opus-5-6/overview), [Claude Opus 5.5](https://platform.claude.com/docs/en/models/opus-5-5/overview), [Claude Opus 5](https://platform.claude.com/docs/en/models/opus-5/overview), [Claude Opus 4.8](https://platform.claude.com/docs/en/models/opus-4-8/overview), [Claude Opus 4.7](https://platform.claude.com/docs/en/models/opus-4-7/overview), [Claude Sonnet 5.6](https://platform.claude.com/docs/en/models/sonnet-5-6/overview), [Claude Sonnet 5.5](https://platform.claude.com/docs/en/models/sonnet-5-5/overview), [Claude Haiku 5.5](https://platform.claude.com/docs/en/models/haiku-5-5/overview) |

#### [Claude Platform on AWS](https://platform.claude.com/docs/en/build-with-claude/claude-platform-on-aws)

| API | Status | Models |
| ----- | ----- | ----- |
| [Messages API](https://platform.claude.com/docs/en/build-with-claude/working-with-messages) | Beta | Claude Fable 5.2, Claude Fable 5.1, Claude Fable 5, Claude Opus 5.6, Claude Opus 5.5, Claude Opus 5, Claude Opus 4.8, Claude Opus 4.7, Claude Sonnet 5.6, Claude Sonnet 5.5, Claude Haiku 5.5 |

#### [Claude Models on Google Cloud (Anthropic managed)](https://platform.claude.com/docs/en/build-with-claude/claude-models-on-google-cloud/anthropic-managed), [Claude Models on Google Cloud (Google managed)](https://platform.claude.com/docs/en/build-with-claude/claude-models-on-google-cloud/google-managed), [Microsoft Foundry (hosted on Anthropic)](https://platform.claude.com/docs/en/build-with-claude/claude-in-microsoft-foundry)

| API | Status | Models |
| ----- | ----- | ----- |
| [Messages API](https://platform.claude.com/docs/en/build-with-claude/working-with-messages) | Beta | Claude Fable 5.2, Claude Mythos 5.2, Claude Fable 5.1, Claude Mythos 5.1, Claude Fable 5, Claude Mythos 5, Claude Opus 5.6, Claude Opus 5.5, Claude Opus 5, Claude Opus 4.8, Claude Opus 4.7, Claude Sonnet 5.6, Claude Sonnet 5.5, Claude Haiku 5.5 |

#### [Microsoft Foundry (hosted on Azure)](https://platform.claude.com/docs/en/build-with-claude/claude-in-microsoft-foundry)

| API | Status | Models |
| ----- | ----- | ----- |
| [Messages API](https://platform.claude.com/docs/en/build-with-claude/working-with-messages) | Beta | Claude Opus 5.5, Claude Opus 5, Claude Opus 4.8, Claude Sonnet 5.6, Claude Sonnet 5.5, Claude Haiku 5.5 |

### Required beta headers

[Beta headers overview](https://platform.claude.com/docs/en/api/beta-headers)

Beta headers allow you to access experimental features and new model capabilities before they become part of the standard API.

* `task-budgets-2026-03-13`
