---
title: Effort
url: https://platform.claude.com/docs/en/build-with-claude/effort
description: Control how many tokens Claude uses when responding with the effort parameter, trading off between response thoroughness and token efficiency.
featureMetadata:
  status: stable
  zdr:
    eligibility: eligible
    note: Restrictions apply to [Covered Models](https://platform.claude.com/docs/en/manage-claude/api-and-data-retention#model-specific-data-retention-requirements).
  supportedModels:
    - claude-fable-5-2
    - claude-mythos-5-2
    - claude-fable-5-1
    - claude-mythos-5-1
    - claude-fable-5
    - claude-mythos-5
    - claude-mythos-preview
    - claude-opus-5-6
    - claude-opus-5-5
    - claude-opus-5
    - claude-sonnet-5-6
    - claude-sonnet-5-5
    - claude-sonnet-5
    - claude-haiku-5-5
    - claude-opus-4-8
    - claude-opus-4-7
    - claude-opus-4-6
    - claude-sonnet-4-6
    - claude-opus-4-5-20251101
  supportedPlatforms:
    Claude API: stable
    Amazon Bedrock: stable
    Amazon Bedrock (bedrock-runtime): stable
    Claude Platform on AWS: stable
    Claude Models on Google Cloud (Anthropic managed): stable
    Claude Models on Google Cloud (Google managed): stable
    Microsoft Foundry: stable
---

**API support**: Usage differs by product.

* **Messages API**: Set `output_config.effort` on the request. With no value, the model’s default level applies.
* **Managed Agents**: Set `effort` on the agent’s model object, or in a session’s model override. With no value, a default level applies, which for some models differs from the Messages API default.

The effort parameter lets you control how many tokens Claude spends when responding to requests. You can trade off between response thoroughness and token efficiency with a single model.

<Tip>
  To learn how effort interacts with thinking and which control to reach for, see [Thinking and effort](https://platform.claude.com/docs/en/build-with-claude/thinking/reference/configuration#thinking-and-effort). Where adaptive thinking is available, effort is the recommended way to control thinking depth.
</Tip>

## Set the effort level

Set `output_config.effort` on the request. The following example runs one request at `medium` effort.

<CodeGroup>
  ```bash cURL
  curl https://api.anthropic.com/v1/messages \
    -H "x-api-key: $ANTHROPIC_API_KEY" \
    -H "anthropic-version: 2026-10-21" \
    -H "content-type: application/json" \
    -d '{
      "model": "claude-opus-5-6",
      "max_tokens": 4096,
      "messages": [{
        "role": "user",
        "content": "Analyze the trade-offs between microservices and monolithic architectures"
      }],
      "output_config": {
        "effort": "medium"
      }
    }'
  ```

  ```bash CLI
  ant messages create \
    --model claude-opus-5-6 \
    --max-tokens 4096 \
    --output-config '{effort: medium}' \
    --message '{role: user, content: "Analyze the trade-offs between microservices and monolithic architectures"}'
  ```

  ```python Python
  client = anthropic.Anthropic()

  response = client.messages.create(
      model="claude-opus-5-6",
      max_tokens=4096,
      messages=[
          {
              "role": "user",
              "content": "Analyze the trade-offs between microservices and monolithic architectures",
          }
      ],
      output_config={"effort": "medium"},
  )

  for block in response.content:
      if block.type == "text":
          print(block.text)
  ```

  ```typescript TypeScript
  const client = new Anthropic();

  const response = await client.messages.create({
    model: "claude-opus-5-6",
    max_tokens: 4096,
    messages: [
      {
        role: "user",
        content: "Analyze the trade-offs between microservices and monolithic architectures"
      }
    ],
    output_config: {
      effort: "medium"
    }
  });

  const textBlock = response.content.find((block) => block.type === "text");
  console.log(textBlock?.text);
  ```

  ```csharp C#
  AnthropicClient client = new();

  var parameters = new MessageCreateParams
  {
      Model = Model.ClaudeOpus5_6,
      MaxTokens = 4096,
      Messages = [
          new UserMessageParam
          {
              Content = "Analyze the trade-offs between microservices and monolithic architectures"
          }
      ],
      OutputConfig = new OutputConfig
      {
          Effort = Effort.Medium
      }
  };

  var message = await client.Messages.Create(parameters);
  foreach (var block in message.Content)
  {
      if (block.TryPickText(out var textBlock))
      {
          Console.WriteLine(textBlock.Text);
      }
  }
  ```

  ```go Go
  client := anthropic.NewClient()

  response, err := client.Messages.New(context.TODO(), anthropic.MessageNewParams{
  	Model:     anthropic.ModelClaudeOpus5_6,
  	MaxTokens: 4096,
  	Messages: []anthropic.MessageParam{
  		anthropic.NewUserMessage(anthropic.NewTextBlock("Analyze the trade-offs between microservices and monolithic architectures")),
  	},
  	OutputConfig: anthropic.OutputConfigParam{
  		Effort: anthropic.OutputConfigEffortMedium,
  	},
  })
  if err != nil {
  	log.Fatal(err)
  }
  for _, block := range response.Content {
  	if textBlock, ok := block.AsAny().(anthropic.TextBlock); ok {
  		fmt.Println(textBlock.Text)
  	}
  }
  ```

  ```java Java
  import com.anthropic.models.messages.OutputConfig;

  void main() {
      AnthropicClient client = AnthropicOkHttpClient.fromEnv();

      MessageCreateParams params = MessageCreateParams.builder()
          .model(Model.CLAUDE_OPUS_5_6)
          .maxTokens(4096L)
          .addUserMessage("Analyze the trade-offs between microservices and monolithic architectures")
          .outputConfig(OutputConfig.builder()
              .effort(OutputConfig.Effort.MEDIUM)
              .build())
          .build();

      Message response = client.messages().create(params);
      response.content().stream()
          .flatMap(block -> block.text().stream())
          .forEach(textBlock -> IO.println(textBlock.text()));
  }
  ```

  ```php PHP
  use Anthropic\Client;
  use Anthropic\Messages\Model;
  use Anthropic\Messages\TextBlock;

  $client = new Client();

  $message = $client->messages->create(
      maxTokens: 4096,
      messages: [
          ['role' => 'user', 'content' => 'Analyze the trade-offs between microservices and monolithic architectures']
      ],
      model: Model::CLAUDE_OPUS_5_6,
      outputConfig: ['effort' => 'medium'],
  );

  foreach ($message->content as $block) {
      if ($block instanceof TextBlock) {
          echo $block->text, PHP_EOL;
      }
  }
  ```

  ```ruby Ruby
  client = Anthropic::Client.new

  message = client.messages.create(
    model: Anthropic::Model::CLAUDE_OPUS_5_6,
    max_tokens: 4096,
    messages: [
      { role: "user", content: "Analyze the trade-offs between microservices and monolithic architectures" }
    ],
    output_config: {
      effort: "medium"
    }
  )

  message.content.each do |block|
    case block
    when Anthropic::Models::TextBlock
      puts block.text
    end
  end
  ```

  ```rust Rust
  let client = Client::from_env()?;

  let question = MessageParam::user(
      "Analyze the trade-offs between microservices and monolithic architectures",
  );
  let params = MessageCreateParams::builder()
      .model(Model::ClaudeOpus5_6)
      .max_tokens(4096)
      .messages([question])
      .output_config(OutputConfig::new().effort(EffortLevel::Medium))
      .build();
  let response = client.messages().create(params).await?;
  println!("{}", response.text());
  ```
</CodeGroup>

## How effort works

Higher effort levels spend more tokens for more capability. Lower levels give up some capability for faster, cheaper responses.

The effort parameter affects **all tokens** in the response, including:

* Text responses and explanations
* Tool calls and function arguments
* Thinking (when active)

Because effort applies to every output token, it works with or without thinking. Lower effort also means fewer and terser tool calls.

### Effort levels

Use the following table as a general guide. Where the [recommended effort levels](https://platform.claude.com/docs/en/build-with-claude/effort#recommended-effort-levels) for your model differ, follow those.

| Level | Description | Typical use case |
| ----- | ----- | ----- |
| `max` | Absolute maximum capability with no constraints on token spending other than the output token limit. Available on [most models](https://platform.claude.com/docs/en/build-with-claude/effort#models-that-support-max-and-xhigh). | Tasks requiring the deepest possible reasoning and most thorough analysis |
| `xhigh` | Extended capability for long-horizon work. Available on [most models](https://platform.claude.com/docs/en/build-with-claude/effort#models-that-support-max-and-xhigh). | Long-running agentic and coding tasks (over 30 minutes) with token budgets in the millions |
| `high` | Spends as many tokens as the task needs for excellent results. | Complex reasoning, difficult coding problems, agentic tasks |
| `medium` | Balanced approach with moderate token savings. | Agentic tasks that require a balance of speed, cost, and performance |
| `low` | Most efficient. Significant token savings with some capability reduction. | Simpler tasks that need the best speed and lowest costs, such as subagents |

Effort is a behavioral signal, not a strict token budget. At lower levels, Claude still thinks on sufficiently difficult problems, but less than it would at higher levels.

#### Default effort level

The following models default to `medium`:

* Claude Opus 5.6
* Claude Opus 5.5
* Claude Sonnet 5.6
* Claude Haiku 5.5

Every other [model that supports effort](https://platform.claude.com/docs/en/build-with-claude/effort#feature-availability) defaults to `high`. Setting the effort parameter to the model’s default produces exactly the same behavior as omitting it.

#### Models that support `max` and `xhigh`

Claude 4.7 and later models support both levels. The only other models that support `max` are Claude Mythos Preview, Claude Opus 4.6, and Claude Sonnet 4.6. They don’t support `xhigh`.

## Recommended effort levels

**[Claude Fable 5.2](https://platform.claude.com/docs/en/models/fable-5-2/overview) & [Claude Mythos 5.2](https://platform.claude.com/docs/en/models/mythos-5-2/overview)** — *For demanding reasoning and long-horizon agentic work*

Claude Fable 5.2 supports all five effort levels. The API default is `high`. Adaptive thinking is always on, so effort is your main control for thinking depth, latency, and cost.

Start with `high`. Most of the gain in capability is already present at `high`, and above it, gains are uneven and depend on the task. Step up to `xhigh` for your hardest long-running coding and agentic work, where you’ve measured a gain. Step down to `medium` or `low` where your evals show quality holds. Reserve `max` for measuring the model’s ceiling and for the rare task where time and tokens don’t matter. At `max` the model optimizes for capability without regard to token cost. It runs slower and costs more than at `xhigh`, often for only a small gain.

Run an effort sweep on your own evals rather than carrying settings over from Claude Fable 5.1. At `high` and above, set a large `max_tokens`. It’s a hard limit on total output (thinking plus response text). Effort barely changes how long the model’s replies are, so use your prompt to change reply length and tone.

The same recommendations apply to Claude Mythos 5.2.

On [supported platforms](https://platform.claude.com/docs/en/build-with-claude/effort-per-message#feature-availability), Claude Fable 5.2 and Claude Mythos 5.2 also support [changing effort mid-conversation](https://platform.claude.com/docs/en/build-with-claude/effort-per-message) with a per-message `output_config`, which preserves the prompt cache.

See also: [Prompting Claude Fable 5.2](https://platform.claude.com/docs/en/build-with-claude/prompt-engineering/prompting-claude-fable-5-2#calibrate-effort)

**[Claude Opus 5.6](https://platform.claude.com/docs/en/models/opus-5-6/overview)** — *For long-running agentic coding and knowledge work*

Claude Opus 5.6 supports all five effort levels. **Start with `medium`, the default.** Set it explicitly, and then test other levels on your own tasks. Use `low` where quality holds. Use a higher level where the gain in quality is worth the cost.

[Adaptive thinking](https://platform.claude.com/docs/en/build-with-claude/thinking) is always on, so effort is your main control for how much the model thinks and what a request costs. To change the level mid-conversation and keep the prompt cache, use [per-message effort](https://platform.claude.com/docs/en/build-with-claude/effort-per-message) on [supported platforms](https://platform.claude.com/docs/en/build-with-claude/effort-per-message#feature-availability).

Thinking counts toward `max_tokens` (java, php: `maxTokens`; csharp, go: `MaxTokens`) even when its content isn’t returned, so leave room for it. For agentic coding, set the limit to 128,000 tokens, the model’s maximum. For other work at `xhigh` or `max` effort, start at 64,000. With limits this large, [stream the response](https://platform.claude.com/docs/en/build-with-claude/thinking/reference/configuration#long-requests).

If you’re moving from an earlier model, check these settings:

* **Retest your effort level.** A level doesn’t produce the same amount of thinking as on Claude Opus 5.5. The default is also one level lower than on Claude Opus 5 and earlier Opus models.
* **If you run with thinking off, omit the `thinking` (csharp, go: `Thinking`) field.** Sending `thinking: {"type": "disabled"}` [returns a 400 error](https://platform.claude.com/docs/en/build-with-claude/thinking/turn-off/troubleshooting#model-always-thinks) at every effort level.

See also: [Prompting Claude Opus 5.6](https://platform.claude.com/docs/en/build-with-claude/prompt-engineering/prompting-claude-opus-5-6#calibrate-effort)

**[Claude Sonnet 5.6](https://platform.claude.com/docs/en/models/sonnet-5-6/overview)** — *The best combination of speed and intelligence*

Claude Sonnet 5.6 supports all five effort levels. **Start with `medium`, the default.** Set it explicitly, and then test other levels on your own tasks. At `low`, the model uses fewer tokens but checks its work less. If `medium` isn’t enough, try `high` and `xhigh` before `max`, which can use many more tokens for no gain.

[Adaptive thinking](https://platform.claude.com/docs/en/build-with-claude/thinking) is always on, so effort is your main control for how much the model thinks and what a request costs. To change the level mid-conversation and keep the prompt cache, use [per-message effort](https://platform.claude.com/docs/en/build-with-claude/effort-per-message) on [supported platforms](https://platform.claude.com/docs/en/build-with-claude/effort-per-message#feature-availability).

Thinking counts toward `max_tokens` (java, php: `maxTokens`; csharp, go: `MaxTokens`), so leave room for it. The model can [reach that limit before it answers](https://platform.claude.com/docs/en/build-with-claude/thinking-troubleshooting#stopped-at-max-tokens), especially at `max` effort. If it does, lower the effort level or raise the limit, up to 128,000 tokens. With a large limit, [stream the response](https://platform.claude.com/docs/en/build-with-claude/thinking/reference/configuration#long-requests).

If you’re moving from an earlier model, check these settings:

* **Retest your effort level.** The levels’ calibration is different from Claude Sonnet 5.5’s. The default is also one level lower than on earlier Sonnet models that support effort.
* **If you run with thinking off, omit the `thinking` (csharp, go: `Thinking`) field and start with `low` effort.** A thinking type of `"disabled"` or `"between_tools"` returns a 400 error at every effort level. For the full steps, see the [Claude Sonnet 5.6 migration guide](https://platform.claude.com/docs/en/models/sonnet-5-6/migration-guide#turn-off-up-front-thinking).

See also: [Prompting Claude Sonnet 5.6](https://platform.claude.com/docs/en/build-with-claude/prompt-engineering/prompting-claude-sonnet-5-6#calibrate-effort)

**[Claude Haiku 5.5](https://platform.claude.com/docs/en/models/haiku-5-5/overview)** — *For high-volume, latency-sensitive tasks such as classification, extraction, and routing*

Claude Haiku 5.5 supports all five effort levels, and `medium` is the default. Effort is the main control for how much the model thinks, and with it quality, latency, and cost. **Start with `medium`** for most work, including agentic coding. For other work:

* Use `low`, the cheapest and fastest level, for chat, short tool tasks, and simple, high-volume requests. In long agent prompts, the model is more likely to skip a search, stop early, or skip a check at `low`.
* Use `high` for knowledge work, longer agent tasks, and strict instruction following.
* Use `xhigh` or `max` only where your evals show a quality gain. At those levels, also compare performance, cost, and speed with Claude Sonnet 5.6.

Thinking is on by default and counts toward `max_tokens` (java, php: `maxTokens`; csharp, go: `MaxTokens`), so leave room for it. To get less thinking, lower the effort level. You can also send `thinking: {"type": "disabled"}` at `high` effort or below. At `xhigh` or `max`, it returns a 400 error, so use adaptive thinking there: omit the `thinking` (csharp, go: `Thinking`) field or send `thinking: {"type": "adaptive"}`.

On [supported platforms](https://platform.claude.com/docs/en/build-with-claude/effort-per-message#feature-availability), Claude Haiku 5.5 also lets you [change effort mid-conversation](https://platform.claude.com/docs/en/build-with-claude/effort-per-message) with a per-message `output_config`, which preserves the prompt cache. With `thinking: {"type": "disabled"}`, effort can’t change mid-conversation: a per-message `output_config.effort` at a different level returns a 400 error. To vary effort for each turn, use adaptive thinking.

See also: [Prompting Claude Haiku 5.5](https://platform.claude.com/docs/en/build-with-claude/prompt-engineering/prompting-claude-haiku-5-5#use-effort-to-control-thinking)

**[Claude Fable 5.1](https://platform.claude.com/docs/en/models/fable-5-1/overview) & [Claude Mythos 5.1](https://platform.claude.com/docs/en/models/mythos-5-1/overview)**

Claude Fable 5.1 supports all five effort levels. **Start with `high`, the default.** Step up to `xhigh` or `max` for the most capability-sensitive agentic and coding work, and step down to `medium` or `low` for routine or latency-sensitive work once your evals show quality holds. At `high` and above, set a large `max_tokens`. It’s a hard limit on total output (thinking plus response text).

Claude Fable 5.1 also supports [changing effort mid-conversation](https://platform.claude.com/docs/en/build-with-claude/effort-per-message) with a per-message `output_config`, which preserves the prompt cache.

See also: [Prompting Claude Fable 5.1](https://platform.claude.com/docs/en/build-with-claude/prompt-engineering/prompting-claude-fable-5-1#consider-all-effort-levels)

**[Claude Fable 5](https://platform.claude.com/docs/en/models/fable-5/overview) & [Claude Mythos 5](https://platform.claude.com/docs/en/models/mythos-5/overview)**

Effort is the primary control for trading off intelligence, latency, and cost on Claude Fable 5. **Start with `high`, the default, for most tasks**, use `xhigh` for the most capability-sensitive workloads, and step down to `medium` or `low` for routine work. Lower effort settings on Claude Fable 5 still perform well and often exceed `xhigh` performance on prior models. At `high` and `xhigh`, set a large `max_tokens`. It’s a hard limit on total output (thinking plus response text). See [Controlling spend](https://platform.claude.com/docs/en/build-with-claude/thinking/pricing#controlling-spend).

Reduce effort if a task completes but takes longer than necessary, or if you want a faster, more interactive working style.

See also: [Prompting Claude Fable 5](https://platform.claude.com/docs/en/build-with-claude/prompt-engineering/prompting-claude-fable-5)

**[Claude Opus 5.5](https://platform.claude.com/docs/en/models/opus-5-5/overview)**

Claude Opus 5.5 supports all five effort levels. **Start with `medium`, the default.** Test several levels on your own tasks rather than carrying settings over from an earlier model. Claude Opus 5 and earlier Opus models default to `high`, so a request that omits `effort` (csharp, go: `Effort`) runs one level lower on Claude Opus 5.5.

Adaptive thinking is always on and can’t be turned off, so effort is the primary control for how much the model reasons and what a request costs. Requests that set `thinking: {"type": "disabled"}` return a 400 error at every effort level.

At `xhigh` or `max`, set a large `max_tokens` (java, php: `maxTokens`; csharp, go: `MaxTokens`). It’s a hard limit on total output (thinking plus response text).

Claude Opus 5.5 also supports [changing effort mid-conversation](https://platform.claude.com/docs/en/build-with-claude/effort-per-message) with a per-message `output_config`, which preserves the prompt cache.

See also: [Prompting Claude Opus 5.5](https://platform.claude.com/docs/en/build-with-claude/prompt-engineering/prompting-claude-opus-5-5)

**[Claude Opus 5](https://platform.claude.com/docs/en/models/opus-5/overview)**

Claude Opus 5 supports all five effort levels. **Start with `high`, the default**, and adjust based on your evals: step up to `xhigh` for demanding coding and agentic work, or to `max` when a task justifies unconstrained token spending. Use `low` and `medium` liberally as your primary control for token cost and response time wherever your evals show quality holds. If you carried effort settings over from an earlier model, run a fresh effort sweep on your evals rather than reusing them.

Effort controls thinking volume, not visible response length: on Claude Opus 5, changing effort does not reliably shorten responses, so [prompt for length](https://platform.claude.com/docs/en/build-with-claude/prompt-engineering/prompting-claude-opus-5#response-length-and-verbosity) instead.

When running Claude Opus 5 at `xhigh` or `max` effort, set a large `max_tokens` so the model has room to think and act across subagents and tool calls. Starting at 64k tokens and tuning from there is a reasonable default.

On [supported platforms](https://platform.claude.com/docs/en/build-with-claude/effort-per-message#feature-availability), Claude Opus 5 also supports [changing effort mid-conversation](https://platform.claude.com/docs/en/build-with-claude/effort-per-message) with a per-message `output_config`, which preserves the prompt cache.

On Claude Opus 5, `thinking: {"type": "disabled"}` returns a 400 error at `xhigh` or `max` effort, or with a per-message effort change. To avoid the error, omit the `thinking` (csharp, go: `Thinking`) field or send `thinking: {"type": "adaptive"}`.

See also: [Prompting Claude Opus 5](https://platform.claude.com/docs/en/build-with-claude/prompt-engineering/prompting-claude-opus-5)

**[Claude Opus 4.8](https://platform.claude.com/docs/en/models/opus-4-8/overview)**

The guidance for Claude Opus 4.7 also applies to Claude Opus 4.8. **Start with `xhigh` for coding and agentic use cases**, use `high` for most other intelligence-sensitive workloads, and step down to `medium` or `low` only when you’ve measured that the lower level holds quality on your evals.

The API default is `high`. Set `effort` explicitly to use a different level. The value you pass overrides the default.

When running Claude Opus 4.8 at `xhigh` or `max` effort, set a large `max_tokens` so the model has room to think and act across subagents and tool calls. Starting at 64k tokens and tuning from there is a reasonable default.

See also: [Prompting Claude Opus 4.8](https://platform.claude.com/docs/en/build-with-claude/prompt-engineering/prompting-claude-opus-4-8)

**[Claude Opus 4.7](https://platform.claude.com/docs/en/models/opus-4-7/overview)**

**Start with `xhigh` for coding and agentic use cases**, and use `high` as the minimum for most intelligence-sensitive workloads. Step down to `medium` for cost-sensitive workloads, or up to `max` only when your evals show measurable headroom at `xhigh`.

The API default is `high`. To use `xhigh`, set `effort` explicitly. The value you pass overrides the default.

* **Low effort:** Efficient, but best for short, scoped tasks. Pair `low` with explicit checklists if your task has multiple sections.
* **Medium effort:** The setting for the average workflow where you want good results while reducing costs.
* **High effort:** Advanced use cases that still need a balance of intelligence and token consumption. This is often the best balance of quality and token efficiency.
* **Xhigh effort:** The recommended starting point for coding and agentic work, and for exploratory tasks such as repeated tool calling, detailed web search, and knowledge-base search. Expect meaningfully higher token usage than `high`.
* **Max effort:** Reserve for frontier problems. On most workloads `max` adds significant cost for relatively small quality gains, and on some structured-output or less intelligence-sensitive tasks it can lead to overthinking.

Claude Opus 4.7 also respects effort levels more strictly than Claude Opus 4.6, especially at `low` and `medium`. At lower effort levels, the model scopes its work to what was asked rather than doing more than requested. If you observe shallow reasoning on complex problems with Claude Opus 4.7, raise effort rather than prompting around it. If you must keep effort low for latency, add targeted guidance such as “This task involves multistep reasoning. Think carefully before responding.”

When running Claude Opus 4.7 at `xhigh` or `max` effort, set a large `max_tokens` so the model has room to think and act across subagents and tool calls. Starting at 64k tokens and tuning from there is a reasonable default.

See also: [Prompting best practices](https://platform.claude.com/docs/en/build-with-claude/prompt-engineering/claude-prompting-best-practices)

**[Claude Sonnet 5.5](https://platform.claude.com/docs/en/models/sonnet-5-5/overview)**

Claude Sonnet 5.5 supports all five effort levels, and `high` is the default on the Claude API. Its levels are calibrated differently, so a level doesn’t produce the same amount of thinking as on Claude Sonnet 5. Run a fresh effort sweep on your evals rather than carrying over the setting you used on Claude Sonnet 5.

Start with `high` unless your workload is agentic or latency-sensitive. For agentic coding and multistep tool use, start with `medium` for well-specified tasks and move to `high` for harder or longer ones. For chat and other latency-sensitive work, start with `medium` or `low`. Use `xhigh` or `max` only where your evals show a quality gain.

Set `max_tokens` (java, php: `maxTokens`; csharp, go: `MaxTokens`) with room for thinking and the reply. Thinking counts toward that limit even when the thinking content isn’t returned. For agentic coding, set it to 128,000, the model’s maximum, and stream the response (see [Streaming messages](https://platform.claude.com/docs/en/build-with-claude/streaming)).

To have the model respond without thinking first, send `thinking: {"type": "between_tools"}`, not `"disabled"`. It works at `low`, `medium`, and `high` effort. At `xhigh` or `max` it returns a 400 error, so use adaptive thinking, the default, at those levels. See [Running without up-front thinking](https://platform.claude.com/docs/en/build-with-claude/prompt-engineering/prompting-claude-sonnet-5-5#running-without-up-front-thinking).

On [supported platforms](https://platform.claude.com/docs/en/build-with-claude/effort-per-message#feature-availability), Claude Sonnet 5.5 also supports [changing effort mid-conversation](https://platform.claude.com/docs/en/build-with-claude/effort-per-message) with a per-message `output_config`, which preserves the prompt cache. With `between_tools`, effort can’t change mid-conversation: a per-message `output_config.effort` at a different level returns a 400 error. To vary effort for each turn, use adaptive thinking.

See also: [Prompting Claude Sonnet 5.5](https://platform.claude.com/docs/en/build-with-claude/prompt-engineering/prompting-claude-sonnet-5-5#calibrate-effort)

**[Claude Sonnet 5](https://platform.claude.com/docs/en/models/sonnet-5/overview)**

Claude Sonnet 5 defaults to `high` effort on the Claude API and Claude Code.

* **High effort (default):** Suitable for complex reasoning, coding, and agentic tasks where quality matters more than speed or cost.
* **Xhigh effort:** For the hardest coding and agentic tasks.
* **Medium effort:** Cost-saving step-down from the default. Comparable to Claude Sonnet 4.6 at high effort.
* **Low effort:** For high-volume or latency-sensitive workloads. Suitable for chat and non-coding use cases where faster turnaround is prioritized.
* **Max effort:** For tasks requiring the absolute highest capability with no constraints on token spending.

See also: [Prompting Claude Sonnet 5](https://platform.claude.com/docs/en/build-with-claude/prompt-engineering/prompting-claude-sonnet-5#calibrating-effort-and-thinking-depth)

**[Claude Sonnet 4.6](https://platform.claude.com/docs/en/models/sonnet-4-6/overview)**

Claude Sonnet 4.6 defaults to `high` effort. Set effort explicitly to avoid unexpected latency:

* **Medium effort (recommended):** Best balance of speed, cost, and performance for most applications. Suitable for agentic coding, tool-heavy workflows, and code generation.
* **Low effort:** For high-volume or latency-sensitive workloads. Suitable for chat and non-coding use cases where faster turnaround is prioritized.
* **High effort:** For complex reasoning and tasks where quality matters more than speed or cost.
* **Max effort:** For tasks requiring the absolute highest capability with no constraints on token spending.

See also: [Prompting best practices](https://platform.claude.com/docs/en/build-with-claude/prompt-engineering/claude-prompting-best-practices)

## Effort with tool use

When using tools, the effort parameter affects both the explanations around tool calls and the tool calls themselves. Lower effort levels tend to:

* Combine multiple operations into fewer tool calls
* Make fewer tool calls
* Proceed directly to action without preamble
* Use terse confirmation messages after completion

Higher effort levels might:

* Make more tool calls
* Explain the plan before taking action
* Provide detailed summaries of changes
* Include more comprehensive code comments

## Effort with thinking

The `thinking` parameter controls whether Claude thinks in [thinking blocks](https://platform.claude.com/docs/en/build-with-claude/thinking) before answering; the `effort` parameter controls how much work Claude puts into the whole response, which in adaptive mode includes how often and how deeply it thinks. Don’t pass `adaptive` as an `effort` value: `adaptive` is a thinking mode, not an effort level.

At higher effort levels, Claude thinks more readily and at greater length. In a tool-use loop, follow-up requests that only process tool results can still skip thinking at any level. At lower levels, Claude can skip thinking entirely for simpler problems. See [Thinking and effort](https://platform.claude.com/docs/en/build-with-claude/thinking/reference/configuration#thinking-and-effort) for full guidance on how the two controls work together.

On Claude Opus 4.5, the only extended-thinking-only model that supports effort, it works alongside [`budget_tokens`](https://platform.claude.com/docs/en/build-with-claude/extended-thinking): set the effort level for your task, then set the thinking token budget based on how much reasoning depth the task needs.

Claude Opus 4.5 is deprecated on [Anthropic-operated platforms](https://platform.claude.com/docs/en/about-claude/model-deprecations#overview). For the retirement date and the recommended replacement, see [Model deprecations](https://platform.claude.com/docs/en/about-claude/model-deprecations#2026-11-23-claude-opus-4-5-model). [Partner-operated platforms](https://platform.claude.com/docs/en/about-claude/model-deprecations#overview) set their own retirement schedules.

For per-model thinking availability, see the [per-model configuration table](https://platform.claude.com/docs/en/build-with-claude/thinking/reference/configuration#thinking-types-by-model). Effort works with or without thinking. See [How effort works](https://platform.claude.com/docs/en/build-with-claude/effort#how-effort-works).

## Change effort mid-conversation

You can run later turns of a conversation at a different effort level in two ways. A per-message effort change keeps the prompt cache. A new top-level value on the next request can invalidate all or part of the prompt cache.

### Per-message effort

[Per-message effort](https://platform.claude.com/docs/en/build-with-claude/effort-per-message) sets a new level with a `system` message in `messages`.

### Top-level effort on the next request

The top-level `output_config.effort` applies to the whole request. To run a later part of a conversation at a different level, set the new value on the next request. Because top-level effort shapes the rendered prompt, changing it between requests can invalidate cached prefixes from earlier turns. If you rely on [prompt caching](https://platform.claude.com/docs/en/build-with-claude/prompt-caching) across a long session and your model doesn’t support per-message effort, pick an effort level at the start and keep it constant.

## Best practices

1. **Set effort explicitly:** The [default differs by model](https://platform.claude.com/docs/en/build-with-claude/effort#models-that-default-to-medium), and the [right starting point](https://platform.claude.com/docs/en/build-with-claude/effort#recommended-effort-levels) depends on your model and workload.
2. **Match the level to the task:** Use `low` for simple or speed-sensitive tasks, where it can significantly reduce response times and costs. Agentic coding and complex reasoning benefit from higher levels.
3. **Test your use case:** The impact of effort levels varies by task type. Evaluate performance on your specific use cases before deploying.
4. **Hold top-level effort constant within cached conversations:** Changing it between requests can [invalidate all or part of the prompt cache](https://platform.claude.com/docs/en/build-with-claude/thinking/reference/context-and-caching#prompt-caching). To vary the level and keep the cache, use [per-message effort](https://platform.claude.com/docs/en/build-with-claude/effort-per-message) on a [model that supports it](https://platform.claude.com/docs/en/build-with-claude/effort-per-message#feature-availability).

## Next steps

<CardGroup>
  <Card title="Task budgets" icon="gauge" href="https://platform.claude.com/docs/en/build-with-claude/task-budgets">
    Give Claude an advisory token budget for the full agentic loop to help the model self-regulate on long agentic tasks.
  </Card>

  <Card title="Adaptive thinking" icon="compass" href="https://platform.claude.com/docs/en/build-with-claude/thinking/adaptive">
    Understand adaptive thinking, where Claude determines when and how much to think, and steer it with effort and prompting.
  </Card>

  <Card title="Thinking" icon="brain" href="https://platform.claude.com/docs/en/build-with-claude/thinking">
    Understand how thinking works, when Claude thinks by default, and how thinking interacts with effort.
  </Card>
</CardGroup>

## Availability

Effort is available on select models and eligible for zero data retention and HIPAA readiness.

### API support

* **[Messages API](https://platform.claude.com/docs/en/build-with-claude/working-with-messages)**: Always on. Set `output_config.effort` on the request. With no value, the model’s default level applies.
* **[Managed Agents](https://platform.claude.com/docs/en/managed-agents/overview)**: Always on. Set `effort` on the agent’s model object, or in a session’s model override. With no value, a default level applies, which for some models differs from the Messages API default.

#### Claude API

| API | Status | Models |
| ----- | ----- | ----- |
| [Messages API](https://platform.claude.com/docs/en/build-with-claude/working-with-messages) | Available | [Claude Fable 5.2](https://platform.claude.com/docs/en/models/fable-5-2/overview), [Claude Mythos 5.2](https://platform.claude.com/docs/en/models/mythos-5-2/overview), [Claude Fable 5.1](https://platform.claude.com/docs/en/models/fable-5-1/overview), [Claude Mythos 5.1](https://platform.claude.com/docs/en/models/mythos-5-1/overview), [Claude Fable 5](https://platform.claude.com/docs/en/models/fable-5/overview), [Claude Mythos 5](https://platform.claude.com/docs/en/models/mythos-5/overview), Claude Mythos Preview, [Claude Opus 5.6](https://platform.claude.com/docs/en/models/opus-5-6/overview), [Claude Opus 5.5](https://platform.claude.com/docs/en/models/opus-5-5/overview), [Claude Opus 5](https://platform.claude.com/docs/en/models/opus-5/overview), [Claude Opus 4.8](https://platform.claude.com/docs/en/models/opus-4-8/overview), [Claude Opus 4.7](https://platform.claude.com/docs/en/models/opus-4-7/overview), [Claude Opus 4.6](https://platform.claude.com/docs/en/models/opus-4-6/overview), [Claude Opus 4.5](https://platform.claude.com/docs/en/models/opus-4-5/overview), [Claude Sonnet 5.6](https://platform.claude.com/docs/en/models/sonnet-5-6/overview), [Claude Sonnet 5.5](https://platform.claude.com/docs/en/models/sonnet-5-5/overview), [Claude Sonnet 5](https://platform.claude.com/docs/en/models/sonnet-5/overview), [Claude Sonnet 4.6](https://platform.claude.com/docs/en/models/sonnet-4-6/overview), [Claude Haiku 5.5](https://platform.claude.com/docs/en/models/haiku-5-5/overview) |
| [Managed Agents](https://platform.claude.com/docs/en/managed-agents/overview) | Available | Claude Fable 5.2, Claude Mythos 5.2, Claude Fable 5.1, Claude Mythos 5.1, Claude Fable 5, Claude Mythos 5, Claude Mythos Preview, Claude Opus 5.6, Claude Opus 5.5, Claude Opus 5, Claude Opus 4.8, Claude Opus 4.7, Claude Opus 4.6, Claude Opus 4.5, Claude Sonnet 5.6, Claude Sonnet 5.5, Claude Sonnet 5, Claude Sonnet 4.6, Claude Haiku 5.5 |

#### [Amazon Bedrock](https://platform.claude.com/docs/en/build-with-claude/claude-in-amazon-bedrock)

| API | Status | Models |
| ----- | ----- | ----- |
| [Messages API](https://platform.claude.com/docs/en/build-with-claude/working-with-messages) | Available | Claude Fable 5.1, Claude Mythos 5.1, Claude Fable 5, Claude Mythos 5, Claude Opus 5.5, Claude Opus 5, Claude Opus 4.8, Claude Opus 4.7, Claude Sonnet 5.5, Claude Sonnet 5, Claude Haiku 5.5 |
| [Managed Agents](https://platform.claude.com/docs/en/managed-agents/overview) | Available | Claude Fable 5.2, Claude Mythos 5.2, Claude Fable 5.1, Claude Mythos 5.1, Claude Fable 5, Claude Opus 5.6, Claude Opus 5.5, Claude Opus 5, Claude Opus 4.8, Claude Opus 4.7, Claude Opus 4.6, Claude Opus 4.5, Claude Sonnet 5.6, Claude Sonnet 5.5, Claude Sonnet 5, Claude Sonnet 4.6, Claude Haiku 5.5 |

#### [Amazon Bedrock (bedrock-runtime)](https://platform.claude.com/docs/en/build-with-claude/claude-on-amazon-bedrock-legacy)

| API | Status | Models |
| ----- | ----- | ----- |
| [Messages API](https://platform.claude.com/docs/en/build-with-claude/working-with-messages) | Available | Claude Fable 5.2, Claude Mythos 5.2, Claude Fable 5.1, Claude Mythos 5.1, Claude Fable 5, Claude Opus 5.6, Claude Opus 5.5, Claude Opus 5, Claude Opus 4.8, Claude Opus 4.7, Claude Opus 4.6, Claude Opus 4.5, Claude Sonnet 5.6, Claude Sonnet 5.5, Claude Sonnet 5, Claude Sonnet 4.6, Claude Haiku 5.5 |

#### [Claude Platform on AWS](https://platform.claude.com/docs/en/build-with-claude/claude-platform-on-aws)

| API | Status | Models |
| ----- | ----- | ----- |
| [Messages API](https://platform.claude.com/docs/en/build-with-claude/working-with-messages) | Available | Claude Fable 5.2, Claude Fable 5.1, Claude Fable 5, Claude Opus 5.6, Claude Opus 5.5, Claude Opus 5, Claude Opus 4.8, Claude Opus 4.7, Claude Opus 4.6, Claude Opus 4.5, Claude Sonnet 5.6, Claude Sonnet 5.5, Claude Sonnet 5, Claude Sonnet 4.6, Claude Haiku 5.5 |
| [Managed Agents](https://platform.claude.com/docs/en/managed-agents/overview) | Available | Claude Fable 5.2, Claude Fable 5.1, Claude Fable 5, Claude Opus 5.6, Claude Opus 5.5, Claude Opus 5, Claude Opus 4.8, Claude Opus 4.7, Claude Opus 4.6, Claude Opus 4.5, Claude Sonnet 5.6, Claude Sonnet 5.5, Claude Sonnet 5, Claude Sonnet 4.6, Claude Haiku 5.5 |

#### [Claude Models on Google Cloud (Anthropic managed)](https://platform.claude.com/docs/en/build-with-claude/claude-models-on-google-cloud/anthropic-managed)

| API | Status | Models |
| ----- | ----- | ----- |
| [Messages API](https://platform.claude.com/docs/en/build-with-claude/working-with-messages) | Available | Claude Fable 5.2, Claude Mythos 5.2, Claude Fable 5.1, Claude Mythos 5.1, Claude Fable 5, Claude Mythos 5, Claude Opus 5.6, Claude Opus 5.5, Claude Opus 5, Claude Opus 4.8, Claude Opus 4.7, Claude Opus 4.6, Claude Opus 4.5, Claude Sonnet 5.6, Claude Sonnet 5.5, Claude Sonnet 5, Claude Sonnet 4.6, Claude Haiku 5.5 |
| [Managed Agents](https://platform.claude.com/docs/en/managed-agents/overview) | Available | Claude Fable 5.2, Claude Mythos 5.2, Claude Fable 5.1, Claude Mythos 5.1, Claude Fable 5, Claude Mythos 5, Claude Opus 5.6, Claude Opus 5.5, Claude Opus 5, Claude Opus 4.8, Claude Opus 4.7, Claude Opus 4.6, Claude Opus 4.5, Claude Sonnet 5.6, Claude Sonnet 5.5, Claude Sonnet 5, Claude Sonnet 4.6, Claude Haiku 5.5 |

#### [Claude Models on Google Cloud (Google managed)](https://platform.claude.com/docs/en/build-with-claude/claude-models-on-google-cloud/google-managed), [Microsoft Foundry (hosted on Anthropic)](https://platform.claude.com/docs/en/build-with-claude/claude-in-microsoft-foundry)

| API | Status | Models |
| ----- | ----- | ----- |
| [Messages API](https://platform.claude.com/docs/en/build-with-claude/working-with-messages) | Available | Claude Fable 5.2, Claude Mythos 5.2, Claude Fable 5.1, Claude Mythos 5.1, Claude Fable 5, Claude Mythos 5, Claude Opus 5.6, Claude Opus 5.5, Claude Opus 5, Claude Opus 4.8, Claude Opus 4.7, Claude Opus 4.6, Claude Opus 4.5, Claude Sonnet 5.6, Claude Sonnet 5.5, Claude Sonnet 5, Claude Sonnet 4.6, Claude Haiku 5.5 |

#### [Microsoft Foundry (hosted on Azure)](https://platform.claude.com/docs/en/build-with-claude/claude-in-microsoft-foundry)

| API | Status | Models |
| ----- | ----- | ----- |
| [Messages API](https://platform.claude.com/docs/en/build-with-claude/working-with-messages) | Available | Claude Opus 5.5, Claude Opus 5, Claude Opus 4.8, Claude Sonnet 5.6, Claude Sonnet 5.5, Claude Sonnet 5, Claude Haiku 5.5 |

### Data handling

[Data handling overview](https://platform.claude.com/docs/en/manage-claude/api-and-data-retention#feature-eligibility)

| Item | Zero data retention | HIPAA |
| ----- | ----- | ----- |
| Status | Eligible (restrictions apply to [Covered Models](https://platform.claude.com/docs/en/manage-claude/api-and-data-retention#model-specific-data-retention-requirements)) | Eligible |

Applicable endpoints:

* `/v1/messages` with `effort`