---
title: Thinking
url: https://platform.claude.com/docs/en/build-with-claude/thinking
description: Let Claude reason through a problem before it answers, and choose how much of that reasoning you see.
featureMetadata:
  status: stable
  zdr:
    eligibility: eligible
    note: Restrictions apply to [Covered Models](https://platform.claude.com/docs/en/manage-claude/api-and-data-retention#model-specific-data-retention-requirements).
  supportedModels:
    - claude-fable-5-2
    - claude-mythos-5-2
    - claude-fable-5-1
    - claude-mythos-5-1
    - claude-fable-5
    - claude-mythos-5
    - claude-mythos-preview
    - claude-opus-5-6
    - claude-opus-5-5
    - claude-opus-5
    - claude-sonnet-5-6
    - claude-sonnet-5-5
    - claude-sonnet-5
    - claude-haiku-5-5
    - claude-haiku-4-5-20251001
    - claude-opus-4-8
    - claude-opus-4-7
    - claude-opus-4-6
    - claude-sonnet-4-6
    - claude-opus-4-5-20251101
  supportedPlatforms:
    Claude API: stable
    Amazon Bedrock: stable
    Amazon Bedrock (bedrock-runtime): stable
    Claude Platform on AWS: stable
    Claude Models on Google Cloud (Anthropic managed): stable
    Claude Models on Google Cloud (Google managed): stable
    Microsoft Foundry: stable
---

**API support**: Usage differs by product.

* **Messages API**: On by default. `thinking: {"type": "disabled"}` turns it off on models that accept that value. Where it is off by default, set `thinking` to turn it on.
* **Managed Agents**: Always on. Managed Agents sets the thinking configuration; the agent definition has no `thinking` field.

Let Claude help you with this page

Add to my project:

```text
/claude-api handle thinking blocks correctly in this project, as https://platform.claude.com/docs/en/build-with-claude/thinking describes
```

Explain it:

```text
Read https://platform.claude.com/docs/en/build-with-claude/thinking and explain what thinking is and how it would help my app
```

Thinking lets Claude work through a problem before it answers, the way a person uses scratch paper. Claude determines how much thinking each request needs and keeps that work apart from the answer. Tasks with several steps, such as debugging, analysis, and agent work, gain the most from it.

## When to adjust thinking

Adjust thinking when you:

* Want to see how Claude reached an answer
* Get shallow answers to hard questions
* Pay for more reasoning than routine requests need
* Run long agent tasks, and users can’t tell what’s happening

By default, Claude thinks when a request calls for it, and the response leaves out the text of that thinking. Keep the default when you show only answers, and their quality and cost meet your needs. Use [fast mode](https://platform.claude.com/docs/en/build-with-claude/fast-mode) when you want the same response written sooner.

## What thinking does

Claude writes a response one token at a time, and a token is a word or part of one. Without thinking, the first words are already the answer. Claude has no room to test an idea or catch a mistake first.

Thinking gives Claude that room. Before it answers, Claude restates the problem, tests approaches, checks results, and drops paths that don’t hold up. Then, it writes the answer from that work. Thinking doesn’t add facts: Claude still works from your prompt, tool results, and its training.

![Conversation: Claude compares both orders in a thinking block, then gives the answer in its own block](https://platform.claude.com/docs/images/thinking-conversation.svg)

A conversation in three parts. The user asks whether a 25% discount or a $15 coupon should come first on a $120 jacket with 8% tax. In a thinking block, Claude works out both orders: the discount first gives $75.00, and the coupon first gives $78.75. Then, in its own block, Claude answers: apply the discount first, and pay $81.00.

The amount of thinking adapts to the request. With [adaptive thinking](https://platform.claude.com/docs/en/build-with-claude/thinking/adaptive), Claude thinks little or not at all about a one-fact question, and at length about a tricky bug. When it uses tools, Claude can also think after each result, which is [interleaved thinking](https://platform.claude.com/docs/en/build-with-claude/thinking/interleaved).

The thinking comes back in thinking blocks, ahead of the answer. A block holds a summary or no text, never the raw thinking. It also holds a signature, an encrypted copy of the full thinking that Claude can pick up in a later turn.

## Get a response with thinking

Set `thinking` to `{"type": "adaptive"}` and read the response by block type, because the first block isn’t always the answer. Thinking counts toward `max_tokens`, so leave room for both.

<CodeGroup>
  ```bash cURL wrap
  # The token comes from ant auth login. A workload or key holder sends its own credential.
  curl https://api.anthropic.com/v1/messages \
    -H "Authorization: Bearer $(ant auth print-credentials --access-token)" \
    -H "anthropic-version: 2026-10-21" \
    -H "content-type: application/json" \
    -d '{
      "model": "claude-opus-5-6",
      "max_tokens": 16000,
      "thinking": {"type": "adaptive"},
      "messages": [{
        "role": "user",
        "content": "A $120 jacket is 25% off, and I have a $15 coupon. Sales tax is 8%. Which should the store apply first for the lowest total, and what do I pay?"
      }]
    }'
  ```

  ```bash CLI
  ant messages create <<'YAML'
  model: claude-opus-5-6
  max_tokens: 16000
  thinking:
    type: adaptive
  messages:
    - role: user
      content: >-
        A $120 jacket is 25% off, and I have a $15 coupon. Sales
        tax is 8%. Which should the store apply first for the
        lowest total, and what do I pay?
  YAML
  ```

  ```python Python
  client = anthropic.Anthropic()

  prompt = (
      "A $120 jacket is 25% off, and I have a $15 coupon. Sales "
      "tax is 8%. Which should the store apply first for the "
      "lowest total, and what do I pay?"
  )

  response = client.messages.create(
      model="claude-opus-5-6",
      max_tokens=16000,
      thinking={"type": "adaptive"},
      messages=[{"role": "user", "content": prompt}],
  )

  for block in response.content:
      if block.type == "text":
          print(block.text)
  ```

  ```typescript TypeScript
  const client = new Anthropic();

  const prompt =
    "A $120 jacket is 25% off, and I have a $15 coupon. Sales " +
    "tax is 8%. Which should the store apply first for the " +
    "lowest total, and what do I pay?";

  const response = await client.messages.create({
    model: "claude-opus-5-6",
    max_tokens: 16000,
    thinking: { type: "adaptive" },
    messages: [{ role: "user", content: prompt }]
  });

  for (const block of response.content) {
    if (block.type === "text") {
      console.log(block.text);
    }
  }
  ```

  ```csharp C#
  AnthropicClient client = new();

  var prompt =
      "A $120 jacket is 25% off, and I have a $15 coupon. Sales "
      + "tax is 8%. Which should the store apply first for the "
      + "lowest total, and what do I pay?";

  var response = await client.Messages.Create(new MessageCreateParams
  {
      Model = Model.ClaudeOpus5_6,
      MaxTokens = 16000,
      Thinking = new ThinkingConfigAdaptive(),
      Messages = [new UserMessageParam { Content = prompt }],
  });

  foreach (var block in response.Content)
  {
      if (block.TryPickText(out var text))
      {
          Console.WriteLine(text.Text);
      }
  }
  ```

  ```go Go
  client := anthropic.NewClient()

  prompt := "A $120 jacket is 25% off, and I have a $15 coupon. Sales " +
  	"tax is 8%. Which should the store apply first for the " +
  	"lowest total, and what do I pay?"

  params := anthropic.MessageNewParams{
  	Model:     anthropic.ModelClaudeOpus5_6,
  	MaxTokens: 16000,
  	Thinking: anthropic.ThinkingConfigParamUnion{
  		OfAdaptive: &anthropic.ThinkingConfigAdaptiveParam{},
  	},
  	Messages: []anthropic.MessageParam{
  		anthropic.NewUserMessage(anthropic.NewTextBlock(prompt)),
  	},
  }
  response, err := client.Messages.New(context.Background(), params)
  if err != nil {
  	log.Fatal(err)
  }

  for _, block := range response.Content {
  	if text, ok := block.AsAny().(anthropic.TextBlock); ok {
  		fmt.Println(text.Text)
  	}
  }
  ```

  ```java Java
  AnthropicClient client = AnthropicOkHttpClient.fromEnv();

  String prompt = "A $120 jacket is 25% off, and I have a $15 coupon. Sales "
      + "tax is 8%. Which should the store apply first for the "
      + "lowest total, and what do I pay?";

  MessageCreateParams params = MessageCreateParams.builder()
      .model(Model.CLAUDE_OPUS_5_6)
      .maxTokens(16000L)
      .thinking(ThinkingConfigAdaptive.builder().build())
      .addUserMessage(prompt)
      .build();

  Message response = client.messages().create(params);

  for (var block : response.content()) {
      block.text().ifPresent(text -> IO.println(text.text()));
  }
  ```

  ```php PHP
  $client = new Client();

  $prompt = 'A $120 jacket is 25% off, and I have a $15 coupon. Sales '
      . 'tax is 8%. Which should the store apply first for the '
      . 'lowest total, and what do I pay?';

  $response = $client->messages->create(
      model: Model::CLAUDE_OPUS_5_6,
      maxTokens: 16000,
      thinking: ['type' => 'adaptive'],
      messages: [['role' => 'user', 'content' => $prompt]],
  );

  foreach ($response->content as $block) {
      if ($block instanceof \Anthropic\Messages\TextBlock) {
          echo $block->text, PHP_EOL;
      }
  }
  ```

  ```ruby Ruby
  client = Anthropic::Client.new

  prompt = "A $120 jacket is 25% off, and I have a $15 coupon. Sales " \
    "tax is 8%. Which should the store apply first for the " \
    "lowest total, and what do I pay?"

  response = client.messages.create(
    model: Anthropic::Model::CLAUDE_OPUS_5_6,
    max_tokens: 16_000,
    thinking: {type: :adaptive},
    messages: [{role: "user", content: prompt}]
  )

  response.content.each do |block|
    puts block.text if block.is_a?(Anthropic::Models::TextBlock)
  end
  ```

  ```rust Rust
  let client = Client::from_env()?;

  let prompt = "A $120 jacket is 25% off, and I have a $15 coupon. Sales \
      tax is 8%. Which should the store apply first for the \
      lowest total, and what do I pay?";

  let params = MessageCreateParams::builder()
      .model(Model::ClaudeOpus5_6)
      .max_tokens(16_000)
      .messages([MessageParam::user(prompt)])
      .thinking(ThinkingConfigAdaptive::new())
      .build();
  let response = client.messages().create(params).await?;

  // text() joins the text blocks and skips the other block types
  println!("{}", response.text());
  ```
</CodeGroup>

```json Response wrap
{
  "content": [
    {
      "type": "thinking",
      "thinking": "",
      "signature": "EosnCkYICxIMMb3LzNrMu..."
    },
    {
      "type": "text",
      "text": "**Apply the 25% discount first, then the $15 coupon.** You'll pay **$81.00**. ..."
    }
  ]
}
```

The thinking block has a signature and no text, because the text is hidden by default.

## Show a summary of the thinking

Set `display` to `"summarized"` to fill each thinking block with a readable summary. Use the summary to show users Claude’s reasoning or to debug a prompt. The cost is the same with or without it.

<CodeGroup>
  ```bash cURL wrap
  curl https://api.anthropic.com/v1/messages \
    -H "Authorization: Bearer $(ant auth print-credentials --access-token)" \
    -H "anthropic-version: 2026-10-21" \
    -H "content-type: application/json" \
    -d '{
      "model": "claude-opus-5-6",
      "max_tokens": 16000,
      "thinking": {"type": "adaptive", "display": "summarized"},
      "messages": [{
        "role": "user",
        "content": "A $120 jacket is 25% off, and I have a $15 coupon. Sales tax is 8%. Which should the store apply first for the lowest total, and what do I pay?"
      }]
    }'
  ```

  ```bash CLI
  ant messages create <<'YAML'
  model: claude-opus-5-6
  max_tokens: 16000
  thinking:
    type: adaptive
    display: summarized
  messages:
    - role: user
      content: >-
        A $120 jacket is 25% off, and I have a $15 coupon. Sales
        tax is 8%. Which should the store apply first for the
        lowest total, and what do I pay?
  YAML
  ```

  ```python Python
  client = anthropic.Anthropic()

  prompt = (
      "A $120 jacket is 25% off, and I have a $15 coupon. Sales "
      "tax is 8%. Which should the store apply first for the "
      "lowest total, and what do I pay?"
  )

  response = client.messages.create(
      model="claude-opus-5-6",
      max_tokens=16000,
      thinking={"type": "adaptive", "display": "summarized"},
      messages=[{"role": "user", "content": prompt}],
  )

  for block in response.content:
      match block.type:
          case "thinking":
              print(f"Thinking: {block.thinking}\n")
          case "text":
              print(f"Answer: {block.text}")
  ```

  ```typescript TypeScript
  const client = new Anthropic();

  const prompt =
    "A $120 jacket is 25% off, and I have a $15 coupon. Sales " +
    "tax is 8%. Which should the store apply first for the " +
    "lowest total, and what do I pay?";

  const response = await client.messages.create({
    model: "claude-opus-5-6",
    max_tokens: 16000,
    thinking: { type: "adaptive", display: "summarized" },
    messages: [{ role: "user", content: prompt }]
  });

  for (const block of response.content) {
    switch (block.type) {
      case "thinking":
        console.log(`Thinking: ${block.thinking}\n`);
        break;
      case "text":
        console.log(`Answer: ${block.text}`);
        break;
    }
  }
  ```

  ```csharp C#
  AnthropicClient client = new();

  var prompt =
      "A $120 jacket is 25% off, and I have a $15 coupon. Sales "
      + "tax is 8%. Which should the store apply first for the "
      + "lowest total, and what do I pay?";

  var response = await client.Messages.Create(new MessageCreateParams
  {
      Model = Model.ClaudeOpus5_6,
      MaxTokens = 16000,
      Thinking = new ThinkingConfigAdaptive { Display = Display.Summarized },
      Messages = [new UserMessageParam { Content = prompt }],
  });

  foreach (var block in response.Content)
  {
      if (block.TryPickThinking(out var thinking))
      {
          Console.WriteLine($"Thinking: {thinking.Thinking}\n");
      }
      else if (block.TryPickText(out var text))
      {
          Console.WriteLine($"Answer: {text.Text}");
      }
  }
  ```

  ```go Go
  client := anthropic.NewClient()

  prompt := "A $120 jacket is 25% off, and I have a $15 coupon. Sales " +
  	"tax is 8%. Which should the store apply first for the " +
  	"lowest total, and what do I pay?"

  params := anthropic.MessageNewParams{
  	Model:     anthropic.ModelClaudeOpus5_6,
  	MaxTokens: 16000,
  	Thinking: anthropic.ThinkingConfigParamUnion{
  		OfAdaptive: &anthropic.ThinkingConfigAdaptiveParam{
  			Display: anthropic.ThinkingConfigAdaptiveDisplaySummarized,
  		},
  	},
  	Messages: []anthropic.MessageParam{
  		anthropic.NewUserMessage(anthropic.NewTextBlock(prompt)),
  	},
  }
  response, err := client.Messages.New(context.Background(), params)
  if err != nil {
  	log.Fatal(err)
  }

  for _, block := range response.Content {
  	switch block := block.AsAny().(type) {
  	case anthropic.ThinkingBlock:
  		fmt.Printf("Thinking: %s\n\n", block.Thinking)
  	case anthropic.TextBlock:
  		fmt.Printf("Answer: %s\n", block.Text)
  	}
  }
  ```

  ```java Java
  AnthropicClient client = AnthropicOkHttpClient.fromEnv();

  String prompt = "A $120 jacket is 25% off, and I have a $15 coupon. Sales "
      + "tax is 8%. Which should the store apply first for the "
      + "lowest total, and what do I pay?";

  MessageCreateParams params = MessageCreateParams.builder()
      .model(Model.CLAUDE_OPUS_5_6)
      .maxTokens(16000L)
      .thinking(ThinkingConfigAdaptive.builder()
          .display(ThinkingConfigAdaptive.Display.SUMMARIZED)
          .build())
      .addUserMessage(prompt)
      .build();

  Message response = client.messages().create(params);

  for (var block : response.content()) {
      block.thinking().ifPresent(thinking ->
          IO.println("Thinking: " + thinking.thinking() + "\n"));
      block.text().ifPresent(text -> IO.println("Answer: " + text.text()));
  }
  ```

  ```php PHP
  $client = new Client();

  $prompt = 'A $120 jacket is 25% off, and I have a $15 coupon. Sales '
      . 'tax is 8%. Which should the store apply first for the '
      . 'lowest total, and what do I pay?';

  $response = $client->messages->create(
      model: Model::CLAUDE_OPUS_5_6,
      maxTokens: 16000,
      thinking: ['type' => 'adaptive', 'display' => 'summarized'],
      messages: [['role' => 'user', 'content' => $prompt]],
  );

  foreach ($response->content as $block) {
      switch (true) {
          case $block instanceof \Anthropic\Messages\ThinkingBlock:
              echo "Thinking: {$block->thinking}\n\n";
              break;
          case $block instanceof \Anthropic\Messages\TextBlock:
              echo "Answer: {$block->text}\n";
              break;
      }
  }
  ```

  ```ruby Ruby
  client = Anthropic::Client.new

  prompt = "A $120 jacket is 25% off, and I have a $15 coupon. Sales " \
    "tax is 8%. Which should the store apply first for the " \
    "lowest total, and what do I pay?"

  response = client.messages.create(
    model: Anthropic::Model::CLAUDE_OPUS_5_6,
    max_tokens: 16_000,
    thinking: {type: :adaptive, display: :summarized},
    messages: [{role: "user", content: prompt}]
  )

  response.content.each do |block|
    case block
    when Anthropic::Models::ThinkingBlock
      puts "Thinking: #{block.thinking}\n\n"
    when Anthropic::Models::TextBlock
      puts "Answer: #{block.text}"
    end
  end
  ```

  ```rust Rust
  let client = Client::from_env()?;

  let prompt = "A $120 jacket is 25% off, and I have a $15 coupon. Sales \
      tax is 8%. Which should the store apply first for the \
      lowest total, and what do I pay?";

  let params = MessageCreateParams::builder()
      .model(Model::ClaudeOpus5_6)
      .max_tokens(16_000)
      .messages([MessageParam::user(prompt)])
      .thinking(ThinkingConfigAdaptive::new().display(ThinkingDisplayMode::Summarized))
      .build();
  let response = client.messages().create(params).await?;

  for block in &response.content {
      match block {
          ContentBlock::Thinking(block) => {
              println!("Thinking: {}\n", block.thinking)
          }
          ContentBlock::Text(block) => println!("Answer: {}", block.text),
          _ => {}
      }
  }
  ```
</CodeGroup>

To show the summary in a stream, follow [Streaming thinking summaries](https://platform.claude.com/docs/en/build-with-claude/thinking/examples/streaming-thinking-summaries). On Claude Opus 5.6 and Claude Sonnet 5.6, it [arrives after the reasoning ends](https://platform.claude.com/docs/en/build-with-claude/thinking/reference/blocks#summaries-that-dont-stream). To show a short status line while Claude thinks, use [thinking titles](https://platform.claude.com/docs/en/build-with-claude/thinking/titles).

## Tune how much Claude thinks

Adjust [effort](https://platform.claude.com/docs/en/build-with-claude/effort) to change how readily and how deeply Claude thinks. Raise it when answers are shallow and lower it when routine requests cost too much or take too long. For one hard or routine turn, [steer thinking from the prompt](https://platform.claude.com/docs/en/build-with-claude/thinking/adaptive#steer-thinking-from-the-prompt).

## Continue the conversation

Add the whole response to `messages`, thinking blocks included, so that Claude keeps its earlier reasoning. Send the blocks unchanged, even the empty ones. The blocks are required when you return tool results, under the rules in [Thinking with tool use](https://platform.claude.com/docs/en/build-with-claude/thinking/reference/tool-use).

<CodeGroup exclude="shell">
  ```python Python
  client = anthropic.Anthropic()

  messages: list[MessageParam] = [
      {
          "role": "user",
          "content": "A $120 jacket is 25% off, and I have a $15 coupon. "
          "Sales tax is 8%. Which should the store apply first for "
          "the lowest total, and what do I pay?",
      }
  ]

  first = client.messages.create(
      model="claude-opus-5-6",
      max_tokens=16000,
      thinking={"type": "adaptive"},
      messages=messages,
  )

  messages.append({"role": "assistant", "content": first.content})
  messages.append({"role": "user", "content": "What if the coupon is $30?"})

  second = client.messages.create(
      model="claude-opus-5-6",
      max_tokens=16000,
      thinking={"type": "adaptive"},
      messages=messages,
  )

  for block in second.content:
      if block.type == "text":
          print(block.text)
  ```

  ```typescript TypeScript
  const client = new Anthropic();

  const messages: Anthropic.MessageParam[] = [
    {
      role: "user",
      content:
        "A $120 jacket is 25% off, and I have a $15 coupon. " +
        "Sales tax is 8%. Which should the store apply first for " +
        "the lowest total, and what do I pay?"
    }
  ];

  const first = await client.messages.create({
    model: "claude-opus-5-6",
    max_tokens: 16000,
    thinking: { type: "adaptive" },
    messages
  });

  messages.push({ role: "assistant", content: first.content });
  messages.push({ role: "user", content: "What if the coupon is $30?" });

  const second = await client.messages.create({
    model: "claude-opus-5-6",
    max_tokens: 16000,
    thinking: { type: "adaptive" },
    messages
  });

  for (const block of second.content) {
    if (block.type === "text") {
      console.log(block.text);
    }
  }
  ```

  ```csharp C#
  AnthropicClient client = new();

  List<MessageParam> messages =
  [
      new UserMessageParam
      {
          Content = "A $120 jacket is 25% off, and I have a $15 coupon. "
              + "Sales tax is 8%. Which should the store apply first for "
              + "the lowest total, and what do I pay?",
      },
  ];

  Task<Message> Send() => client.Messages.Create(new MessageCreateParams
  {
      Model = Model.ClaudeOpus5_6,
      MaxTokens = 16000,
      Thinking = new ThinkingConfigAdaptive(),
      Messages = messages,
  });

  var first = await Send();

  messages.Add(new AssistantMessageParam
  {
      Content = first.Content
          .Select(block => new ContentBlockParam(block.Json))
          .ToList(),
  });
  messages.Add(new UserMessageParam { Content = "What if the coupon is $30?" });

  var second = await Send();

  foreach (var block in second.Content)
  {
      if (block.TryPickText(out var text))
      {
          Console.WriteLine(text.Text);
      }
  }
  ```

  ```go Go
  client := anthropic.NewClient()

  prompt := "A $120 jacket is 25% off, and I have a $15 coupon. " +
  	"Sales tax is 8%. Which should the store apply first for " +
  	"the lowest total, and what do I pay?"

  params := anthropic.MessageNewParams{
  	Model:     anthropic.ModelClaudeOpus5_6,
  	MaxTokens: 16000,
  	Thinking: anthropic.ThinkingConfigParamUnion{
  		OfAdaptive: &anthropic.ThinkingConfigAdaptiveParam{},
  	},
  	Messages: []anthropic.MessageParam{
  		anthropic.NewUserMessage(anthropic.NewTextBlock(prompt)),
  	},
  }

  first, err := client.Messages.New(context.Background(), params)
  if err != nil {
  	log.Fatal(err)
  }

  params.Messages = append(params.Messages,
  	first.ToParam(),
  	anthropic.NewUserMessage(
  		anthropic.NewTextBlock("What if the coupon is $30?"),
  	),
  )

  second, err := client.Messages.New(context.Background(), params)
  if err != nil {
  	log.Fatal(err)
  }

  for _, block := range second.Content {
  	if text, ok := block.AsAny().(anthropic.TextBlock); ok {
  		fmt.Println(text.Text)
  	}
  }
  ```

  ```java Java
  AnthropicClient client = AnthropicOkHttpClient.fromEnv();

  MessageCreateParams.Builder params = MessageCreateParams.builder()
      .model(Model.CLAUDE_OPUS_5_6)
      .maxTokens(16000L)
      .thinking(ThinkingConfigAdaptive.builder().build())
      .addUserMessage("A $120 jacket is 25% off, and I have a $15 coupon. "
          + "Sales tax is 8%. Which should the store apply first for "
          + "the lowest total, and what do I pay?");

  Message first = client.messages().create(params.build());

  params.addMessage(first);
  params.addUserMessage("What if the coupon is $30?");

  Message second = client.messages().create(params.build());

  for (var block : second.content()) {
      block.text().ifPresent(text -> IO.println(text.text()));
  }
  ```

  ```php PHP
  $client = new Client();

  $messages = [
      [
          'role' => 'user',
          'content' => 'A $120 jacket is 25% off, and I have a $15 coupon. '
              . 'Sales tax is 8%. Which should the store apply first for '
              . 'the lowest total, and what do I pay?',
      ],
  ];

  $first = $client->messages->create(
      model: Model::CLAUDE_OPUS_5_6,
      maxTokens: 16000,
      thinking: ['type' => 'adaptive'],
      messages: $messages,
  );

  $messages[] = AssistantMessageParam::fromArray(['content' => $first->content]);
  $messages[] = ['role' => 'user', 'content' => 'What if the coupon is $30?'];

  $second = $client->messages->create(
      model: Model::CLAUDE_OPUS_5_6,
      maxTokens: 16000,
      thinking: ['type' => 'adaptive'],
      messages: $messages,
  );

  foreach ($second->content as $block) {
      if ($block instanceof \Anthropic\Messages\TextBlock) {
          echo $block->text, PHP_EOL;
      }
  }
  ```

  ```ruby Ruby
  client = Anthropic::Client.new

  messages = [
    {
      role: "user",
      content: "A $120 jacket is 25% off, and I have a $15 coupon. " \
        "Sales tax is 8%. Which should the store apply first for " \
        "the lowest total, and what do I pay?"
    }
  ]

  first = client.messages.create(
    model: Anthropic::Model::CLAUDE_OPUS_5_6,
    max_tokens: 16_000,
    thinking: {type: :adaptive},
    messages: messages
  )

  messages << {role: "assistant", content: first.content}
  messages << {role: "user", content: "What if the coupon is $30?"}

  second = client.messages.create(
    model: Anthropic::Model::CLAUDE_OPUS_5_6,
    max_tokens: 16_000,
    thinking: {type: :adaptive},
    messages: messages
  )

  second.content.each do |block|
    puts block.text if block.is_a?(Anthropic::Models::TextBlock)
  end
  ```

  ```rust Rust
  let client = Client::from_env()?;

  let prompt = "A $120 jacket is 25% off, and I have a $15 coupon. \
      Sales tax is 8%. Which should the store apply first for \
      the lowest total, and what do I pay?";

  let params = MessageCreateParams::builder()
      .model(Model::ClaudeOpus5_6)
      .max_tokens(16_000)
      .messages([MessageParam::user(prompt)])
      .thinking(ThinkingConfigAdaptive::new())
      .build();
  let first = client.messages().create(&params).await?;

  let params = params
      .add_message(first)
      .add_message(MessageParam::user("What if the coupon is $30?"));
  let second = client.messages().create(params).await?;

  println!("{}", second.text());
  ```
</CodeGroup>

## Show progress during tool use

Show [progress updates](https://platform.claude.com/docs/en/build-with-claude/thinking/progress-updates) as a status line while the reasoning stays hidden. They’re short notes that Claude writes between tool calls, on what it found and what comes next.

## Managed Agents

In Managed Agents, thinking is always on, and an agent has no `thinking` field. Set [effort](https://platform.claude.com/docs/en/build-with-claude/effort) on the agent’s model to tune it. A session reports thinking with an `agent.thinking` event, one of the [session events](https://platform.claude.com/docs/en/managed-agents/events-and-streaming). The event has no text.

## Considerations

* **Cost:** You pay for all thinking as output tokens, whether or not you see it. [Thinking pricing](https://platform.claude.com/docs/en/build-with-claude/thinking/pricing) shows how to measure and limit it.
* **Cut-off answers:** Long thinking can use all of `max_tokens` (php: `maxTokens`; java: `.maxTokens()`; csharp, go: `MaxTokens`) before the answer starts. Raise the limit or lower effort. [Resumable Messages](https://platform.claude.com/docs/en/build-with-claude/resumption), which are in beta, let Claude continue the same reasoning in another request.
* **Context:** Earlier thinking blocks stay in the conversation and count as input. [Thinking block clearing](https://platform.claude.com/docs/en/build-with-claude/context-editing#thinking-block-clearing) frees that space.
* **Caching:** Changing the thinking type between requests makes cached messages miss. [Thinking context and caching](https://platform.claude.com/docs/en/build-with-claude/thinking/reference/context-and-caching) lists what each change invalidates.
* **Edited history:** Changing the system prompt, tools, or earlier messages can make later thinking blocks invalid. [Preserved thinking](https://platform.claude.com/docs/en/build-with-claude/preserved-thinking) says which edits are safe.
* **Conflicts:** A forced tool call or a prefill skips thinking or returns an error. [Other request fields](https://platform.claude.com/docs/en/build-with-claude/thinking/reference/configuration#other-request-fields), in Thinking configuration, lists how each field behaves.
* **Special cases:** [Extended thinking](https://platform.claude.com/docs/en/build-with-claude/extended-thinking), a fixed token budget, is deprecated and belongs to earlier models. A few models let you [turn off thinking](https://platform.claude.com/docs/en/build-with-claude/thinking/turn-off), but lower effort is the better first step.

## More on thinking

<CardGroup cols={2}>
  <Card title="Pricing" icon="coins" href="https://platform.claude.com/docs/en/build-with-claude/thinking/pricing">
    How thinking tokens are billed, where the response reports them, and how to limit what thinking costs.
  </Card>

  <Card title="Troubleshooting" icon="tool" href="https://platform.claude.com/docs/en/build-with-claude/thinking-troubleshooting">
    Fix empty or missing thinking blocks, cut-off answers, lost cache hits, and errors about thinking blocks.
  </Card>

  <Card title="FAQ" icon="help" href="https://platform.claude.com/docs/en/build-with-claude/thinking/faq">
    Short answers about what thinking shows, what it costs, and what to store and send back.
  </Card>
</CardGroup>

## Reference

<CardGroup cols={2}>
  <Card title="Thinking configuration" icon="file" href="https://platform.claude.com/docs/en/build-with-claude/thinking/reference/configuration">
    The `thinking` field, what each model does with each value, display defaults, and the limits that apply with thinking.
  </Card>

  <Card title="Thinking blocks" icon="file" href="https://platform.claude.com/docs/en/build-with-claude/thinking/reference/blocks">
    The thinking and redacted thinking blocks in a response, their summaries and signatures, how they stream, and how to send them back.
  </Card>

  <Card title="Thinking with tool use" icon="file" href="https://platform.claude.com/docs/en/build-with-claude/thinking/reference/tool-use">
    How thinking works in a tool loop, with the blocks to send back, changes during a turn, tool choice, and where thinking appears.
  </Card>

  <Card title="Thinking context and caching" icon="file" href="https://platform.claude.com/docs/en/build-with-claude/thinking/reference/context-and-caching">
    Which earlier thinking blocks each model keeps, how thinking counts against the context window, and what invalidates the prompt cache.
  </Card>
</CardGroup>

## Examples

<CardGroup cols={2}>
  <Card title="Streaming thinking summaries" icon="lightbulb" href="https://platform.claude.com/docs/en/build-with-claude/thinking/examples/streaming-thinking-summaries">
    Show a summary of Claude’s thinking as it arrives, and then the answer.
  </Card>

  <Card title="Build an agent that thinks across tool calls" icon="graduation-cap" href="https://platform.claude.com/docs/en/build-with-claude/thinking/examples/think-with-tools-across-turns">
    Build a small inventory agent that reasons between tool calls and keeps its reasoning from one turn to the next.
  </Card>
</CardGroup>

## Learn more

<CardGroup cols={2}>
  <Card title="Work with thinking blocks" icon="book" href="https://platform.claude.com/cookbook/extended-thinking-extended-thinking">
    Use adaptive thinking, read and stream Claude’s reasoning, and count the tokens that it takes.
  </Card>

  <Card title="Use thinking with tools" icon="book" href="https://platform.claude.com/cookbook/extended-thinking-extended-thinking-with-tool-use">
    Combine adaptive thinking with one or several tool calls, and pass thinking blocks back correctly.
  </Card>
</CardGroup>

## Related topics

<CardGroup cols={2}>
  <Card title="Effort" icon="sliders" href="https://platform.claude.com/docs/en/build-with-claude/effort">
    Control how many tokens Claude spends on a response, and trade depth for speed and cost with one model.
  </Card>

  <Card title="Preserved thinking" icon="stack" href="https://platform.claude.com/docs/en/build-with-claude/preserved-thinking">
    The checks that determine whether Claude can use the thinking blocks that you send back from earlier turns.
  </Card>
</CardGroup>

## Availability

Thinking is available on every model and eligible for zero data retention and HIPAA readiness.

### API support

* **[Messages API](https://platform.claude.com/docs/en/build-with-claude/working-with-messages)**: On by default. `thinking: {"type": "disabled"}` turns it off on models that accept that value. Where it is off by default, set `thinking` to turn it on.
* **[Managed Agents](https://platform.claude.com/docs/en/managed-agents/overview)**: Always on. Managed Agents sets the thinking configuration; the agent definition has no `thinking` field.

#### Claude API, [Claude Platform on AWS](https://platform.claude.com/docs/en/build-with-claude/claude-platform-on-aws), [Claude Models on Google Cloud (Anthropic managed)](https://platform.claude.com/docs/en/build-with-claude/claude-models-on-google-cloud/anthropic-managed)

| API | Status | Models |
| ----- | ----- | ----- |
| [Messages API](https://platform.claude.com/docs/en/build-with-claude/working-with-messages) | Available | [All models](https://platform.claude.com/docs/en/models/overview) |
| [Managed Agents](https://platform.claude.com/docs/en/managed-agents/overview) | Available | All models |

#### [Amazon Bedrock](https://platform.claude.com/docs/en/build-with-claude/claude-in-amazon-bedrock), [Amazon Bedrock (bedrock-runtime)](https://platform.claude.com/docs/en/build-with-claude/claude-on-amazon-bedrock-legacy), [Claude Models on Google Cloud (Google managed)](https://platform.claude.com/docs/en/build-with-claude/claude-models-on-google-cloud/google-managed), [Microsoft Foundry](https://platform.claude.com/docs/en/build-with-claude/claude-in-microsoft-foundry)

| API | Status | Models |
| ----- | ----- | ----- |
| [Messages API](https://platform.claude.com/docs/en/build-with-claude/working-with-messages) | Available | All models |

### Data handling

[Data handling overview](https://platform.claude.com/docs/en/manage-claude/api-and-data-retention#feature-eligibility)

| Item | Zero data retention | HIPAA |
| ----- | ----- | ----- |
| Status | Eligible (restrictions apply to [Covered Models](https://platform.claude.com/docs/en/manage-claude/api-and-data-retention#model-specific-data-retention-requirements)) | Eligible |
| Details | — | Thinking titles aren’t HIPAA eligible. A request from a HIPAA-enabled organization that sends the `thinking-display-titles-2026-12-01` beta header returns a 400 error. |

Applicable endpoints:

* `/v1/messages` with `thinking`

For each model’s default and accepted values, see [Thinking configuration](https://platform.claude.com/docs/en/build-with-claude/thinking/reference/configuration).