---
title: Extended thinking
url: https://platform.claude.com/docs/en/build-with-claude/extended-thinking
description: A deprecated setting for earlier models. Set a fixed thinking budget with budget_tokens where adaptive thinking isn't available.
featureMetadata:
  supportedModels:
    - claude-mythos-preview
    - claude-haiku-4-5-20251001
    - claude-opus-4-6
    - claude-sonnet-4-6
    - claude-opus-4-5-20251101
  supportedPlatforms:
    Claude API: stable
    Amazon Bedrock: stable
    Amazon Bedrock (bedrock-runtime): stable
    Claude Platform on AWS: stable
    Claude Models on Google Cloud (Anthropic managed): stable
    Claude Models on Google Cloud (Google managed): stable
    Microsoft Foundry: stable
---

<Warning>
  Extended thinking is a legacy feature.

  Extended thinking (`thinking.type: "enabled"` with `budget_tokens`) is deprecated. Claude 4.7 and later models do not support it and reject requests that use it, returning a 400 error.

  * Recommended alternative: [Adaptive thinking](https://platform.claude.com/docs/en/build-with-claude/thinking/adaptive)
  * Migration guide: [Migration guide](https://platform.claude.com/docs/en/build-with-claude/extended-thinking/migration)
</Warning>

Extended thinking is a special case of thinking for earlier models, where you set a token budget on each request. Claude thinks against that budget before it starts its answer. You need it only to get thinking from a model that lacks adaptive thinking.

## When to use extended thinking

Use extended thinking when you:

* Need thinking from a model that rejects adaptive thinking
* Maintain code that sets a thinking budget, until you can migrate it

Use [adaptive thinking](https://platform.claude.com/docs/en/build-with-claude/thinking/adaptive) for everything else, including any model that accepts both. Adjust [effort](https://platform.claude.com/docs/en/build-with-claude/effort) when you want control over depth and cost on those models.

Setting a thinking budget is available only on the Messages API. With Managed Agents, set [effort](https://platform.claude.com/docs/en/build-with-claude/effort) on the agent’s model.

## What extended thinking does

With extended thinking, Claude thinks at the start of each assistant turn, whether or not the request is hard. The budget is a target and not a cap: Claude can stop well short of it, and only `max_tokens` is a hard limit. Thinking blocks, summaries, signatures, and billing work as they do for all [thinking](https://platform.claude.com/docs/en/build-with-claude/thinking).

## Set a thinking budget

Set `thinking` to `{"type": "enabled"}` with `budget_tokens`. The budget must be at least 1,024 tokens and less than `max_tokens`, so that the answer has room.

<CodeGroup>
  ```bash cURL wrap
  # The token comes from ant auth login. A workload or key holder sends its own credential.
  curl https://api.anthropic.com/v1/messages \
    -H "Authorization: Bearer $(ant auth print-credentials --access-token)" \
    -H "anthropic-version: 2026-10-21" \
    -H "content-type: application/json" \
    -d '{
      "model": "claude-haiku-4-5",
      "max_tokens": 16000,
      "thinking": {"type": "enabled", "budget_tokens": 10000},
      "messages": [{
        "role": "user",
        "content": "A $120 jacket is 25% off, and I have a $15 coupon. Sales tax is 8%. Which should the store apply first for the lowest total, and what do I pay?"
      }]
    }'
  ```

  ```bash CLI
  ant messages create <<'YAML'
  model: claude-haiku-4-5
  max_tokens: 16000
  thinking:
    type: enabled
    budget_tokens: 10000
  messages:
    - role: user
      content: >-
        A $120 jacket is 25% off, and I have a $15 coupon. Sales
        tax is 8%. Which should the store apply first for the
        lowest total, and what do I pay?
  YAML
  ```

  ```python Python
  client = anthropic.Anthropic()

  prompt = (
      "A $120 jacket is 25% off, and I have a $15 coupon. Sales "
      "tax is 8%. Which should the store apply first for the "
      "lowest total, and what do I pay?"
  )

  response = client.messages.create(
      model="claude-haiku-4-5",
      max_tokens=16000,
      thinking={"type": "enabled", "budget_tokens": 10000},
      messages=[{"role": "user", "content": prompt}],
  )

  for block in response.content:
      match block.type:
          case "thinking":
              print(f"Thinking: {block.thinking}\n")
          case "text":
              print(f"Answer: {block.text}")
  ```

  ```typescript TypeScript
  const client = new Anthropic();

  const prompt =
    "A $120 jacket is 25% off, and I have a $15 coupon. Sales " +
    "tax is 8%. Which should the store apply first for the " +
    "lowest total, and what do I pay?";

  const response = await client.messages.create({
    model: "claude-haiku-4-5",
    max_tokens: 16000,
    thinking: { type: "enabled", budget_tokens: 10000 },
    messages: [{ role: "user", content: prompt }]
  });

  for (const block of response.content) {
    switch (block.type) {
      case "thinking":
        console.log(`Thinking: ${block.thinking}\n`);
        break;
      case "text":
        console.log(`Answer: ${block.text}`);
        break;
    }
  }
  ```

  ```csharp C#
  AnthropicClient client = new();

  var prompt =
      "A $120 jacket is 25% off, and I have a $15 coupon. Sales "
      + "tax is 8%. Which should the store apply first for the "
      + "lowest total, and what do I pay?";

  var response = await client.Messages.Create(new MessageCreateParams
  {
      Model = Model.ClaudeHaiku4_5,
      MaxTokens = 16000,
      Thinking = new ThinkingConfigEnabled { BudgetTokens = 10000 },
      Messages = [new UserMessageParam { Content = prompt }],
  });

  foreach (var block in response.Content)
  {
      if (block.TryPickThinking(out var thinking))
      {
          Console.WriteLine($"Thinking: {thinking.Thinking}\n");
      }
      else if (block.TryPickText(out var text))
      {
          Console.WriteLine($"Answer: {text.Text}");
      }
  }
  ```

  ```go Go
  client := anthropic.NewClient()

  prompt := "A $120 jacket is 25% off, and I have a $15 coupon. Sales " +
  	"tax is 8%. Which should the store apply first for the " +
  	"lowest total, and what do I pay?"

  params := anthropic.MessageNewParams{
  	Model:     anthropic.ModelClaudeHaiku4_5,
  	MaxTokens: 16000,
  	Thinking:  anthropic.ThinkingConfigParamOfEnabled(10000),
  	Messages: []anthropic.MessageParam{
  		anthropic.NewUserMessage(anthropic.NewTextBlock(prompt)),
  	},
  }
  response, err := client.Messages.New(context.Background(), params)
  if err != nil {
  	log.Fatal(err)
  }

  for _, block := range response.Content {
  	switch block := block.AsAny().(type) {
  	case anthropic.ThinkingBlock:
  		fmt.Printf("Thinking: %s\n\n", block.Thinking)
  	case anthropic.TextBlock:
  		fmt.Printf("Answer: %s\n", block.Text)
  	}
  }
  ```

  ```java Java
  AnthropicClient client = AnthropicOkHttpClient.fromEnv();

  String prompt = "A $120 jacket is 25% off, and I have a $15 coupon. Sales "
      + "tax is 8%. Which should the store apply first for the "
      + "lowest total, and what do I pay?";

  MessageCreateParams params = MessageCreateParams.builder()
      .model(Model.CLAUDE_HAIKU_4_5)
      .maxTokens(16000L)
      .enabledThinking(10000L)
      .addUserMessage(prompt)
      .build();

  Message response = client.messages().create(params);

  for (var block : response.content()) {
      block.thinking().ifPresent(thinking ->
          IO.println("Thinking: " + thinking.thinking() + "\n"));
      block.text().ifPresent(text -> IO.println("Answer: " + text.text()));
  }
  ```

  ```php PHP
  $client = new Client();

  $prompt = 'A $120 jacket is 25% off, and I have a $15 coupon. Sales '
      . 'tax is 8%. Which should the store apply first for the '
      . 'lowest total, and what do I pay?';

  $response = $client->messages->create(
      model: Model::CLAUDE_HAIKU_4_5,
      maxTokens: 16000,
      thinking: ['type' => 'enabled', 'budgetTokens' => 10000],
      messages: [['role' => 'user', 'content' => $prompt]],
  );

  foreach ($response->content as $block) {
      switch (true) {
          case $block instanceof \Anthropic\Messages\ThinkingBlock:
              echo "Thinking: {$block->thinking}\n\n";
              break;
          case $block instanceof \Anthropic\Messages\TextBlock:
              echo "Answer: {$block->text}\n";
              break;
      }
  }
  ```

  ```ruby Ruby
  client = Anthropic::Client.new

  prompt = "A $120 jacket is 25% off, and I have a $15 coupon. Sales " \
    "tax is 8%. Which should the store apply first for the " \
    "lowest total, and what do I pay?"

  response = client.messages.create(
    model: Anthropic::Model::CLAUDE_HAIKU_4_5,
    max_tokens: 16_000,
    thinking: {type: :enabled, budget_tokens: 10_000},
    messages: [{role: "user", content: prompt}]
  )

  response.content.each do |block|
    case block
    when Anthropic::Models::ThinkingBlock
      puts "Thinking: #{block.thinking}\n\n"
    when Anthropic::Models::TextBlock
      puts "Answer: #{block.text}"
    end
  end
  ```

  ```rust Rust
  let client = Client::from_env()?;

  let prompt = "A $120 jacket is 25% off, and I have a $15 coupon. Sales \
      tax is 8%. Which should the store apply first for the \
      lowest total, and what do I pay?";

  let params = MessageCreateParams::builder()
      .model(Model::ClaudeHaiku4_5)
      .max_tokens(16_000)
      .messages([MessageParam::user(prompt)])
      .thinking(ThinkingConfigEnabled::new(10_000))
      .build();
  let response = client.messages().create(params).await?;

  for block in &response.content {
      match block {
          ContentBlock::Thinking(block) => {
              println!("Thinking: {}\n", block.thinking)
          }
          ContentBlock::Text(block) => println!("Answer: {}", block.text),
          _ => {}
      }
  }
  ```
</CodeGroup>

## Tune the budget

Start near 1,024 tokens for short tasks and at 16,000 or more for complex ones, and adjust from your results. A larger budget allows more reasoning, with diminishing returns and more latency. Read `usage.output_tokens_details.thinking_tokens` to see how much Claude used.

## Move to adaptive thinking

Remove the budget, set the type to `"adaptive"`, and pick an effort level. [Extended thinking migration](https://platform.claude.com/docs/en/build-with-claude/extended-thinking/migration) has the steps and the behavior that changes.

## Considerations

* **Caching:** Changing the budget between requests makes cached messages miss. Keep one budget for a conversation.
* **Tool use:** With extended thinking, forced tool calls return an error, and thinking between tool calls needs a beta. [Extended thinking reference](https://platform.claude.com/docs/en/build-with-claude/extended-thinking/reference) has both rules.
* **Long requests:** For budgets over 32,000 tokens, use [batch processing](https://platform.claude.com/docs/en/build-with-claude/batch-processing) to avoid timeouts.
* **Cache pre-warming:** A request with `max_tokens` set to 0 can’t have a budget, so [cache pre-warming](https://platform.claude.com/docs/en/build-with-claude/prompt-caching#pre-warming-the-cache) doesn’t work with extended thinking.

## More on extended thinking

<CardGroup cols={2}>
  <Card title="Migration" icon="arrow-right" href="https://platform.claude.com/docs/en/build-with-claude/extended-thinking/migration">
    Move requests that set `budget_tokens` to adaptive thinking and effort.
  </Card>

  <Card title="Troubleshooting" icon="tool" href="https://platform.claude.com/docs/en/build-with-claude/extended-thinking/troubleshooting">
    Fix errors about `budget_tokens` and `"enabled"`, and thinking that’s missing between tool calls.
  </Card>
</CardGroup>

## Reference

<CardGroup cols={2}>
  <Card title="Extended thinking reference" icon="file" href="https://platform.claude.com/docs/en/build-with-claude/extended-thinking/reference">
    Budget rules, model support, interleaving, turn structure, and caching for extended thinking.
  </Card>
</CardGroup>

## Availability

Extended thinking is available or deprecated on select models.

### API support

* **[Managed Agents](https://platform.claude.com/docs/en/managed-agents/overview)**: Not available. On Claude 4.5 models, Managed Agents turns on manual thinking itself with a fixed budget you can’t change. On newer models it uses adaptive thinking. Use [Effort](https://platform.claude.com/docs/en/build-with-claude/effort) instead.

#### Claude API

| API | Status | Models |
| ----- | ----- | ----- |
| [Messages API](https://platform.claude.com/docs/en/build-with-claude/working-with-messages) | Available | Claude Mythos Preview, [Claude Opus 4.5](https://platform.claude.com/docs/en/models/opus-4-5/overview), [Claude Haiku 4.5](https://platform.claude.com/docs/en/models/haiku-4-5/overview) |
| [Messages API](https://platform.claude.com/docs/en/build-with-claude/working-with-messages) | Deprecated | [Claude Opus 4.6](https://platform.claude.com/docs/en/models/opus-4-6/overview), [Claude Sonnet 4.6](https://platform.claude.com/docs/en/models/sonnet-4-6/overview) |

#### [Amazon Bedrock](https://platform.claude.com/docs/en/build-with-claude/claude-in-amazon-bedrock), [Microsoft Foundry (hosted on Azure)](https://platform.claude.com/docs/en/build-with-claude/claude-in-microsoft-foundry)

| API | Status | Models |
| ----- | ----- | ----- |
| [Messages API](https://platform.claude.com/docs/en/build-with-claude/working-with-messages) | Available | Claude Haiku 4.5 |

#### [Amazon Bedrock (bedrock-runtime)](https://platform.claude.com/docs/en/build-with-claude/claude-on-amazon-bedrock-legacy), [Claude Platform on AWS](https://platform.claude.com/docs/en/build-with-claude/claude-platform-on-aws), [Claude Models on Google Cloud (Anthropic managed)](https://platform.claude.com/docs/en/build-with-claude/claude-models-on-google-cloud/anthropic-managed), [Claude Models on Google Cloud (Google managed)](https://platform.claude.com/docs/en/build-with-claude/claude-models-on-google-cloud/google-managed), [Microsoft Foundry (hosted on Anthropic)](https://platform.claude.com/docs/en/build-with-claude/claude-in-microsoft-foundry)

| API | Status | Models |
| ----- | ----- | ----- |
| [Messages API](https://platform.claude.com/docs/en/build-with-claude/working-with-messages) | Deprecated | Claude Opus 4.6, Claude Sonnet 4.6 |
| [Messages API](https://platform.claude.com/docs/en/build-with-claude/working-with-messages) | Available | Claude Opus 4.5, Claude Haiku 4.5 |