---
title: Build an orchestration mode
url: https://platform.claude.com/docs/en/build-with-claude/mid-conversation-effort-example
description: Build a session-level mode that grants standing consent for multiagent fan-out, switched on and off with mid-conversation system messages.
---

An orchestration mode is a session-level switch: when it is on, the model puts maximum thoroughness behind every substantive request, scouting the task itself and then fanning work out to parallel subagents by default. When it is off, the same orchestration tool goes back to per-request opt-in.

The mode is not an API parameter. It is built entirely from documented pieces:

1. **An effort level:** requests run at a documented [Effort](https://platform.claude.com/docs/en/build-with-claude/effort) value such as `xhigh`. There is no hidden level above the ones on that page. This example sets effort at the top level of each request, which needs no beta header.
2. **A mode reminder:** a [mid-conversation system message](https://platform.claude.com/docs/en/build-with-claude/mid-conversation-system-messages) tells the model the mode is active, with a one-line refresher every several turns and an exit notice when the mode is turned off. The top-level `system` field never changes, so the cached prefix stays intact.
3. **Standing consent in the tool description:** the orchestration tool’s description states that while the mode is on, the model should author and run a workflow for every substantive task without asking first.

<Note>
  This example uses mid-conversation system messages; for the models and platforms that support them, see [Mid-conversation system messages](https://platform.claude.com/docs/en/build-with-claude/mid-conversation-system-messages). The fan-out itself multiplies token usage: a single request can spawn many subagent conversations, so reserve the mode for work that justifies the cost.
</Note>

## Set up the loop

The example is a single file. The constants control the effort level, the fan-out shape, and how often the mode refresher is re-sent. `MAX_CONCURRENT` caps how many subagents run at the same time (the PHP port is sequential and ignores it); `MAX_TOTAL_SUBTASKS` caps how many the model may queue in a single Workflow call. Splitting the two lets the model plan a large backlog without launching it all at once. The `DOC_TEST_MODE` check caps the loops to a single turn when that environment variable is set, so the automated docs harness can validate that the file compiles and completes quickly without running the full orchestration; leave it unset when running the example yourself.

<CodeGroup exclude="shell:cURL, shell:CLI">
  <CodeGroupItem language="cURL">
    Set the constants in code.
  </CodeGroupItem>

  <CodeGroupItem language="CLI">
    Set the constants in code.
  </CodeGroupItem>

  ```python Python
  import atexit
  import concurrent.futures
  import hashlib
  import json
  import os
  import shutil
  import subprocess
  import sys
  import tempfile
  import threading

  import anthropic

  client = anthropic.Anthropic()

  MODEL = "claude-opus-5-6"
  EFFORT = "xhigh"

  SYSTEM_PROMPT = (
      "You are a helpful general-purpose agent. Answer the user's request directly."
  )

  REQUEST_TIMEOUT_SECONDS = 600
  BASH_TIMEOUT_SECONDS = 60
  TOOL_RESULT_MAX_CHARS = 8000
  MAX_CONCURRENT = 10
  DOC_TEST_MODE = bool(os.environ.get("DOC_TEST_MODE"))
  MAX_TOTAL_SUBTASKS = 2 if DOC_TEST_MODE else 200
  MAX_SUBAGENT_TURNS = 1 if DOC_TEST_MODE else 15
  MAX_MAIN_TURNS = 1 if DOC_TEST_MODE else 30
  TURNS_BETWEEN_REFRESHERS = 10
  JOURNAL_PATH = os.environ.get("ORCH_JOURNAL") or "orchestration_journal.json"
  ```

  ```typescript TypeScript
  import { execFile } from "node:child_process";
  import { createHash } from "node:crypto";
  import { mkdtempDisposable, readFile, rename, writeFile } from "node:fs/promises";
  import { tmpdir } from "node:os";
  import { join } from "node:path";

  import Anthropic from "@anthropic-ai/sdk";

  const client = new Anthropic();

  const MODEL = "claude-opus-5-6";
  const EFFORT = "xhigh";

  const SYSTEM_PROMPT =
    "You are a helpful general-purpose agent. Answer the user's request directly.";

  const REQUEST_TIMEOUT_SECONDS = 600;
  const BASH_TIMEOUT_SECONDS = 60;
  const TOOL_RESULT_MAX_CHARS = 8000;
  const MAX_CONCURRENT = 10;
  const DOC_TEST_MODE = Boolean(process.env.DOC_TEST_MODE);
  const MAX_TOTAL_SUBTASKS = DOC_TEST_MODE ? 2 : 200;
  const MAX_SUBAGENT_TURNS = DOC_TEST_MODE ? 1 : 15;
  const MAX_MAIN_TURNS = DOC_TEST_MODE ? 1 : 30;
  const TURNS_BETWEEN_REFRESHERS = 10;
  const JOURNAL_PATH = process.env.ORCH_JOURNAL || "orchestration_journal.json";
  ```

  ```csharp C#
  using System.Diagnostics;
  using System.Security.Cryptography;
  using System.Text;
  using System.Text.Json;
  using Anthropic;
  using Anthropic.Models.Messages;

  AnthropicClient client = new();

  const Model model = Model.ClaudeOpus5_6;
  var effort = Effort.Xhigh;

  const string systemPrompt = "You are a helpful general-purpose agent. Answer the user's request directly.";

  const int requestTimeoutSeconds = 600;
  const int bashTimeoutSeconds = 60;
  const int toolResultMaxChars = 8000;
  const int maxConcurrent = 10;
  var docTestMode = Environment.GetEnvironmentVariable("DOC_TEST_MODE") is { Length: > 0 };
  var maxTotalSubtasks = docTestMode ? 2 : 200;
  var maxSubagentTurns = docTestMode ? 1 : 15;
  var maxMainTurns = docTestMode ? 1 : 30;
  const int turnsBetweenRefreshers = 10;
  var journalPath = Environment.GetEnvironmentVariable("ORCH_JOURNAL") is { Length: > 0 } configuredPath
      ? configuredPath
      : "orchestration_journal.json";
  ```

  ```go Go
  import (
  	"bytes"
  	"cmp"
  	"context"
  	"crypto/sha256"
  	"encoding/hex"
  	"encoding/json"
  	"errors"
  	"fmt"
  	"log"
  	"os"
  	"os/exec"
  	"path/filepath"
  	"strings"
  	"sync"
  	"time"

  	"github.com/anthropics/anthropic-sdk-go/v2"
  )

  var client = anthropic.NewClient()

  const (
  	modelID = anthropic.ModelClaudeOpus5_6
  	effort  = anthropic.OutputConfigEffortXhigh

  	systemPrompt = "You are a helpful general-purpose agent. Answer the user's request directly."

  	requestTimeoutSeconds  = 600
  	bashTimeoutSeconds     = 60
  	toolResultMaxChars     = 8000
  	maxConcurrent          = 10
  	turnsBetweenRefreshers = 10
  )

  var (
  	docTestMode      = os.Getenv("DOC_TEST_MODE") != ""
  	maxTotalSubtasks = ifTest(2, 200)
  	maxSubagentTurns = ifTest(1, 15)
  	maxMainTurns     = ifTest(1, 30)
  	journalPath      = cmp.Or(os.Getenv("ORCH_JOURNAL"), "orchestration_journal.json")
  )

  func ifTest(test, normal int) int {
  	if docTestMode {
  		return test
  	}
  	return normal
  }
  ```

  ```java Java
  // java.base (java.util, java.nio.file, java.util.concurrent, ...) is imported
  // implicitly in a compact source file, so only the SDK and Jackson need imports.
  import com.anthropic.client.AnthropicClient;
  import com.anthropic.client.okhttp.AnthropicOkHttpClient;
  import com.anthropic.core.JsonArray;
  import com.anthropic.core.JsonBoolean;
  import com.anthropic.core.JsonObject;
  import com.anthropic.core.JsonString;
  import com.anthropic.core.JsonValue;
  import com.anthropic.core.RequestOptions;
  import com.anthropic.helpers.MessageAccumulator;
  import com.anthropic.models.messages.ContentBlockParam;
  import com.anthropic.models.messages.Message;
  import com.anthropic.models.messages.MessageCreateParams;
  import com.anthropic.models.messages.MessageParam;
  import com.anthropic.models.messages.Model;
  import com.anthropic.models.messages.OutputConfig;
  import com.anthropic.models.messages.StopReason;
  import com.anthropic.models.messages.TextBlock;
  import com.anthropic.models.messages.Tool;
  import com.anthropic.models.messages.ToolBash20250124;
  import com.anthropic.models.messages.ToolResultBlockParam;
  import com.anthropic.models.messages.ToolUseBlock;
  import com.fasterxml.jackson.core.JsonProcessingException;
  import com.fasterxml.jackson.core.type.TypeReference;
  import com.fasterxml.jackson.databind.JsonNode;
  import com.fasterxml.jackson.databind.ObjectMapper;

  AnthropicClient client = AnthropicOkHttpClient.fromEnv();

  static final Model MODEL = Model.CLAUDE_OPUS_5_6;
  static final boolean DOC_TEST_MODE =
      !Objects.requireNonNullElse(System.getenv("DOC_TEST_MODE"), "").isEmpty();
  static final OutputConfig.Effort EFFORT = OutputConfig.Effort.XHIGH;

  static final String SYSTEM_PROMPT =
      "You are a helpful general-purpose agent. Answer the user's request directly.";

  static final int REQUEST_TIMEOUT_SECONDS = 600;
  static final RequestOptions REQUEST_OPTIONS =
      RequestOptions.builder()
          .timeout(Duration.ofSeconds(REQUEST_TIMEOUT_SECONDS))
          .build();
  static final int BASH_TIMEOUT_SECONDS = 60;
  static final int TOOL_RESULT_MAX_CHARS = 8000;
  static final int MAX_CONCURRENT = 10;
  static final int MAX_TOTAL_SUBTASKS = DOC_TEST_MODE ? 2 : 200;
  static final int MAX_SUBAGENT_TURNS = DOC_TEST_MODE ? 1 : 15;
  static final int MAX_MAIN_TURNS = DOC_TEST_MODE ? 1 : 30;
  static final int TURNS_BETWEEN_REFRESHERS = 10;
  static final Path JOURNAL_PATH = Path.of(Optional.ofNullable(System.getenv("ORCH_JOURNAL"))
      .filter(path -> !path.isEmpty())
      .orElse("orchestration_journal.json"));
  ```

  ```php PHP
  use Anthropic\Client;
  use Anthropic\Messages\ToolUseBlock;

  $client = new Client();

  const MODEL = 'claude-opus-5-6';
  define('DOC_TEST_MODE', (string) getenv('DOC_TEST_MODE') !== '');
  const EFFORT = 'xhigh';

  const SYSTEM_PROMPT = 'You are a helpful general-purpose agent. Answer the user\'s request directly.';

  const REQUEST_TIMEOUT_SECONDS = 600;
  const BASH_TIMEOUT_SECONDS = 60;
  const TOOL_RESULT_MAX_CHARS = 8000;
  const MAX_CONCURRENT = 10;
  define('MAX_TOTAL_SUBTASKS', DOC_TEST_MODE ? 2 : 200);
  define('MAX_SUBAGENT_TURNS', DOC_TEST_MODE ? 1 : 15);
  define('MAX_MAIN_TURNS', DOC_TEST_MODE ? 1 : 30);
  const TURNS_BETWEEN_REFRESHERS = 10;
  define('JOURNAL_PATH', getenv('ORCH_JOURNAL') ?: 'orchestration_journal.json');
  ```

  ```ruby Ruby
  require "anthropic"
  require "digest"
  require "fileutils"
  require "json"
  require "open3"
  require "tmpdir"

  CLIENT = Anthropic::Client.new

  MODEL = "claude-opus-5-6"
  EFFORT = :xhigh

  SYSTEM_PROMPT = "You are a helpful general-purpose agent. Answer the user's request directly."

  REQUEST_TIMEOUT_SECONDS = 600
  BASH_TIMEOUT_SECONDS = 60
  TOOL_RESULT_MAX_CHARS = 8000
  MAX_CONCURRENT = 10
  DOC_TEST_MODE = !ENV["DOC_TEST_MODE"].to_s.empty?
  MAX_TOTAL_SUBTASKS = DOC_TEST_MODE ? 2 : 200
  MAX_SUBAGENT_TURNS = DOC_TEST_MODE ? 1 : 15
  MAX_MAIN_TURNS = DOC_TEST_MODE ? 1 : 30
  TURNS_BETWEEN_REFRESHERS = 10
  JOURNAL_PATH = ENV["ORCH_JOURNAL"].to_s.empty? ? "orchestration_journal.json" : ENV["ORCH_JOURNAL"]
  ```

  ```rust Rust
  // cargo add anthropic serde tokio --features anthropic/schemars,serde/derive,tokio/full
  // cargo add anyhow futures schemars serde_json sha2 tempfile
  use std::{collections::HashMap, env, fs, io, process::Stdio, sync::LazyLock, time::Duration};

  use anthropic::{
      Client,
      types::messages::{
          EffortLevel, MessageCreateParams, MessageParam, Model, OutputConfig, StopReason, Tool,
          ToolBash20250124, ToolResultBlockParam, ToolUseBlock,
      },
  };
  use anyhow::{bail, ensure};
  use futures::{StreamExt, stream};
  use schemars::JsonSchema;
  use serde_json::Value;
  use sha2::{Digest, Sha256};
  use tempfile::TempDir;
  use tokio::{process::Command, time::timeout};

  const MODEL: Model = Model::ClaudeOpus5_6;
  const EFFORT: EffortLevel = EffortLevel::XHigh;

  const SYSTEM_PROMPT: &str =
      "You are a helpful general-purpose agent. Answer the user's request directly.";

  const REQUEST_TIMEOUT: Duration = Duration::from_mins(10);
  const BASH_TIMEOUT: Duration = Duration::from_mins(1);
  const TOOL_RESULT_MAX_CHARS: usize = 8000;
  const MAX_CONCURRENT: usize = 10;
  const TURNS_BETWEEN_REFRESHERS: u32 = 10;

  static DOC_TEST_MODE: LazyLock<bool> = LazyLock::new(|| env::var("DOC_TEST_MODE").is_ok());
  static MAX_TOTAL_SUBTASKS: LazyLock<usize> = LazyLock::new(|| if *DOC_TEST_MODE { 2 } else { 200 });
  static MAX_SUBAGENT_TURNS: LazyLock<u32> = LazyLock::new(|| if *DOC_TEST_MODE { 1 } else { 15 });
  static MAX_MAIN_TURNS: LazyLock<u32> = LazyLock::new(|| if *DOC_TEST_MODE { 1 } else { 30 });
  static JOURNAL_PATH: LazyLock<String> =
      LazyLock::new(|| env::var("ORCH_JOURNAL").unwrap_or("orchestration_journal.json".into()));
  ```
</CodeGroup>

## Define the mode reminders

The reminders are short on purpose. They flip the mode and point at the tool description, where the heavyweight instructions live. The full text is sent once when the mode turns on, the refresher is re-sent only after several user turns, and the exit notice is sent once when the mode turns off.

<CodeGroup exclude="shell:cURL, shell:CLI">
  <CodeGroupItem language="cURL">
    Define the reminders in code.
  </CodeGroupItem>

  <CodeGroupItem language="CLI">
    Define the reminders in code.
  </CodeGroupItem>

  ```python Python
  MODE_ENTER = (
      "Orchestration mode is on: optimize for the most exhaustive, correct answer rather than "
      "the fastest one. Use the Workflow tool on every substantive task, sized to the problem's "
      "natural decomposition rather than the maximum the tool allows. See the Workflow tool's "
      "description for standing consent, granularity guidance, and quality patterns. Work solo "
      "only on conversational or trivial turns."
  )
  MODE_REFRESH = "Orchestration mode is still on. Use the Workflow tool; see its standing consent section."
  MODE_EXIT = (
      "Orchestration mode is off. The Workflow tool's standard opt-in rule applies again."
  )
  ```

  ```typescript TypeScript
  const MODE_ENTER =
    "Orchestration mode is on: optimize for the most exhaustive, correct answer rather than " +
    "the fastest one. Use the Workflow tool on every substantive task, sized to the problem's " +
    "natural decomposition rather than the maximum the tool allows. See the Workflow tool's " +
    "description for standing consent, granularity guidance, and quality patterns. Work solo " +
    "only on conversational or trivial turns.";
  const MODE_REFRESH =
    "Orchestration mode is still on. Use the Workflow tool; see its standing consent section.";
  const MODE_EXIT =
    "Orchestration mode is off. The Workflow tool's standard opt-in rule applies again.";
  ```

  ```csharp C#
  const string modeEnter =
      "Orchestration mode is on: optimize for the most exhaustive, correct answer rather than "
      + "the fastest one. Use the Workflow tool on every substantive task, sized to the problem's "
      + "natural decomposition rather than the maximum the tool allows. See the Workflow tool's "
      + "description for standing consent, granularity guidance, and quality patterns. Work solo "
      + "only on conversational or trivial turns.";
  const string modeRefresh =
      "Orchestration mode is still on. Use the Workflow tool; see its standing consent section.";
  const string modeExit =
      "Orchestration mode is off. The Workflow tool's standard opt-in rule applies again.";
  ```

  ```go Go
  const (
  	modeEnter = "Orchestration mode is on: optimize for the most exhaustive, correct answer rather than " +
  		"the fastest one. Use the Workflow tool on every substantive task, sized to the problem's " +
  		"natural decomposition rather than the maximum the tool allows. See the Workflow tool's " +
  		"description for standing consent, granularity guidance, and quality patterns. Work solo " +
  		"only on conversational or trivial turns."
  	modeRefresh = "Orchestration mode is still on. Use the Workflow tool; see its standing consent section."
  	modeExit    = "Orchestration mode is off. The Workflow tool's standard opt-in rule applies again."
  )
  ```

  ```java Java
  static final String MODE_ENTER = """
      Orchestration mode is on: optimize for the most exhaustive, correct answer rather than \
      the fastest one. Use the Workflow tool on every substantive task, sized to the problem's \
      natural decomposition rather than the maximum the tool allows. See the Workflow tool's \
      description for standing consent, granularity guidance, and quality patterns. Work solo \
      only on conversational or trivial turns.""";
  static final String MODE_REFRESH =
      "Orchestration mode is still on. Use the Workflow tool; see its standing consent section.";
  static final String MODE_EXIT =
      "Orchestration mode is off. The Workflow tool's standard opt-in rule applies again.";
  ```

  ```php PHP
  const MODE_ENTER =
      'Orchestration mode is on: optimize for the most exhaustive, correct answer rather than '
      . 'the fastest one. Use the Workflow tool on every substantive task, sized to the problem\'s '
      . 'natural decomposition rather than the maximum the tool allows. See the Workflow tool\'s '
      . 'description for standing consent, granularity guidance, and quality patterns. Work solo '
      . 'only on conversational or trivial turns.';
  const MODE_REFRESH =
      'Orchestration mode is still on. Use the Workflow tool; see its standing consent section.';
  const MODE_EXIT =
      'Orchestration mode is off. The Workflow tool\'s standard opt-in rule applies again.';
  ```

  ```ruby Ruby
  MODE_ENTER =
    "Orchestration mode is on: optimize for the most exhaustive, correct answer rather than " \
    "the fastest one. Use the Workflow tool on every substantive task, sized to the problem's " \
    "natural decomposition rather than the maximum the tool allows. See the Workflow tool's " \
    "description for standing consent, granularity guidance, and quality patterns. Work solo " \
    "only on conversational or trivial turns."
  MODE_REFRESH =
    "Orchestration mode is still on. Use the Workflow tool; see its standing consent section."
  MODE_EXIT =
    "Orchestration mode is off. The Workflow tool's standard opt-in rule applies again."
  ```

  ```rust Rust
  const MODE_ENTER: &str = "\
      Orchestration mode is on: optimize for the most exhaustive, correct answer rather than \
      the fastest one. Use the Workflow tool on every substantive task, sized to the problem's \
      natural decomposition rather than the maximum the tool allows. See the Workflow tool's \
      description for standing consent, granularity guidance, and quality patterns. Work solo \
      only on conversational or trivial turns.";
  const MODE_REFRESH: &str =
      "Orchestration mode is still on. Use the Workflow tool; see its standing consent section.";
  const MODE_EXIT: &str =
      "Orchestration mode is off. The Workflow tool's standard opt-in rule applies again.";
  ```
</CodeGroup>

## Grant standing consent in the tool description

The Workflow tool carries the real behavioral contract: the opt-in rule, the standing consent that applies while the mode is on, granularity guidance for sizing the fan-out, and the quality patterns the model can reach for (a verification wave, a completeness critic, multiphase sequencing). Subagents also get a `report_findings` tool so their results come back as structured JSON instead of prose, and the bash tool is the Anthropic-defined `bash_20250124` tool run locally.

<CodeGroup exclude="shell:cURL, shell:CLI">
  <CodeGroupItem language="cURL">
    Define the tools in code.
  </CodeGroupItem>

  <CodeGroupItem language="CLI">
    Define the tools in code.
  </CodeGroupItem>

  ```python Python
  WORKFLOW_TOOL = {
      "name": "Workflow",
      "description": (
          "Orchestrate a multiagent workflow: split a large task into independent subtasks "
          "and run them as parallel agents, then collect their results.\n\n"
          "Opt-in: only use this tool when the user explicitly asks for a workflow, or when a "
          "system message confirms that orchestration mode is on.\n\n"
          "Quality patterns: adversarial verification (a second wave of agents checks the first "
          "wave's findings against the source), a completeness critic (one agent hunts for what "
          "the others missed), and multiphase sequencing (understand, design, implement, and "
          "review as separate workflow calls, reading results between phases). A useful default "
          "is hybrid: scout inline first to discover the work-list, then fan out over it.\n\n"
          "Granularity: scope each subtask to a distinct concern, component, or question rather "
          "than per line or per file section. Scale the count to what the user asked for: a "
          "focused review of a module of a few hundred lines rarely needs more than about ten "
          "subtasks; a broad audit of a large codebase can justify more.\n\n"
          "Standing consent: while a system message confirms orchestration mode is on, that "
          "opt-in is standing. Author and run a workflow for every substantive task by default, "
          "and lean toward verifying findings adversarially. Work solo only on conversational "
          "turns or trivial mechanical edits. When a system message says the mode is off, "
          "revert to the opt-in rule above."
      ),
      "input_schema": {
          "type": "object",
          "properties": {
              "subtasks": {
                  "type": "array",
                  "items": {"type": "string"},
                  "description": "Independent subtask prompts to run as parallel agents",
              }
          },
          "required": ["subtasks"],
      },
  }

  BASH_TOOL = {"type": "bash_20250124", "name": "bash"}

  REPORT_TOOL = {
      "name": "report_findings",
      "description": (
          "Report the final findings for your subtask. Call this exactly once, when you are "
          "done investigating; it ends your task."
      ),
      "input_schema": {
          "type": "object",
          "properties": {
              "summary": {
                  "type": "string",
                  "description": "Two or three sentences of synthesis",
              },
              "findings": {
                  "type": "array",
                  "items": {
                      "type": "object",
                      "properties": {
                          "claim": {
                              "type": "string",
                              "description": "The finding, one sentence",
                          },
                          "evidence": {
                              "type": "string",
                              "description": "How it was verified (file, line, or command output)",
                          },
                          "severity": {
                              "type": "string",
                              "enum": ["high", "medium", "low", "info"],
                          },
                      },
                      "required": ["claim", "evidence", "severity"],
                  },
              },
          },
          "required": ["summary", "findings"],
      },
  }
  ```

  ```typescript TypeScript
  const WORKFLOW_TOOL: Anthropic.Tool = {
    name: "Workflow",
    description: [
      "Orchestrate a multiagent workflow: split a large task into independent subtasks " +
        "and run them as parallel agents, then collect their results.",
      "Opt-in: only use this tool when the user explicitly asks for a workflow, or when a " +
        "system message confirms that orchestration mode is on.",
      "Quality patterns: adversarial verification (a second wave of agents checks the first " +
        "wave's findings against the source), a completeness critic (one agent hunts for what " +
        "the others missed), and multiphase sequencing (understand, design, implement, and " +
        "review as separate workflow calls, reading results between phases). A useful default " +
        "is hybrid: scout inline first to discover the work-list, then fan out over it.",
      "Granularity: scope each subtask to a distinct concern, component, or question rather " +
        "than per line or per file section. Scale the count to what the user asked for: a " +
        "focused review of a module of a few hundred lines rarely needs more than about ten " +
        "subtasks; a broad audit of a large codebase can justify more.",
      "Standing consent: while a system message confirms orchestration mode is on, that " +
        "opt-in is standing. Author and run a workflow for every substantive task by default, " +
        "and lean toward verifying findings adversarially. Work solo only on conversational " +
        "turns or trivial mechanical edits. When a system message says the mode is off, " +
        "revert to the opt-in rule above."
    ].join("\n\n"),
    input_schema: {
      type: "object",
      properties: {
        subtasks: {
          type: "array",
          items: { type: "string" },
          description: "Independent subtask prompts to run as parallel agents"
        }
      },
      required: ["subtasks"]
    }
  };

  const BASH_TOOL: Anthropic.ToolBash20250124 = { type: "bash_20250124", name: "bash" };

  const REPORT_TOOL: Anthropic.Tool = {
    name: "report_findings",
    description:
      "Report the final findings for your subtask. Call this exactly once, when you are " +
      "done investigating; it ends your task.",
    input_schema: {
      type: "object",
      properties: {
        summary: { type: "string", description: "Two or three sentences of synthesis" },
        findings: {
          type: "array",
          items: {
            type: "object",
            properties: {
              claim: { type: "string", description: "The finding, one sentence" },
              evidence: {
                type: "string",
                description: "How it was verified (file, line, or command output)"
              },
              severity: { type: "string", enum: ["high", "medium", "low", "info"] }
            },
            required: ["claim", "evidence", "severity"]
          }
        }
      },
      required: ["summary", "findings"]
    }
  };
  ```

  ```csharp C#
  Tool workflowTool = new()
  {
      Name = "Workflow",
      Description = """
          Orchestrate a multiagent workflow: split a large task into independent subtasks and run them as parallel agents, then collect their results.

          Opt-in: only use this tool when the user explicitly asks for a workflow, or when a system message confirms that orchestration mode is on.

          Quality patterns: adversarial verification (a second wave of agents checks the first wave's findings against the source), a completeness critic (one agent hunts for what the others missed), and multiphase sequencing (understand, design, implement, and review as separate workflow calls, reading results between phases). A useful default is hybrid: scout inline first to discover the work-list, then fan out over it.

          Granularity: scope each subtask to a distinct concern, component, or question rather than per line or per file section. Scale the count to what the user asked for: a focused review of a module of a few hundred lines rarely needs more than about ten subtasks; a broad audit of a large codebase can justify more.

          Standing consent: while a system message confirms orchestration mode is on, that opt-in is standing. Author and run a workflow for every substantive task by default, and lean toward verifying findings adversarially. Work solo only on conversational turns or trivial mechanical edits. When a system message says the mode is off, revert to the opt-in rule above.
          """,
      InputSchema = new()
      {
          Properties = new Dictionary<string, JsonElement>
          {
              ["subtasks"] = JsonSerializer.SerializeToElement(new
              {
                  type = "array",
                  items = new { type = "string" },
                  description = "Independent subtask prompts to run as parallel agents",
              }),
          },
          Required = ["subtasks"],
      },
  };

  ToolBash20250124 bashTool = new();

  Tool reportTool = new()
  {
      Name = "report_findings",
      Description =
          "Report the final findings for your subtask. Call this exactly once, when you are "
          + "done investigating; it ends your task.",
      InputSchema = new()
      {
          Properties = new Dictionary<string, JsonElement>
          {
              ["summary"] = JsonSerializer.SerializeToElement(new
              {
                  type = "string",
                  description = "Two or three sentences of synthesis",
              }),
              ["findings"] = JsonSerializer.SerializeToElement(new
              {
                  type = "array",
                  items = new
                  {
                      type = "object",
                      properties = new
                      {
                          claim = new { type = "string", description = "The finding, one sentence" },
                          evidence = new
                          {
                              type = "string",
                              description = "How it was verified (file, line, or command output)",
                          },
                          severity = new { type = "string", @enum = new[] { "high", "medium", "low", "info" } },
                      },
                      required = new[] { "claim", "evidence", "severity" },
                  },
              }),
          },
          Required = ["summary", "findings"],
      },
  };
  ```

  ```go Go
  var workflowTool = anthropic.ToolUnionParam{
  	OfTool: &anthropic.ToolParam{
  		Name: "Workflow",
  		Description: anthropic.String("Orchestrate a multiagent workflow: split a large task into independent subtasks " +
  			"and run them as parallel agents, then collect their results.\n\n" +
  			"Opt-in: only use this tool when the user explicitly asks for a workflow, or when a " +
  			"system message confirms that orchestration mode is on.\n\n" +
  			"Quality patterns: adversarial verification (a second wave of agents checks the first " +
  			"wave's findings against the source), a completeness critic (one agent hunts for what " +
  			"the others missed), and multiphase sequencing (understand, design, implement, and " +
  			"review as separate workflow calls, reading results between phases). A useful default " +
  			"is hybrid: scout inline first to discover the work-list, then fan out over it.\n\n" +
  			"Granularity: scope each subtask to a distinct concern, component, or question rather " +
  			"than per line or per file section. Scale the count to what the user asked for: a " +
  			"focused review of a module of a few hundred lines rarely needs more than about ten " +
  			"subtasks; a broad audit of a large codebase can justify more.\n\n" +
  			"Standing consent: while a system message confirms orchestration mode is on, that " +
  			"opt-in is standing. Author and run a workflow for every substantive task by default, " +
  			"and lean toward verifying findings adversarially. Work solo only on conversational " +
  			"turns or trivial mechanical edits. When a system message says the mode is off, " +
  			"revert to the opt-in rule above."),
  		InputSchema: anthropic.ToolInputSchemaParam{
  			Properties: map[string]any{
  				"subtasks": map[string]any{
  					"type":        "array",
  					"items":       map[string]any{"type": "string"},
  					"description": "Independent subtask prompts to run as parallel agents",
  				},
  			},
  			Required: []string{"subtasks"},
  		},
  	},
  }

  var bashTool = anthropic.ToolUnionParam{
  	OfBashTool20250124: &anthropic.ToolBash20250124Param{},
  }

  var reportTool = anthropic.ToolUnionParam{
  	OfTool: &anthropic.ToolParam{
  		Name: "report_findings",
  		Description: anthropic.String("Report the final findings for your subtask. Call this exactly once, when you are " +
  			"done investigating; it ends your task."),
  		InputSchema: anthropic.ToolInputSchemaParam{
  			Properties: map[string]any{
  				"summary": map[string]any{"type": "string", "description": "Two or three sentences of synthesis"},
  				"findings": map[string]any{
  					"type": "array",
  					"items": map[string]any{
  						"type": "object",
  						"properties": map[string]any{
  							"claim": map[string]any{"type": "string", "description": "The finding, one sentence"},
  							"evidence": map[string]any{
  								"type":        "string",
  								"description": "How it was verified (file, line, or command output)",
  							},
  							"severity": map[string]any{"type": "string", "enum": []string{"high", "medium", "low", "info"}},
  						},
  						"required": []string{"claim", "evidence", "severity"},
  					},
  				},
  			},
  			Required: []string{"summary", "findings"},
  		},
  	},
  }
  ```

  ```java Java
  static final Tool WORKFLOW_TOOL = Tool.builder()
      .name("Workflow")
      .description("""
          Orchestrate a multiagent workflow: split a large task into independent subtasks \
          and run them as parallel agents, then collect their results.

          Opt-in: only use this tool when the user explicitly asks for a workflow, or when a \
          system message confirms that orchestration mode is on.

          Quality patterns: adversarial verification (a second wave of agents checks the first \
          wave's findings against the source), a completeness critic (one agent hunts for what \
          the others missed), and multiphase sequencing (understand, design, implement, and \
          review as separate workflow calls, reading results between phases). A useful default \
          is hybrid: scout inline first to discover the work-list, then fan out over it.

          Granularity: scope each subtask to a distinct concern, component, or question rather \
          than per line or per file section. Scale the count to what the user asked for: a \
          focused review of a module of a few hundred lines rarely needs more than about ten \
          subtasks; a broad audit of a large codebase can justify more.

          Standing consent: while a system message confirms orchestration mode is on, that \
          opt-in is standing. Author and run a workflow for every substantive task by default, \
          and lean toward verifying findings adversarially. Work solo only on conversational \
          turns or trivial mechanical edits. When a system message says the mode is off, \
          revert to the opt-in rule above.""")
      .inputSchema(Tool.InputSchema.builder()
          .properties(Tool.InputSchema.Properties.builder()
              .putAdditionalProperty("subtasks", JsonValue.from(Map.of(
                  "type", "array",
                  "items", Map.of("type", "string"),
                  "description", "Independent subtask prompts to run as parallel agents")))
              .build())
          .putAdditionalProperty("required", JsonValue.from(List.of("subtasks")))
          .build())
      .build();

  static final ToolBash20250124 BASH_TOOL = ToolBash20250124.builder().build();

  static final Tool REPORT_TOOL = Tool.builder()
      .name("report_findings")
      .description("""
          Report the final findings for your subtask. Call this exactly once, when you are \
          done investigating; it ends your task.""")
      .inputSchema(Tool.InputSchema.builder()
          .properties(Tool.InputSchema.Properties.builder()
              .putAdditionalProperty("summary", JsonValue.from(Map.of(
                  "type", "string",
                  "description", "Two or three sentences of synthesis")))
              .putAdditionalProperty("findings", JsonValue.from(Map.of(
                  "type", "array",
                  "items", Map.of(
                      "type", "object",
                      "properties", Map.of(
                          "claim", Map.of(
                              "type", "string",
                              "description", "The finding, one sentence"),
                          "evidence", Map.of(
                              "type", "string",
                              "description", "How it was verified (file, line, or command output)"),
                          "severity", Map.of(
                              "type", "string",
                              "enum", List.of("high", "medium", "low", "info"))),
                      "required", List.of("claim", "evidence", "severity")))))
              .build())
          .putAdditionalProperty("required", JsonValue.from(List.of("summary", "findings")))
          .build())
      .build();
  ```

  ```php PHP
  const WORKFLOW_TOOL = [
      'name' => 'Workflow',
      'description' =>
          'Orchestrate a multiagent workflow: split a large task into independent subtasks '
          . "and run them as parallel agents, then collect their results.\n\n"
          . 'Opt-in: only use this tool when the user explicitly asks for a workflow, or when a '
          . "system message confirms that orchestration mode is on.\n\n"
          . 'Quality patterns: adversarial verification (a second wave of agents checks the first '
          . 'wave\'s findings against the source), a completeness critic (one agent hunts for what '
          . 'the others missed), and multiphase sequencing (understand, design, implement, and '
          . 'review as separate workflow calls, reading results between phases). A useful default '
          . "is hybrid: scout inline first to discover the work-list, then fan out over it.\n\n"
          . 'Granularity: scope each subtask to a distinct concern, component, or question rather '
          . 'than per line or per file section. Scale the count to what the user asked for: a '
          . 'focused review of a module of a few hundred lines rarely needs more than about ten '
          . "subtasks; a broad audit of a large codebase can justify more.\n\n"
          . 'Standing consent: while a system message confirms orchestration mode is on, that '
          . 'opt-in is standing. Author and run a workflow for every substantive task by default, '
          . 'and lean toward verifying findings adversarially. Work solo only on conversational '
          . 'turns or trivial mechanical edits. When a system message says the mode is off, '
          . 'revert to the opt-in rule above.',
      'input_schema' => [
          'type' => 'object',
          'properties' => [
              'subtasks' => [
                  'type' => 'array',
                  'items' => ['type' => 'string'],
                  'description' => 'Independent subtask prompts to run as parallel agents',
              ],
          ],
          'required' => ['subtasks'],
      ],
  ];

  const BASH_TOOL = ['type' => 'bash_20250124', 'name' => 'bash'];

  const REPORT_TOOL = [
      'name' => 'report_findings',
      'description' =>
          'Report the final findings for your subtask. Call this exactly once, when you are '
          . 'done investigating; it ends your task.',
      'input_schema' => [
          'type' => 'object',
          'properties' => [
              'summary' => ['type' => 'string', 'description' => 'Two or three sentences of synthesis'],
              'findings' => [
                  'type' => 'array',
                  'items' => [
                      'type' => 'object',
                      'properties' => [
                          'claim' => ['type' => 'string', 'description' => 'The finding, one sentence'],
                          'evidence' => [
                              'type' => 'string',
                              'description' => 'How it was verified (file, line, or command output)',
                          ],
                          'severity' => ['type' => 'string', 'enum' => ['high', 'medium', 'low', 'info']],
                      ],
                      'required' => ['claim', 'evidence', 'severity'],
                  ],
              ],
          ],
          'required' => ['summary', 'findings'],
      ],
  ];
  ```

  ```ruby Ruby
  WORKFLOW_TOOL = {
    name: "Workflow",
    description:
      "Orchestrate a multiagent workflow: split a large task into independent subtasks " \
      "and run them as parallel agents, then collect their results.\n\n" \
      "Opt-in: only use this tool when the user explicitly asks for a workflow, or when a " \
      "system message confirms that orchestration mode is on.\n\n" \
      "Quality patterns: adversarial verification (a second wave of agents checks the first " \
      "wave's findings against the source), a completeness critic (one agent hunts for what " \
      "the others missed), and multiphase sequencing (understand, design, implement, and " \
      "review as separate workflow calls, reading results between phases). A useful default " \
      "is hybrid: scout inline first to discover the work-list, then fan out over it.\n\n" \
      "Granularity: scope each subtask to a distinct concern, component, or question rather " \
      "than per line or per file section. Scale the count to what the user asked for: a " \
      "focused review of a module of a few hundred lines rarely needs more than about ten " \
      "subtasks; a broad audit of a large codebase can justify more.\n\n" \
      "Standing consent: while a system message confirms orchestration mode is on, that " \
      "opt-in is standing. Author and run a workflow for every substantive task by default, " \
      "and lean toward verifying findings adversarially. Work solo only on conversational " \
      "turns or trivial mechanical edits. When a system message says the mode is off, " \
      "revert to the opt-in rule above.",
    input_schema: {
      type: "object",
      properties: {
        subtasks: {
          type: "array",
          items: {type: "string"},
          description: "Independent subtask prompts to run as parallel agents"
        }
      },
      required: ["subtasks"]
    }
  }.freeze

  BASH_TOOL = {type: "bash_20250124", name: "bash"}.freeze

  REPORT_TOOL = {
    name: "report_findings",
    description:
      "Report the final findings for your subtask. Call this exactly once, when you are " \
      "done investigating; it ends your task.",
    input_schema: {
      type: "object",
      properties: {
        summary: {type: "string", description: "Two or three sentences of synthesis"},
        findings: {
          type: "array",
          items: {
            type: "object",
            properties: {
              claim: {type: "string", description: "The finding, one sentence"},
              evidence: {
                type: "string",
                description: "How it was verified (file, line, or command output)"
              },
              severity: {type: "string", enum: ["high", "medium", "low", "info"]}
            },
            required: ["claim", "evidence", "severity"]
          }
        }
      },
      required: ["summary", "findings"]
    }
  }.freeze
  ```

  ```rust Rust
  const WORKFLOW_DESCRIPTION: &str = "\
  Orchestrate a multiagent workflow: split a large task into independent subtasks \
  and run them as parallel agents, then collect their results.

  Opt-in: only use this tool when the user explicitly asks for a workflow, or when a \
  system message confirms that orchestration mode is on.

  Quality patterns: adversarial verification (a second wave of agents checks the first \
  wave's findings against the source), a completeness critic (one agent hunts for what \
  the others missed), and multiphase sequencing (understand, design, implement, and \
  review as separate workflow calls, reading results between phases). A useful default \
  is hybrid: scout inline first to discover the work-list, then fan out over it.

  Granularity: scope each subtask to a distinct concern, component, or question rather \
  than per line or per file section. Scale the count to what the user asked for: a \
  focused review of a module of a few hundred lines rarely needs more than about ten \
  subtasks; a broad audit of a large codebase can justify more.

  Standing consent: while a system message confirms orchestration mode is on, that \
  opt-in is standing. Author and run a workflow for every substantive task by default, \
  and lean toward verifying findings adversarially. Work solo only on conversational \
  turns or trivial mechanical edits. When a system message says the mode is off, \
  revert to the opt-in rule above.";

  #[derive(JsonSchema)]
  struct Workflow {
      /// Independent subtask prompts to run as parallel agents
      subtasks: Vec<String>,
  }

  fn workflow_tool() -> Tool {
      Tool::for_type::<Workflow>("Workflow").description(WORKFLOW_DESCRIPTION)
  }

  #[derive(JsonSchema)]
  struct Report {
      /// Two or three sentences of synthesis
      summary: String,
      findings: Vec<Finding>,
  }

  #[derive(JsonSchema)]
  struct Finding {
      /// The finding, one sentence
      claim: String,
      /// How it was verified (file, line, or command output)
      evidence: String,
      severity: Severity,
  }

  #[derive(JsonSchema)]
  #[schemars(rename_all = "lowercase")]
  enum Severity {
      High,
      Medium,
      Low,
      Info,
  }

  fn report_tool() -> Tool {
      Tool::for_type::<Report>("report_findings").description(
          "Report the final findings for your subtask. Call this exactly once, when you are \
           done investigating; it ends your task.",
      )
  }
  ```
</CodeGroup>

## Run the bash tool locally

The bash handler runs the requested command with a timeout, captures combined stdout and stderr, and truncates the result so a runaway command can’t flood the context window. Commands run in the directory you launch the example from, so pointing it at a project means starting it there; when `DOC_TEST_MODE` is set, the harness instead gives bash a small throwaway fixture directory that is removed on exit. There is no sandbox here: the command runs with the permissions of the process that launched the example. For clarity this example runs each call in a fresh subshell rather than maintaining the persistent session the `bash_20250124` contract describes; a production agent should back the tool with a long-lived shell so that working directory, environment, and the `restart` action behave as documented.

<CodeGroup exclude="shell:cURL, shell:CLI">
  <CodeGroupItem language="cURL">
    Run the requested command in code.
  </CodeGroupItem>

  <CodeGroupItem language="CLI">
    Run the requested command in code.
  </CodeGroupItem>

  ```python Python
  # Run bash where the example was launched. In DOC_TEST_MODE the docs harness
  # points it at a throwaway fixture directory instead, removed on exit.
  if DOC_TEST_MODE:
      WORK_DIR = tempfile.mkdtemp(prefix="orchestration-")
      atexit.register(shutil.rmtree, WORK_DIR, ignore_errors=True)
      with open(os.path.join(WORK_DIR, "sample.py"), "w") as fixture:
          fixture.write(
              "def fib(n):\n"
              "    return n if n < 2 else fib(n - 1) + fib(n - 2)\n\n"
              "print(fib(10))\n"
          )
  else:
      WORK_DIR = os.getcwd()


  def run_bash(command: str) -> tuple[str, bool]:
      """Run a shell command and return (output, is_error). No sandbox: example code only."""
      print(f"[bash] {command}", file=sys.stderr)
      # Unset the API credentials and skip ~/.bashrc, which could export them again.
      without_keys = ["env", "-u", "ANTHROPIC_API_KEY", "-u", "ANTHROPIC_AUTH_TOKEN"]
      try:
          proc = subprocess.run(
              [*without_keys, "bash", "--norc", "-c", command],
              cwd=WORK_DIR,
              capture_output=True,
              text=True,
              errors="replace",
              timeout=BASH_TIMEOUT_SECONDS,
          )
      except subprocess.TimeoutExpired:
          return f"command timed out after {BASH_TIMEOUT_SECONDS}s", True
      output = (proc.stdout + proc.stderr).strip() or "(no output)"
      if len(output) > TOOL_RESULT_MAX_CHARS:
          output = (
              output[:TOOL_RESULT_MAX_CHARS]
              + f"\n(truncated at {TOOL_RESULT_MAX_CHARS} chars)"
          )
      if proc.returncode != 0:
          output = f"(exit code {proc.returncode})\n{output}"
      return output, proc.returncode != 0


  def handle_bash_block(block) -> tuple[str, bool]:
      if block.input.get("restart") is True:
          return "Shell restarted.", False
      command = block.input.get("command")
      if not isinstance(command, str) or not command:
          return "bash error: no command was provided.", True
      return run_bash(command)
  ```

  ```typescript TypeScript
  type ToolOutcome = { output: string; isError: boolean };

  // Run bash where the example was launched. In DOC_TEST_MODE the docs harness
  // points it at a throwaway fixture directory instead, removed when the program ends.
  await using fixtureDir = DOC_TEST_MODE
    ? await mkdtempDisposable(join(tmpdir(), "orchestration-"))
    : null;
  const WORK_DIR = fixtureDir?.path ?? process.cwd();
  if (fixtureDir) {
    await writeFile(
      join(WORK_DIR, "sample.py"),
      `def fib(n):
      return n if n < 2 else fib(n - 1) + fib(n - 2)

  print(fib(10))
  `
    );
  }

  // Run a shell command and return its output. No sandbox: example code only.
  function runBash(command: string): Promise<ToolOutcome> {
    console.error(`[bash] ${command}`);
    // Unset the API credentials and skip ~/.bashrc, which could export them again.
    const withoutKeys = ["-u", "ANTHROPIC_API_KEY", "-u", "ANTHROPIC_AUTH_TOKEN"];
    const args = [...withoutKeys, "bash", "--norc", "-c", command];
    const options = {
      cwd: WORK_DIR,
      timeout: BASH_TIMEOUT_SECONDS * 1000,
      maxBuffer: 16 * 1024 * 1024
    };
    return new Promise((resolve) => {
      execFile("env", args, options, (error, stdout, stderr) => {
        if (error?.killed) {
          resolve({ output: `command timed out after ${BASH_TIMEOUT_SECONDS}s`, isError: true });
          return;
        }
        const exitCode = error === null ? 0 : typeof error.code === "number" ? error.code : 1;
        let output = (stdout + stderr).trim() || "(no output)";
        const codePoints = [...output];
        if (codePoints.length > TOOL_RESULT_MAX_CHARS) {
          const kept = codePoints.slice(0, TOOL_RESULT_MAX_CHARS).join("");
          output = `${kept}\n(truncated at ${TOOL_RESULT_MAX_CHARS} chars)`;
        }
        if (exitCode !== 0) {
          output = `(exit code ${exitCode})\n${output}`;
        }
        resolve({ output, isError: exitCode !== 0 });
      });
    });
  }

  async function handleBashBlock(block: Anthropic.ToolUseBlock): Promise<ToolOutcome> {
    const { command, restart } = block.input as { command?: string; restart?: boolean };
    if (restart === true) {
      return { output: "Shell restarted.", isError: false };
    }
    if (!command) {
      return { output: "bash error: no command was provided.", isError: true };
    }
    return runBash(command);
  }
  ```

  ```csharp C#
  // Run bash where the example was launched. In DOC_TEST_MODE the docs harness
  // points it at a throwaway fixture directory instead, removed on exit.
  var workDir = Environment.CurrentDirectory;
  if (docTestMode)
  {
      workDir = Directory.CreateTempSubdirectory("orchestration-").FullName;
      await File.WriteAllTextAsync(Path.Combine(workDir, "sample.py"), """
          def fib(n):
              return n if n < 2 else fib(n - 1) + fib(n - 2)

          print(fib(10))

          """);
      var fixtureDir = workDir;
      AppDomain.CurrentDomain.ProcessExit += (_, _) =>
      {
          try { Directory.Delete(fixtureDir, recursive: true); }
          catch { /* Best-effort cleanup; the OS tmp sweeper handles leftovers. */ }
      };
  }

  // Run a shell command and return its output plus an error flag. No sandbox: example code only.
  async Task<(string Output, bool IsError)> RunBash(string command)
  {
      Console.Error.WriteLine($"[bash] {command}");
      // Unset the API credentials and skip ~/.bashrc, which could export them again.
      using var process = Process.Start(new ProcessStartInfo("/usr/bin/env")
      {
          ArgumentList = { "-u", "ANTHROPIC_API_KEY", "-u", "ANTHROPIC_AUTH_TOKEN", "bash", "--norc", "-c", command },
          WorkingDirectory = workDir,
          RedirectStandardOutput = true,
          RedirectStandardError = true,
      });
      if (process is null)
      {
          return ("bash error: the shell process failed to start.", true);
      }
      var stdoutTask = process.StandardOutput.ReadToEndAsync();
      var stderrTask = process.StandardError.ReadToEndAsync();
      using var timeout = new CancellationTokenSource(TimeSpan.FromSeconds(bashTimeoutSeconds));
      try
      {
          await process.WaitForExitAsync(timeout.Token);
      }
      catch (OperationCanceledException)
      {
          process.Kill(entireProcessTree: true);
          // Let the reader tasks finish before the process is disposed.
          try
          {
              await Task.WhenAll(stdoutTask, stderrTask);
          }
          catch
          {
              // The output is discarded on timeout, so reader failures are ignored too.
          }
          return ($"command timed out after {bashTimeoutSeconds}s", true);
      }
      var output = (await stdoutTask + await stderrTask).Trim();
      if (output.Length == 0)
      {
          output = "(no output)";
      }
      if (output.Length > toolResultMaxChars)
      {
          output = output[..toolResultMaxChars] + $"\n(truncated at {toolResultMaxChars} chars)";
      }
      if (process.ExitCode != 0)
      {
          output = $"(exit code {process.ExitCode})\n{output}";
      }
      return (output, process.ExitCode != 0);
  }

  // Run one bash tool call requested by the model.
  async Task<(string Output, bool IsError)> HandleBashBlock(ToolUseBlock block)
  {
      if (block.Input.GetValueOrDefault("restart").ValueKind is JsonValueKind.True)
      {
          return ("Shell restarted.", false);
      }
      return block.Input.GetValueOrDefault("command") is { ValueKind: JsonValueKind.String } command
          && command.GetString() is { Length: > 0 } commandText
          ? await RunBash(commandText)
          : ("bash error: no command was provided.", true);
  }
  ```

  ```go Go
  // Run bash where the example was launched. In DOC_TEST_MODE the docs harness
  // points it at a throwaway fixture directory instead, removed on exit.
  var workDir = func() string {
  	if !docTestMode {
  		dir, err := os.Getwd()
  		if err != nil {
  			log.Fatal(err)
  		}
  		return dir
  	}
  	dir, err := os.MkdirTemp("", "orchestration-")
  	if err != nil {
  		log.Fatal(err)
  	}
  	const fixture = `def fib(n):
      return n if n < 2 else fib(n - 1) + fib(n - 2)

  print(fib(10))
  `
  	if err := os.WriteFile(filepath.Join(dir, "sample.py"), []byte(fixture), 0o644); err != nil {
  		log.Fatal(err)
  	}
  	return dir
  }()

  // runBash runs a shell command and returns its output plus an error flag.
  // No sandbox: example code only.
  func runBash(ctx context.Context, command string) (string, bool) {
  	fmt.Fprintf(os.Stderr, "[bash] %s\n", command)
  	ctx, cancel := context.WithTimeout(ctx, bashTimeoutSeconds*time.Second)
  	defer cancel()
  	// Unset the API credentials and skip ~/.bashrc, which could export them again.
  	cmd := exec.CommandContext(ctx, "env", "-u", "ANTHROPIC_API_KEY", "-u", "ANTHROPIC_AUTH_TOKEN",
  		"bash", "--norc", "-c", command)
  	cmd.Dir = workDir
  	combined, err := cmd.CombinedOutput()
  	if errors.Is(ctx.Err(), context.DeadlineExceeded) {
  		return fmt.Sprintf("command timed out after %ds", bashTimeoutSeconds), true
  	}
  	output := strings.TrimSpace(string(combined))
  	if output == "" {
  		output = "(no output)"
  	}
  	if runes := []rune(output); len(runes) > toolResultMaxChars {
  		output = string(runes[:toolResultMaxChars]) + fmt.Sprintf("\n(truncated at %d chars)", toolResultMaxChars)
  	}
  	if err == nil {
  		return output, false
  	}
  	if exitErr, ok := errors.AsType[*exec.ExitError](err); ok {
  		return fmt.Sprintf("(exit code %d)\n%s", exitErr.ExitCode(), output), true
  	}
  	return fmt.Sprintf("(%s)\n%s", err, output), true
  }

  // handleBashBlock runs one bash tool call requested by the model.
  func handleBashBlock(ctx context.Context, block anthropic.ToolUseBlock) (string, bool) {
  	var input struct {
  		Command string `json:"command"`
  		Restart bool   `json:"restart"`
  	}
  	if err := json.Unmarshal(block.Input, &input); err != nil {
  		return fmt.Sprintf("bash error: could not parse input: %s", err), true
  	}
  	if input.Restart {
  		return "Shell restarted.", false
  	}
  	if input.Command == "" {
  		return "bash error: no command was provided.", true
  	}
  	return runBash(ctx, input.Command)
  }
  ```

  ```java Java
  record ToolOutput(String output, boolean isError) {}

  // Run bash where the example was launched. In DOC_TEST_MODE the docs harness
  // points it at a throwaway fixture directory instead, removed on exit.
  static final Path WORK_DIR = createWorkDir();

  static Path createWorkDir() {
      if (!DOC_TEST_MODE) {
          return Path.of(System.getProperty("user.dir"));
      }
      try {
          var dir = Files.createTempDirectory("orchestration-");
          Files.writeString(dir.resolve("sample.py"), """
              def fib(n):
                  return n if n < 2 else fib(n - 1) + fib(n - 2)

              print(fib(10))
              """);
          Runtime.getRuntime().addShutdownHook(new Thread(() -> {
              // Best-effort cleanup; the OS tmp sweeper handles leftovers.
              try (var paths = Files.walk(dir)) {
                  paths.sorted(Comparator.reverseOrder()).forEach(path -> {
                      try { Files.deleteIfExists(path); } catch (IOException _) {}
                  });
              } catch (IOException _) {}
          }));
          return dir;
      } catch (IOException error) {
          throw new UncheckedIOException(error);
      }
  }

  // Run a shell command and return its output plus an error flag. No sandbox: example code only.
  ToolOutput runBash(String command) throws InterruptedException {
      System.err.println("[bash] " + command);
      Process process;
      try {
          // Unset the API credentials and skip ~/.bashrc, which could export them again.
          process = new ProcessBuilder("env", "-u", "ANTHROPIC_API_KEY", "-u", "ANTHROPIC_AUTH_TOKEN",
                  "bash", "--norc", "-c", command)
              .directory(WORK_DIR.toFile())
              .redirectErrorStream(true)
              .start();
      } catch (IOException error) {
          return new ToolOutput("(" + error + ")", true);
      }
      // Drain stdout on another thread so a filled pipe cannot stall the timeout wait that follows.
      CompletableFuture<String> outputReader = CompletableFuture.supplyAsync(() -> {
          try (var stdout = process.getInputStream()) {
              return new String(stdout.readAllBytes(), StandardCharsets.UTF_8);
          } catch (IOException _) {
              return "";
          }
      });
      if (!process.waitFor(BASH_TIMEOUT_SECONDS, TimeUnit.SECONDS)) {
          process.destroyForcibly();
          outputReader.cancel(true);
          return new ToolOutput("command timed out after " + BASH_TIMEOUT_SECONDS + "s", true);
      }
      String output = outputReader.join().strip();
      if (output.isEmpty()) {
          output = "(no output)";
      } else if (output.length() > TOOL_RESULT_MAX_CHARS) {
          output = output.substring(0, TOOL_RESULT_MAX_CHARS)
              + "\n(truncated at " + TOOL_RESULT_MAX_CHARS + " chars)";
      }
      int exitCode = process.exitValue();
      return exitCode == 0
          ? new ToolOutput(output, false)
          : new ToolOutput("(exit code " + exitCode + ")\n" + output, true);
  }

  // A tool call's input fields, or an empty map if the model sent something other than an object.
  Map<String, JsonValue> toolInput(ToolUseBlock toolUse) {
      return toolUse._input() instanceof JsonObject object ? object.values() : Map.of();
  }

  // Run one bash tool call requested by the model.
  ToolOutput handleBashBlock(ToolUseBlock toolUse) throws InterruptedException {
      Map<String, JsonValue> input = toolInput(toolUse);
      if (input.get("restart") instanceof JsonBoolean restart && restart.value()) {
          return new ToolOutput("Shell restarted.", false);
      }
      String command = input.get("command") instanceof JsonString text ? text.value() : "";
      if (command.isEmpty()) {
          return new ToolOutput("bash error: no command was provided.", true);
      }
      return runBash(command);
  }
  ```

  ```php PHP
  // Run bash where the example was launched. In DOC_TEST_MODE the docs harness
  // points it at a throwaway fixture directory instead, removed on exit.
  if (DOC_TEST_MODE) {
      $workDir = sys_get_temp_dir() . '/orchestration-' . bin2hex(random_bytes(8));
      if (!mkdir($workDir, 0700)) {
          throw new \RuntimeException("could not create working directory {$workDir}");
      }
      file_put_contents(
          $workDir . '/sample.py',
          "def fib(n):\n"
          . "    return n if n < 2 else fib(n - 1) + fib(n - 2)\n\n"
          . "print(fib(10))\n",
      );
      register_shutdown_function(function () use ($workDir): void {
          foreach (glob($workDir . '/*') ?: [] as $entry) {
              @unlink($entry);
          }
          @rmdir($workDir);
      });
  } else {
      $workDir = getcwd() ?: '.';
  }
  define('WORK_DIR', $workDir);

  /**
   * Run a shell command and return [output, isError]. The coreutils timeout command
   * enforces the time limit. No sandbox: example code only.
   */
  function runBash(string $command): array
  {
      fwrite(STDERR, "[bash] {$command}\n");
      // Requires GNU coreutils 'timeout'. On macOS: brew install coreutils, or replace with gtimeout.
      // Unset the API credentials and skip ~/.bashrc, which could export them again.
      exec(
          'cd ' . escapeshellarg(WORK_DIR) . ' && timeout ' . BASH_TIMEOUT_SECONDS
              . ' env -u ANTHROPIC_API_KEY -u ANTHROPIC_AUTH_TOKEN'
              . ' bash --norc -c ' . escapeshellarg($command) . ' 2>&1',
          $outputLines,
          $exitCode,
      );
      if ($exitCode === 124) {
          return ['command timed out after ' . BASH_TIMEOUT_SECONDS . 's', true];
      }
      $output = trim(implode("\n", $outputLines));
      if ($output === '') {
          $output = '(no output)';
      }
      if (mb_strlen($output) > TOOL_RESULT_MAX_CHARS) {
          $output = mb_substr($output, 0, TOOL_RESULT_MAX_CHARS)
              . "\n(truncated at " . TOOL_RESULT_MAX_CHARS . ' chars)';
      }
      if ($exitCode !== 0) {
          $output = "(exit code {$exitCode})\n{$output}";
      }
      return [$output, $exitCode !== 0];
  }

  /** Run one bash tool call requested by the model. */
  function handleBashBlock(ToolUseBlock $block): array
  {
      if (($block->input['restart'] ?? null) === true) {
          return ['Shell restarted.', false];
      }
      $command = $block->input['command'] ?? '';
      if (!is_string($command) || $command === '') {
          return ['bash error: no command was provided.', true];
      }
      return runBash($command);
  }
  ```

  ```ruby Ruby
  # Run bash where the example was launched. In DOC_TEST_MODE the docs harness
  # points it at a throwaway fixture directory instead, removed on exit.
  WORK_DIR =
    if DOC_TEST_MODE
      Dir.mktmpdir("orchestration-").tap do |dir|
        File.write(File.join(dir, "sample.py"), <<~PYTHON)
          def fib(n):
              return n if n < 2 else fib(n - 1) + fib(n - 2)

          print(fib(10))
        PYTHON
        at_exit { FileUtils.remove_entry(dir, true) }
      end
    else
      Dir.pwd
    end

  # Tool input arrives as a Hash or as a raw JSON string from the streaming
  # accumulator; normalize either shape to a string-keyed Hash.
  def parse_tool_input(raw)
    return raw.transform_keys(&:to_s) if raw.is_a?(Hash)
    parsed = JSON.parse(raw.to_s) rescue nil
    parsed.is_a?(Hash) ? parsed : {}
  end

  # Run a shell command and return [output, is_error]. No sandbox: example code only.
  def run_bash(command)
    warn "[bash] #{command}"
    begin
      # Unset the API credentials and skip ~/.bashrc, which could export them again.
      stdin, stdout_and_stderr, wait_thr = Open3.popen2e(
        "env", "-u", "ANTHROPIC_API_KEY", "-u", "ANTHROPIC_AUTH_TOKEN",
        "bash", "--norc", "-c", command, pgroup: true, chdir: WORK_DIR
      )
      stdin.close
      reader = Thread.new { stdout_and_stderr.read.scrub }
      # Enforce the time limit with a monotonic-clock deadline so a timed-out command is
      # ended rather than left running in the background.
      deadline = Process.clock_gettime(Process::CLOCK_MONOTONIC) + BASH_TIMEOUT_SECONDS
      until wait_thr.join(0.1)
        next if Process.clock_gettime(Process::CLOCK_MONOTONIC) < deadline

        begin
          Process.kill("-TERM", wait_thr.pid)
        rescue Errno::ESRCH
        end
        unless wait_thr.join(2)
          begin
            Process.kill("-KILL", wait_thr.pid)
          rescue Errno::ESRCH
          end
        end
        wait_thr.join(5)
        reader.join(1) || reader.kill
        stdout_and_stderr.close rescue nil
        return ["command timed out after #{BASH_TIMEOUT_SECONDS}s", true]
      end
      status = wait_thr.value
      output = reader.value.strip
      stdout_and_stderr.close
      output = "(no output)" if output.empty?
      if output.length > TOOL_RESULT_MAX_CHARS
        output = "#{output[0, TOOL_RESULT_MAX_CHARS]}\n(truncated at #{TOOL_RESULT_MAX_CHARS} chars)"
      end
      output = "(exit code #{status.exitstatus})\n#{output}" unless status.success?
      [output, !status.success?]
    rescue Errno::ENOENT => e
      return ["bash error: #{e.message}", true]
    end
  end

  # Run one bash tool call requested by the model.
  def handle_bash_block(block)
    input = parse_tool_input(block.input)
    return ["Shell restarted.", false] if input["restart"] == true

    command = input["command"]
    return ["bash error: no command was provided.", true] unless command.is_a?(String) && !command.empty?

    run_bash(command)
  end

  # Convert response content to request-shaped params. The streaming accumulator
  # returns tool_use input as a raw JSON string and includes response-only fields,
  # so reshape each block to the request schema before echoing it back.
  def assistant_content_param(content)
    content.map do |block|
      case block
      when Anthropic::Models::ToolUseBlock
        input = parse_tool_input(block.input)
        {type: "tool_use", id: block.id, name: block.name, input: input}
      when Anthropic::Models::TextBlock
        {type: "text", text: block.text}
      when Anthropic::Models::ThinkingBlock
        {type: "thinking", thinking: block.thinking, signature: block.signature}
      when Anthropic::Models::RedactedThinkingBlock then {type: "redacted_thinking", data: block.data}
      else
        block.to_h
      end
    end
  end
  ```

  ```rust Rust
  /// Bash runs where the example was launched. In DOC_TEST_MODE, the docs harness
  /// points it at a throwaway fixture directory instead, removed on exit.
  fn enter_fixture_dir() -> io::Result<TempDir> {
      let dir = TempDir::new()?;
      let sample = "\
  def fib(n):
      return n if n < 2 else fib(n - 1) + fib(n - 2)

  print(fib(10))
  ";
      fs::write(dir.path().join("sample.py"), sample)?;
      env::set_current_dir(&dir)?;
      Ok(dir)
  }

  /// Runs a shell command and returns its output. No sandbox: example code only.
  async fn run_bash(command: &str) -> anyhow::Result<String> {
      eprintln!("[bash] {command}");
      // Unset the API credentials and skip ~/.bashrc, which could export them again.
      let process = Command::new("bash")
          .args(["--norc", "-c", command])
          .env_remove("ANTHROPIC_API_KEY")
          .env_remove("ANTHROPIC_AUTH_TOKEN")
          .stdin(Stdio::null())
          .kill_on_drop(true)
          .output();
      let finished = match timeout(BASH_TIMEOUT, process).await {
          Ok(finished) => finished?,
          Err(_) => bail!("command timed out after {BASH_TIMEOUT:?}"),
      };

      let bytes = [finished.stdout, finished.stderr].concat();
      let mut output = String::from_utf8_lossy(&bytes).trim().to_owned();
      if output.is_empty() {
          output.push_str("(no output)");
      }
      if let Some((end, _)) = output.char_indices().nth(TOOL_RESULT_MAX_CHARS) {
          output.truncate(end);
          output += &format!("\n(truncated at {TOOL_RESULT_MAX_CHARS} chars)");
      }
      ensure!(finished.status.success(), "({})\n{output}", finished.status);
      Ok(output)
  }

  #[derive(Default, serde::Deserialize)]
  #[serde(default)]
  struct BashInput {
      command: String,
      restart: bool,
  }

  async fn handle_bash_block(call: &ToolUseBlock) -> ToolResultBlockParam {
      let BashInput { command, restart } = match call.parse_input() {
          Ok(input) => input,
          Err(error) => return call.error_result(format!("bash error: {error}")),
      };
      if restart {
          return call.result("Shell restarted.");
      }
      if command.is_empty() {
          return call.error_result("bash error: no command was provided.");
      }
      match run_bash(&command).await {
          Ok(output) => call.result(output),
          Err(error) => call.error_result(error.to_string()),
      }
  }
  ```
</CodeGroup>

## Run one subagent

Each workflow subtask becomes its own small agent loop with the bash tool, running at the same effort as the main loop. A per-request timeout bounds each API call so a dropped connection degrades one subagent instead of stalling the whole run.

<CodeGroup exclude="shell:cURL, shell:CLI">
  <CodeGroupItem language="cURL">
    The full example needs more logic than a single shell command. Use the [Anthropic SDK](https://platform.claude.com/docs/en/cli-sdks-libraries/overview) to run it.
  </CodeGroupItem>

  <CodeGroupItem language="CLI">
    The full example needs more logic than a single shell command. Use the [Anthropic SDK](https://platform.claude.com/docs/en/cli-sdks-libraries/overview) to run it.
  </CodeGroupItem>

  ```python Python
  def run_subagent(model: str, prompt: str) -> str:
      """One subagent: a small nested agent loop with the bash tool plus report_findings.
      Subagents inherit the main loop's effort level."""
      subagent_system = (
          "You are one agent in a larger parallel fan-out, assigned a single subtask. "
          "Investigate it directly, using bash to check facts rather than guessing, and finish "
          "by calling report_findings exactly once. Return findings, not narration."
      )
      messages = [{"role": "user", "content": prompt}]
      for _ in range(MAX_SUBAGENT_TURNS):
          with client.messages.stream(
              model=model,
              max_tokens=64000,
              system=subagent_system,
              output_config={"effort": EFFORT},
              tools=[BASH_TOOL, REPORT_TOOL],
              messages=messages,
              timeout=REQUEST_TIMEOUT_SECONDS,
          ) as stream:
              response = stream.get_final_message()
          messages.append({"role": "assistant", "content": response.content})
          if response.stop_reason == "pause_turn":
              continue
          if response.stop_reason != "tool_use":
              text = "".join(
                  block.text for block in response.content if block.type == "text"
              )
              if response.stop_reason == "max_tokens":
                  text += "\n\n(warning: subagent response was truncated at max_tokens)"
              return text
          tool_results = []
          report = None
          for block in response.content:
              if block.type != "tool_use":
                  continue
              match block.name:
                  case "report_findings":
                      report = json.dumps(block.input, indent=2)
                      output, is_error = "Findings recorded.", False
                  case "bash":
                      output, is_error = handle_bash_block(block)
                  case _:
                      output, is_error = f"unknown tool: {block.name}", True
              tool_results.append(
                  {
                      "type": "tool_result",
                      "tool_use_id": block.id,
                      "content": output,
                      "is_error": is_error,
                  }
              )
          if report is not None:
              return report
          messages.append({"role": "user", "content": tool_results})
      return "(subagent hit the turn limit before finishing)"
  ```

  ```typescript TypeScript
  // One subagent: a small nested agent loop with the bash tool plus report_findings.
  // Subagents inherit the main loop's effort level.
  async function runSubagent(model: string, prompt: string): Promise<string> {
    const subagentSystem =
      "You are one agent in a larger parallel fan-out, assigned a single subtask. " +
      "Investigate it directly, using bash to check facts rather than guessing, and finish " +
      "by calling report_findings exactly once. Return findings, not narration.";
    const messages: Anthropic.MessageParam[] = [{ role: "user", content: prompt }];
    for (let turn = 0; turn < MAX_SUBAGENT_TURNS; turn++) {
      const response = await client.messages
        .stream(
          {
            model,
            max_tokens: 64000,
            system: subagentSystem,
            output_config: { effort: EFFORT },
            tools: [BASH_TOOL, REPORT_TOOL],
            messages
          },
          { signal: AbortSignal.timeout(REQUEST_TIMEOUT_SECONDS * 1000) }
        )
        .finalMessage();
      messages.push({ role: "assistant", content: response.content });
      if (response.stop_reason === "pause_turn") {
        continue;
      }
      if (response.stop_reason !== "tool_use") {
        let text = response.content
          .flatMap((block) => (block.type === "text" ? [block.text] : []))
          .join("");
        if (response.stop_reason === "max_tokens") {
          text += "\n\n(warning: subagent response was truncated at max_tokens)";
        }
        return text;
      }
      const toolResults: Anthropic.ToolResultBlockParam[] = [];
      let report: string | null = null;
      for (const block of response.content) {
        if (block.type !== "tool_use") {
          continue;
        }
        let outcome: ToolOutcome;
        switch (block.name) {
          case "report_findings":
            report = JSON.stringify(block.input, null, 2);
            outcome = { output: "Findings recorded.", isError: false };
            break;
          case "bash":
            outcome = await handleBashBlock(block);
            break;
          default:
            outcome = { output: `unknown tool: ${block.name}`, isError: true };
        }
        toolResults.push({
          type: "tool_result",
          tool_use_id: block.id,
          content: outcome.output,
          is_error: outcome.isError
        });
      }
      if (report !== null) {
        return report;
      }
      messages.push({ role: "user", content: toolResults });
    }
    return "(subagent hit the turn limit before finishing)";
  }
  ```

  ```csharp C#
  // One subagent: a small nested agent loop with the bash tool plus report_findings.
  // Subagents inherit the main loop's effort level.
  JsonSerializerOptions indented = new() { WriteIndented = true };

  async Task<string> RunSubagent(string prompt)
  {
      const string subagentSystem =
          "You are one agent in a larger parallel fan-out, assigned a single subtask. "
          + "Investigate it directly, using bash to check facts rather than guessing, and finish "
          + "by calling report_findings exactly once. Return findings, not narration.";
      List<MessageParam> messages = [new UserMessageParam { Content = prompt }];
      for (var turn = 0; turn < maxSubagentTurns; turn++)
      {
          using var deadline = new CancellationTokenSource(TimeSpan.FromSeconds(requestTimeoutSeconds));
          var response = await client.Messages.CreateStreaming(new MessageCreateParams
          {
              Model = model,
              MaxTokens = 64000,
              System = subagentSystem,
              OutputConfig = new OutputConfig { Effort = effort },
              Tools = [bashTool, reportTool],
              Messages = messages,
          }, cancellationToken: deadline.Token).Aggregate();
          messages.Add(new AssistantMessageParam
          {
              Content = response.Content.Select(block => new ContentBlockParam(block.Json)).ToList(),
          });
          if (response.StopReason == StopReason.PauseTurn)
          {
              continue;
          }
          if (response.StopReason != StopReason.ToolUse)
          {
              var text = string.Concat(
                  response.Content.Select(block => block.TryPickText(out var textBlock) ? textBlock.Text : ""));
              if (response.StopReason == StopReason.MaxTokens)
              {
                  text += "\n\n(warning: subagent response was truncated at max_tokens)";
              }
              return text;
          }
          List<ContentBlockParam> toolResults = [];
          string? report = null;
          foreach (var block in response.Content)
          {
              if (!block.TryPickToolUse(out var toolUse))
              {
                  continue;
              }
              if (toolUse.Name == "report_findings")
              {
                  report = JsonSerializer.Serialize(toolUse.Input, indented);
              }
              var (output, isError) = toolUse.Name switch
              {
                  "report_findings" => ("Findings recorded.", false),
                  "bash" => await HandleBashBlock(toolUse),
                  _ => ($"unknown tool: {toolUse.Name}", true),
              };
              toolResults.Add(new ToolResultBlockParam(toolUse.ID) { Content = output, IsError = isError });
          }
          if (report is not null)
          {
              return report;
          }
          messages.Add(new UserMessageParam { Content = toolResults });
      }
      return "(subagent hit the turn limit before finishing)";
  }
  ```

  ```go Go
  // streamMessage sends one request and accumulates the streamed events into the
  // final message.
  func streamMessage(ctx context.Context, params anthropic.MessageNewParams) (anthropic.Message, error) {
  	ctx, cancel := context.WithTimeout(ctx, requestTimeoutSeconds*time.Second)
  	defer cancel()
  	stream := client.Messages.NewStreaming(ctx, params)
  	defer stream.Close()
  	var message anthropic.Message
  	for stream.Next() {
  		if err := message.Accumulate(stream.Current()); err != nil {
  			return message, err
  		}
  	}
  	return message, stream.Err()
  }

  // textOf joins the text blocks of a response.
  func textOf(message anthropic.Message) string {
  	var text strings.Builder
  	for _, block := range message.Content {
  		if textBlock, ok := block.AsAny().(anthropic.TextBlock); ok {
  			text.WriteString(textBlock.Text)
  		}
  	}
  	return text.String()
  }

  // runSubagent runs one subagent: a small nested agent loop with the bash tool plus
  // report_findings. Subagents inherit the main loop's effort level.
  func runSubagent(ctx context.Context, model string, prompt string) (string, error) {
  	const subagentSystem = "You are one agent in a larger parallel fan-out, assigned a single subtask. " +
  		"Investigate it directly, using bash to check facts rather than guessing, and finish " +
  		"by calling report_findings exactly once. Return findings, not narration."
  	messages := []anthropic.MessageParam{anthropic.NewUserMessage(anthropic.NewTextBlock(prompt))}
  	for range maxSubagentTurns {
  		response, err := streamMessage(ctx, anthropic.MessageNewParams{
  			Model:        model,
  			MaxTokens:    64000,
  			System:       []anthropic.TextBlockParam{{Text: subagentSystem}},
  			OutputConfig: anthropic.OutputConfigParam{Effort: effort},
  			Tools:        []anthropic.ToolUnionParam{bashTool, reportTool},
  			Messages:     messages,
  		})
  		if err != nil {
  			return "", err
  		}
  		messages = append(messages, response.ToParam())

  		switch response.StopReason {
  		case anthropic.StopReasonPauseTurn:
  			continue
  		case anthropic.StopReasonMaxTokens:
  			return textOf(response) + "\n\n(warning: subagent response was truncated at max_tokens)", nil
  		case anthropic.StopReasonToolUse:
  		default:
  			return textOf(response), nil
  		}

  		var toolResults []anthropic.ContentBlockParamUnion
  		var report string
  		var reportRecorded bool
  		for _, block := range response.Content {
  			toolUse, ok := block.AsAny().(anthropic.ToolUseBlock)
  			if !ok {
  				continue
  			}
  			var output string
  			var isError bool
  			switch toolUse.Name {
  			case "report_findings":
  				report = string(toolUse.Input)
  				var pretty bytes.Buffer
  				if err := json.Indent(&pretty, toolUse.Input, "", "  "); err == nil {
  					report = pretty.String()
  				}
  				reportRecorded = true
  				output = "Findings recorded."
  			case "bash":
  				output, isError = handleBashBlock(ctx, toolUse)
  			default:
  				output, isError = "unknown tool: "+toolUse.Name, true
  			}
  			toolResults = append(toolResults, anthropic.NewToolResultBlock(toolUse.ID, output, isError))
  		}
  		if reportRecorded {
  			return report, nil
  		}
  		messages = append(messages, anthropic.NewUserMessage(toolResults...))
  	}
  	return "(subagent hit the turn limit before finishing)", nil
  }
  ```

  ```java Java
  static final String SUBAGENT_SYSTEM = """
      You are one agent in a larger parallel fan-out, assigned a single subtask. \
      Investigate it directly, using bash to check facts rather than guessing, and finish \
      by calling report_findings exactly once. Return findings, not narration.""";

  // One subagent: a small nested agent loop with the bash tool plus report_findings.
  // Subagents inherit the main loop's effort level.
  String runSubagent(Model model, String prompt) throws InterruptedException {
      List<MessageParam> messages = new ArrayList<>();
      messages.add(MessageParam.ofUser(prompt));
      for (int turn = 0; turn < MAX_SUBAGENT_TURNS; turn++) {
          MessageCreateParams params = MessageCreateParams.builder()
              .model(model)
              .maxTokens(64000L)
              .system(SUBAGENT_SYSTEM)
              .outputConfig(OutputConfig.builder()
                  .effort(EFFORT)
                  .build())
              .addTool(BASH_TOOL)
              .addTool(REPORT_TOOL)
              .messages(messages)
              .build();
          MessageAccumulator accumulator = MessageAccumulator.create();
          try (var stream = client.messages().createStreaming(params, REQUEST_OPTIONS)) {
              stream.stream().forEach(accumulator::accumulate);
          }
          Message response = accumulator.message();
          messages.add(response.toParam());
          StopReason stopReason = response.stopReason().orElse(null);
          if (StopReason.PAUSE_TURN.equals(stopReason)) {
              continue;
          }
          if (!StopReason.TOOL_USE.equals(stopReason)) {
              String text = response.content().stream()
                  .flatMap(block -> block.text().stream())
                  .map(TextBlock::text)
                  .collect(Collectors.joining());
              if (StopReason.MAX_TOKENS.equals(stopReason)) {
                  text += "\n\n(warning: subagent response was truncated at max_tokens)";
              }
              return text;
          }
          List<ToolUseBlock> toolUses = response.content().stream()
              .flatMap(block -> block.toolUse().stream())
              .toList();
          List<ContentBlockParam> toolResults = new ArrayList<>();
          String report = null;
          for (ToolUseBlock toolUse : toolUses) {
              ToolOutput result = switch (toolUse.name()) {
                  case "report_findings" -> {
                      report = toolUse._input().convert(JsonNode.class).toPrettyString();
                      yield new ToolOutput("Findings recorded.", false);
                  }
                  case "bash" -> handleBashBlock(toolUse);
                  default -> new ToolOutput("unknown tool: " + toolUse.name(), true);
              };
              toolResults.add(ContentBlockParam.ofToolResult(ToolResultBlockParam.builder()
                  .toolUseId(toolUse.id())
                  .content(result.output())
                  .isError(result.isError())
                  .build()));
          }
          if (report != null) {
              return report;
          }
          messages.add(MessageParam.ofUserOfContentBlockParams(toolResults));
      }
      return "(subagent hit the turn limit before finishing)";
  }
  ```

  ```php PHP
  /**
   * Consume a message stream and assemble the final assistant turn from its events:
   * the full content-block list plus the stop reason, equivalent to what a
   * non-streaming create call returns.
   */
  function drainMessageStream(iterable $events): array
  {
      $stringValue = fn ($value) => $value instanceof \BackedEnum ? $value->value : $value;
      $blocks = [];
      $jsonBuffers = [];
      $stopReason = null;
      foreach ($events as $event) {
          $type = $stringValue($event->type);
          if ($type === 'content_block_start') {
              $blocks[$event->index] = $event->contentBlock;
              $jsonBuffers[$event->index] = '';
          } elseif ($type === 'content_block_delta') {
              $block = $blocks[$event->index];
              $delta = $event->delta;
              $deltaType = $stringValue($delta->type);
              if ($deltaType === 'text_delta') {
                  $blocks[$event->index] = $block->withText($block->text . $delta->text);
              } elseif ($deltaType === 'input_json_delta') {
                  $jsonBuffers[$event->index] .= $delta->partialJSON;
              } elseif ($deltaType === 'thinking_delta') {
                  $blocks[$event->index] = $block->withThinking($block->thinking . $delta->thinking);
              } elseif ($deltaType === 'signature_delta') {
                  $blocks[$event->index] = $block->withSignature($delta->signature);
              }
          } elseif ($type === 'message_delta') {
              $stopReason = $stringValue($event->delta->stopReason);
          }
      }
      foreach ($jsonBuffers as $index => $buffer) {
          if ($buffer !== '' && $blocks[$index] instanceof \Anthropic\Messages\ToolUseBlock) {
              $decoded = json_decode($buffer, true);
              $blocks[$index] = $blocks[$index]->withInput(is_array($decoded) ? $decoded : []);
          }
      }
      return [array_values($blocks), $stopReason];
  }

  /**
   * One subagent: a small nested agent loop with the bash tool plus report_findings.
   * Subagents inherit the main loop's effort level.
   */
  function runSubagent(Client $client, string $model, string $prompt): string
  {
      $subagentSystem =
          'You are one agent in a larger parallel fan-out, assigned a single subtask. '
          . 'Investigate it directly, using bash to check facts rather than guessing, and finish '
          . 'by calling report_findings exactly once. Return findings, not narration.';
      $messages = [['role' => 'user', 'content' => $prompt]];
      for ($turn = 0; $turn < MAX_SUBAGENT_TURNS; $turn++) {
          $stream = $client->messages->createStream(
              model: $model,
              maxTokens: 64000,
              system: $subagentSystem,
              outputConfig: ['effort' => EFFORT],
              tools: [BASH_TOOL, REPORT_TOOL],
              messages: $messages,
              requestOptions: ['timeout' => REQUEST_TIMEOUT_SECONDS],
          );
          [$content, $stopReason] = drainMessageStream($stream);
          $messages[] = ['role' => 'assistant', 'content' => $content];
          if ($stopReason === 'pause_turn') {
              continue;
          }
          if ($stopReason !== 'tool_use') {
              $text = '';
              foreach ($content as $block) {
                  if ($block instanceof \Anthropic\Messages\TextBlock) {
                      $text .= $block->text;
                  }
              }
              if ($stopReason === 'max_tokens') {
                  $text .= "\n\n(warning: subagent response was truncated at max_tokens)";
              }
              return $text;
          }
          $report = null;
          $toolResults = [];
          foreach ($content as $block) {
              if (!$block instanceof \Anthropic\Messages\ToolUseBlock) {
                  continue;
              }
              if ($block->name === 'report_findings') {
                  $report = json_encode($block->input, JSON_PRETTY_PRINT);
                  $output = 'Findings recorded.';
                  $isError = false;
              } elseif ($block->name === 'bash') {
                  [$output, $isError] = handleBashBlock($block);
              } else {
                  $output = "unknown tool: {$block->name}";
                  $isError = true;
              }
              $toolResults[] = [
                  'type' => 'tool_result',
                  'tool_use_id' => $block->id,
                  'content' => $output,
                  'is_error' => $isError,
              ];
          }
          if ($report !== null) {
              return $report;
          }
          $messages[] = ['role' => 'user', 'content' => $toolResults];
      }
      return '(subagent hit the turn limit before finishing)';
  }
  ```

  ```ruby Ruby
  # One subagent: a small nested agent loop with the bash tool plus report_findings.
  # Subagents inherit the main loop's effort level.
  def run_subagent(model, prompt)
    subagent_system =
      "You are one agent in a larger parallel fan-out, assigned a single subtask. " \
      "Investigate it directly, using bash to check facts rather than guessing, and finish " \
      "by calling report_findings exactly once. Return findings, not narration."
    messages = [{role: "user", content: prompt}]
    MAX_SUBAGENT_TURNS.times do
      stream = CLIENT.messages.stream(
        model: model,
        max_tokens: 64_000,
        system_: subagent_system,
        output_config: {effort: EFFORT},
        tools: [BASH_TOOL, REPORT_TOOL],
        messages: messages,
        request_options: {timeout: REQUEST_TIMEOUT_SECONDS}
      )
      response = stream.accumulated_message
      messages << {role: "assistant", content: assistant_content_param(response.content)}
      next if response.stop_reason == :pause_turn

      unless response.stop_reason == :tool_use
        text = response.content.select { |block| block.type == :text }.map(&:text).join
        text += "\n\n(warning: subagent response was truncated at max_tokens)" if response.stop_reason == :max_tokens
        return text
      end

      report = nil
      tool_results = []
      response.content.each do |block|
        next unless block.type == :tool_use

        input = parse_tool_input(block.input)
        case block.name
        when "report_findings"
          report = JSON.pretty_generate(input)
          output, is_error = "Findings recorded.", false
        when "bash"
          output, is_error = handle_bash_block(block)
        else
          output, is_error = "unknown tool: #{block.name}", true
        end
        tool_results << {
          type: "tool_result",
          tool_use_id: block.id,
          content: output,
          is_error: is_error
        }
      end
      return report unless report.nil?

      messages << {role: "user", content: tool_results}
    end
    "(subagent hit the turn limit before finishing)"
  end
  ```

  ```rust Rust
  /// One subagent: a small nested agent loop with the bash tool plus report_findings.
  /// Subagents inherit the main loop's effort level.
  async fn run_subagent(client: &Client, prompt: &str) -> anthropic::Result<String> {
      let subagent_system = "\
          You are one agent in a larger parallel fan-out, assigned a single subtask. \
          Investigate it directly, using bash to check facts rather than guessing, and finish \
          by calling report_findings exactly once. Return findings, not narration.";
      let mut params = MessageCreateParams::builder()
          .model(MODEL)
          .max_tokens(64_000)
          .messages([MessageParam::user(prompt)])
          .system(subagent_system)
          .output_config(OutputConfig::new().effort(EFFORT))
          .add_tool(ToolBash20250124::new())
          .add_tool(report_tool())
          .build();

      for _ in 0..*MAX_SUBAGENT_TURNS {
          let request = client.messages().create_stream(&params);
          let stream = request.timeout(REQUEST_TIMEOUT).accumulate().await?;
          let response = stream.final_message().await?;
          params.messages.push(response.clone().into());

          match response.stop_reason {
              Some(StopReason::ToolUse) => {}
              Some(StopReason::PauseTurn) => continue,
              Some(StopReason::MaxTokens) => {
                  let warning = "(warning: subagent response was truncated at max_tokens)";
                  return Ok(format!("{}\n\n{warning}", response.text()));
              }
              _ => return Ok(response.text()),
          }

          let mut tool_results = Vec::new();
          for call in response.tool_uses() {
              tool_results.push(match call.name.as_str() {
                  "report_findings" => return Ok(format!("{:#}", call.input)),
                  "bash" => handle_bash_block(call).await,
                  name => call.error_result(format!("unknown tool: {name}")),
              });
          }
          params.messages.push(MessageParam::user(tool_results));
      }
      Ok("(subagent hit the turn limit before finishing)".into())
  }
  ```
</CodeGroup>

## Journal results so reruns resume

A fan-out that spawns dozens of subagents is expensive to restart from the beginning. A small content-addressed journal makes it idempotent: before dispatching a subagent, look up the SHA-256 of its prompt in a local JSON file, and return the recorded result if one exists. Interrupt the run, rerun it, and only the subtasks that never completed are recomputed. The journal deduplicates across runs, not within a single fan-out wave; delete the journal file to start fresh.

<CodeGroup exclude="shell:cURL, shell:CLI">
  <CodeGroupItem language="cURL">
    Read and write the journal in code.
  </CodeGroupItem>

  <CodeGroupItem language="CLI">
    Read and write the journal in code.
  </CodeGroupItem>

  ```python Python
  _journal_lock = threading.Lock()


  def _load_journal() -> dict:
      try:
          with open(JOURNAL_PATH) as file:
              return json.load(file) or {}
      except (OSError, json.JSONDecodeError):
          return {}


  def journaled(prompt: str, compute) -> str:
      """Return a cached result for this exact prompt, or compute and persist it. This
      makes the fan-out resumable: interrupt the run, rerun it, and only the subtasks
      that never finished are recomputed. Delete the journal file to start fresh."""
      key = hashlib.sha256(prompt.encode()).hexdigest()
      cached = _load_journal().get(key)
      if cached is not None:
          print(f"[journal] cache hit for {key[:12]}", file=sys.stderr)
          return cached
      result = compute()
      try:
          with _journal_lock:  # fan-out writes from many threads
              journal = _load_journal()
              journal[key] = result
              temp = f"{JOURNAL_PATH}.tmp"
              with open(temp, "w") as file:
                  json.dump(journal, file)
              os.replace(temp, JOURNAL_PATH)  # atomic on POSIX and Windows
      # A failed journal write must not lose the computed result
      except OSError as error:
          print(f"[journal] write failed: {error}", file=sys.stderr)
      return result
  ```

  ```typescript TypeScript
  let journalWriteChain = Promise.resolve();

  async function loadJournal(): Promise<Record<string, string>> {
    try {
      return JSON.parse(await readFile(JOURNAL_PATH, "utf8")) ?? {};
    } catch (error) {
      if ((error as NodeJS.ErrnoException).code !== "ENOENT") {
        console.error(`[journal] discarding unreadable journal: ${error}`);
      }
      return {};
    }
  }

  // Return a cached result for this exact prompt, or compute and persist it. This
  // makes the fan-out resumable: interrupt the run, rerun it, and only the subtasks
  // that never finished are recomputed. Delete the journal file to start fresh.
  async function journaled(prompt: string, compute: () => Promise<string>): Promise<string> {
    const key = createHash("sha256").update(prompt).digest("hex");
    const cached = (await loadJournal())[key];
    if (cached !== undefined) {
      console.error(`[journal] cache hit for ${key.slice(0, 12)}`);
      return cached;
    }
    const result = await compute();
    // Chain writes so concurrent subagents do not overwrite each other's entries.
    // The chain is kept settled so one failed write does not cause later ones to fail.
    await (journalWriteChain = journalWriteChain
      .then(async () => {
        const journal = await loadJournal();
        journal[key] = result;
        const temp = `${JOURNAL_PATH}.tmp`;
        await writeFile(temp, JSON.stringify(journal));
        await rename(temp, JOURNAL_PATH);
      })
      .catch((error) => console.error(`[journal] write failed: ${error}`)));
    return result;
  }
  ```

  ```csharp C#
  SemaphoreSlim journalLock = new(1, 1);

  async Task<Dictionary<string, string>> LoadJournal()
  {
      try
      {
          return JsonSerializer.Deserialize<Dictionary<string, string>>(await File.ReadAllTextAsync(journalPath)) ?? [];
      }
      catch (Exception error) when (error is IOException or UnauthorizedAccessException or JsonException)
      {
          return [];
      }
  }

  // Return a cached result for this exact prompt, or compute and persist it. This
  // makes the fan-out resumable: interrupt the run, rerun it, and only the subtasks
  // that never finished are recomputed. Delete the journal file to start fresh.
  async Task<string> Journaled(string prompt, Func<Task<string>> compute)
  {
      var key = Convert.ToHexStringLower(SHA256.HashData(Encoding.UTF8.GetBytes(prompt)));
      if ((await LoadJournal()).TryGetValue(key, out var cached))
      {
          Console.Error.WriteLine($"[journal] cache hit for {key[..12]}");
          return cached;
      }
      var result = await compute();
      await journalLock.WaitAsync(); // fan-out writes from many tasks
      try
      {
          var journal = await LoadJournal();
          journal[key] = result;
          var temp = journalPath + ".tmp";
          await File.WriteAllTextAsync(temp, JsonSerializer.Serialize(journal));
          File.Move(temp, journalPath, overwrite: true);
      }
      catch (Exception error) when (error is IOException or UnauthorizedAccessException or NotSupportedException)
      {
          // The journal is best-effort; never discard a computed result.
          Console.Error.WriteLine($"[journal] write failed: {error.Message}");
      }
      finally
      {
          journalLock.Release();
      }
      return result;
  }
  ```

  ```go Go
  var journalMutex sync.Mutex

  func loadJournal() map[string]string {
  	data, err := os.ReadFile(journalPath)
  	if err != nil {
  		return map[string]string{}
  	}
  	var journal map[string]string
  	if err := json.Unmarshal(data, &journal); err != nil || journal == nil {
  		return map[string]string{}
  	}
  	return journal
  }

  // journaled returns a cached result for this exact prompt, or computes and persists
  // it. This makes the fan-out resumable: interrupt the run, rerun it, and only the
  // subtasks that never finished are recomputed. Delete the journal file to start fresh.
  func journaled(prompt string, compute func() (string, error)) (string, error) {
  	sum := sha256.Sum256([]byte(prompt))
  	key := hex.EncodeToString(sum[:])
  	if cached, ok := loadJournal()[key]; ok {
  		fmt.Fprintf(os.Stderr, "[journal] cache hit for %s\n", key[:12])
  		return cached, nil
  	}
  	result, err := compute()
  	if err != nil {
  		return "", err
  	}
  	journalMutex.Lock() // fan-out writes from many goroutines
  	defer journalMutex.Unlock()
  	journal := loadJournal()
  	journal[key] = result
  	data, _ := json.Marshal(journal)
  	temp := journalPath + ".tmp"
  	if err := os.WriteFile(temp, data, 0o644); err != nil {
  		fmt.Fprintf(os.Stderr, "[journal] write failed: %s\n", err)
  	} else if err := os.Rename(temp, journalPath); err != nil {
  		fmt.Fprintf(os.Stderr, "[journal] write failed: %s\n", err)
  		_ = os.Remove(temp)
  	}
  	return result, nil
  }
  ```

  ```java Java
  static final ObjectMapper JOURNAL_MAPPER = new ObjectMapper();
  static final ReentrantLock JOURNAL_LOCK = new ReentrantLock();

  Map<String, String> loadJournal() {
      try {
          return Objects.requireNonNullElseGet(
              JOURNAL_MAPPER.readValue(Files.readString(JOURNAL_PATH), new TypeReference<HashMap<String, String>>() {}),
              HashMap::new);
      } catch (IOException _) {
          return new HashMap<>();
      }
  }

  // Return a cached result for this exact prompt, or compute and persist it. This
  // makes the fan-out resumable: interrupt the run, rerun it, and only the subtasks
  // that never finished are recomputed. Delete the journal file to start fresh.
  String journaled(String prompt, Callable<String> compute) throws Exception {
      var digest = MessageDigest.getInstance("SHA-256").digest(prompt.getBytes(StandardCharsets.UTF_8));
      String key = HexFormat.of().formatHex(digest);
      String cached = loadJournal().get(key);
      if (cached != null) {
          System.err.println("[journal] cache hit for " + key.substring(0, 12));
          return cached;
      }
      String result = compute.call();
      JOURNAL_LOCK.lock(); // fan-out writes from many threads
      try {
          Map<String, String> journal = loadJournal();
          journal.put(key, result);
          Path temp = JOURNAL_PATH.resolveSibling(JOURNAL_PATH.getFileName() + ".tmp");
          Files.writeString(temp, JOURNAL_MAPPER.writeValueAsString(journal));
          Files.move(temp, JOURNAL_PATH, StandardCopyOption.REPLACE_EXISTING, StandardCopyOption.ATOMIC_MOVE);
      } catch (IOException error) {
          // The journal is best-effort; never discard a computed result.
          System.err.println("[journal] write failed: " + error);
      } finally {
          JOURNAL_LOCK.unlock();
      }
      return result;
  }
  ```

  ```php PHP
  function loadJournal(): array
  {
      $raw = @file_get_contents(JOURNAL_PATH);
      if ($raw === false) {
          return [];
      }
      $decoded = json_decode($raw, true);
      return is_array($decoded) ? $decoded : [];
  }

  /**
   * Return a cached result for this exact prompt, or compute and persist it. This
   * makes the fan-out resumable: interrupt the run, rerun it, and only the subtasks
   * that never finished are recomputed. Delete the journal file to start fresh.
   */
  function journaled(string $prompt, callable $compute): string
  {
      $key = hash('sha256', $prompt);
      $journal = loadJournal();
      if (array_key_exists($key, $journal)) {
          fwrite(STDERR, '[journal] cache hit for ' . substr($key, 0, 12) . "\n");
          return $journal[$key];
      }
      $result = $compute();
      $journal = loadJournal();
      $journal[$key] = $result;
      $temp = JOURNAL_PATH . '.tmp';
      $encoded = json_encode($journal, JSON_INVALID_UTF8_SUBSTITUTE);
      if ($encoded === false || @file_put_contents($temp, $encoded) === false || !@rename($temp, JOURNAL_PATH)) {
          fwrite(STDERR, '[journal] write failed: ' . (error_get_last()['message'] ?? json_last_error_msg()) . "\n");
          @unlink($temp);
      }
      return $result;
  }
  ```

  ```ruby Ruby
  JOURNAL_LOCK = Mutex.new

  def load_journal
    JSON.parse(File.read(JOURNAL_PATH)) || {}
  rescue SystemCallError, JSON::ParserError
    {}
  end

  # Return a cached result for this exact prompt, or compute and persist it. This
  # makes the fan-out resumable: interrupt the run, rerun it, and only the subtasks
  # that never finished are recomputed. Delete the journal file to start fresh.
  def journaled(prompt)
    key = Digest::SHA256.hexdigest(prompt)
    cached = load_journal[key]
    unless cached.nil?
      warn "[journal] cache hit for #{key[0, 12]}"
      return cached
    end
    result = yield
    begin
      JOURNAL_LOCK.synchronize do # fan-out writes from many threads
        journal = load_journal
        journal[key] = result
        temp = "#{JOURNAL_PATH}.tmp"
        File.write(temp, JSON.generate(journal))
        File.rename(temp, JOURNAL_PATH)
      end
    rescue SystemCallError => error # the journal is best-effort; never discard a computed result
      warn "[journal] write failed: #{error}"
    end
    result
  end
  ```

  ```rust Rust
  static JOURNAL_LOCK: tokio::sync::Mutex<()> = tokio::sync::Mutex::const_new(());

  async fn load_journal() -> HashMap<String, String> {
      let contents = tokio::fs::read(&*JOURNAL_PATH).await.unwrap_or_default();
      serde_json::from_slice(&contents).unwrap_or_default()
  }

  async fn record(key: String, result: &str) -> io::Result<()> {
      let _guard = JOURNAL_LOCK.lock().await;
      let mut journal = load_journal().await;
      journal.insert(key, result.to_owned());
      let temp = format!("{}.tmp", *JOURNAL_PATH);
      tokio::fs::write(&temp, serde_json::to_vec(&journal)?).await?;
      tokio::fs::rename(temp, &*JOURNAL_PATH).await
  }

  /// Returns a cached result for this exact prompt, or computes and persists it. This
  /// makes the fan-out resumable: interrupt the run, rerun it, and only the subtasks
  /// that never finished are recomputed. Delete the journal file to start fresh.
  async fn journaled(
      prompt: &str,
      compute: impl Future<Output = anthropic::Result<String>>,
  ) -> anthropic::Result<String> {
      let digest = Sha256::digest(prompt);
      let key: String = digest.iter().map(|byte| format!("{byte:02x}")).collect();
      if let Some(cached) = load_journal().await.remove(&key) {
          eprintln!("[journal] cache hit for {}", &key[..12]);
          return Ok(cached);
      }
      let result = compute.await?;
      // A failed journal write must not lose the computed result
      if let Err(error) = record(key, &result).await {
          eprintln!("[journal] write failed: {error}");
      }
      Ok(result)
  }
  ```
</CodeGroup>

## Fan out, then verify

The fan-out accepts up to `MAX_TOTAL_SUBTASKS` prompts, runs them through the journal with at most `MAX_CONCURRENT` in flight (sequential in the PHP port), and isolates failures so one broken subagent degrades to an error string instead of ending the run. Once the first wave completes, a second wave reuses the same subagent path to attempt to refute each result: every verifier re-derives the claims from the source, defaulting to refuted when uncertain. Both the original result and its verdict are returned to the orchestrator so it can weigh them together.

<CodeGroup exclude="shell:cURL, shell:CLI">
  <CodeGroupItem language="cURL">
    The full example needs more logic than a single shell command. Use the [Anthropic SDK](https://platform.claude.com/docs/en/cli-sdks-libraries/overview) to run it.
  </CodeGroupItem>

  <CodeGroupItem language="CLI">
    The full example needs more logic than a single shell command. Use the [Anthropic SDK](https://platform.claude.com/docs/en/cli-sdks-libraries/overview) to run it.
  </CodeGroupItem>

  ```python Python
  def normalize_subtasks(raw) -> list[str]:
      """Accept the subtasks input in whatever shape the model emits: an array, the array
      JSON-encoded as a single string, or a newline-separated list."""
      if isinstance(raw, str):
          try:
              raw = json.loads(raw)
          except json.JSONDecodeError:
              raw = raw.splitlines() if "\n" in raw else [raw]
      if not isinstance(raw, list):
          return []
      return [task.strip() for task in raw if isinstance(task, str) and task.strip()]


  def verify_prompt_for(subtask: str, result: str) -> str:
      return (
          "Adversarially verify the subagent result below: try to REFUTE it. Re-derive the "
          "claims yourself with bash rather than trusting the result, and look for evidence "
          "that contradicts them. Default to refuted if uncertain. Call report_findings with "
          "summary 'refuted: <why>' or 'confirmed: <why>', citing the file:line or command "
          "output that decided it.\n\n"
          f"""Subtask: {subtask}

  Result to verify:
  {result}"""
      )


  def run_workflow(model: str, raw_subtasks) -> tuple[str, bool]:
      """Run subtasks as parallel subagents, then run a second verification wave over
      the results, and return both. MAX_TOTAL_SUBTASKS bounds how many the model can
      queue; MAX_CONCURRENT bounds how many run at once."""
      all_subtasks = normalize_subtasks(raw_subtasks)
      subtasks = all_subtasks[:MAX_TOTAL_SUBTASKS]
      dropped = len(all_subtasks) - len(subtasks)
      if not subtasks:
          return "Workflow error: no usable subtasks were provided.", True
      print(f"[workflow] fanning out {len(subtasks)} agents", file=sys.stderr)

      def run_one(prompt: str) -> str:
          try:
              return journaled(prompt, lambda: run_subagent(model, prompt))
          # One failed subagent must not end the run
          except Exception as error:
              return f"(subagent failed: {type(error).__name__}: {error})"

      with concurrent.futures.ThreadPoolExecutor(max_workers=MAX_CONCURRENT) as pool:
          results = list(pool.map(run_one, subtasks))
          print(f"[workflow] verifying {len(results)} results", file=sys.stderr)
          verify_prompts = [
              verify_prompt_for(task, result) for task, result in zip(subtasks, results)
          ]
          verdicts = list(pool.map(run_one, verify_prompts))

      joined = "\n\n".join(
          f"""[agent {index + 1}: {task}]
  {result}

  [verify {index + 1}]
  {verdict}"""
          for index, (task, result, verdict) in enumerate(
              zip(subtasks, results, verdicts)
          )
      )
      if dropped > 0:
          joined = (
              f"(note: {dropped} subtasks beyond MAX_TOTAL_SUBTASKS={MAX_TOTAL_SUBTASKS} were not "
              "run; rerun them in a follow-up Workflow call)\n\n" + joined
          )
      return joined, False
  ```

  ```typescript TypeScript
  // Accept the subtasks input in whatever shape the model emits: an array, the array
  // JSON-encoded as a single string, or a newline-separated list.
  function normalizeSubtasks(raw: unknown): string[] {
    let value = raw;
    if (typeof raw === "string") {
      try {
        value = JSON.parse(raw);
      } catch {
        value = raw.includes("\n") ? raw.split("\n") : [raw];
      }
    }
    if (!Array.isArray(value)) {
      return [];
    }
    return value
      .filter((task) => typeof task === "string")
      .map((task) => task.trim())
      .filter((task) => task.length > 0);
  }

  function verifyPromptFor(subtask: string, result: string): string {
    const instructions =
      "Adversarially verify the subagent result below: try to REFUTE it. Re-derive the " +
      "claims yourself with bash rather than trusting the result, and look for evidence " +
      "that contradicts them. Default to refuted if uncertain. Call report_findings with " +
      "summary 'refuted: <why>' or 'confirmed: <why>', citing the file:line or command " +
      "output that decided it.";
    return `${instructions}

  Subtask: ${subtask}

  Result to verify:
  ${result}`;
  }

  // Map with a concurrency limit: at most `limit` tasks are in flight at once.
  async function mapWithLimit<In, Out>(
    items: readonly In[],
    limit: number,
    task: (item: In) => Promise<Out>
  ): Promise<Out[]> {
    const results = new Array<Out>(items.length);
    let cursor = 0;
    const workers = Array.from({ length: Math.min(limit, items.length) }, async () => {
      while (cursor < items.length) {
        const index = cursor++;
        results[index] = await task(items[index]);
      }
    });
    await Promise.all(workers);
    return results;
  }

  // Run subtasks as parallel subagents, then run a second verification wave over
  // the results, and return both. MAX_TOTAL_SUBTASKS bounds how many the model can
  // queue; MAX_CONCURRENT bounds how many run at once.
  async function runWorkflow(model: string, rawSubtasks: unknown): Promise<ToolOutcome> {
    const allSubtasks = normalizeSubtasks(rawSubtasks);
    const subtasks = allSubtasks.slice(0, MAX_TOTAL_SUBTASKS);
    const dropped = allSubtasks.length - subtasks.length;
    if (subtasks.length === 0) {
      return { output: "Workflow error: no usable subtasks were provided.", isError: true };
    }
    console.error(`[workflow] fanning out ${subtasks.length} agents`);

    const runOne = async (prompt: string): Promise<string> => {
      try {
        return await journaled(prompt, () => runSubagent(model, prompt));
      } catch (error) {
        // Isolation boundary: one bad subagent should not end the run.
        const reason =
          error instanceof Error ? `${error.name}: ${error.message}` : String(error);
        return `(subagent failed: ${reason})`;
      }
    };

    const results = await mapWithLimit(subtasks, MAX_CONCURRENT, runOne);
    console.error(`[workflow] verifying ${results.length} results`);
    const verifyPrompts = subtasks.map((task, index) => verifyPromptFor(task, results[index]));
    const verdicts = await mapWithLimit(verifyPrompts, MAX_CONCURRENT, runOne);

    const report = subtasks
      .map(
        (task, index) => `[agent ${index + 1}: ${task}]
  ${results[index]}

  [verify ${index + 1}]
  ${verdicts[index]}`
      )
      .join("\n\n");
    const droppedNote =
      dropped > 0
        ? `(note: ${dropped} subtasks beyond MAX_TOTAL_SUBTASKS=${MAX_TOTAL_SUBTASKS} were ` +
          "not run; rerun them in a follow-up Workflow call)\n\n"
        : "";
    return { output: droppedNote + report, isError: false };
  }
  ```

  ```csharp C#
  // Accept the subtasks input in whatever shape the model emits: an array, the array
  // JSON-encoded as a single string, or a newline-separated list.
  List<string> NormalizeSubtasks(JsonElement raw)
  {
      IEnumerable<string?> tasks = raw.ValueKind switch
      {
          JsonValueKind.Array => raw.EnumerateArray()
              .Where(item => item.ValueKind == JsonValueKind.String)
              .Select(item => item.GetString()),
          JsonValueKind.String => ParseSubtaskString(raw.GetString()!),
          _ => [],
      };
      return [.. tasks.OfType<string>().Select(task => task.Trim()).Where(task => task.Length > 0)];
  }

  IEnumerable<string?> ParseSubtaskString(string single)
  {
      try
      {
          return JsonSerializer.Deserialize<List<string?>>(single) ?? [];
      }
      catch (JsonException)
      {
          return single.Split('\n');
      }
  }

  string VerifyPromptFor(string subtask, string result) => $"""
      Adversarially verify the subagent result below: try to REFUTE it. Re-derive the claims yourself with bash rather than trusting the result, and look for evidence that contradicts them. Default to refuted if uncertain. Call report_findings with summary 'refuted: <why>' or 'confirmed: <why>', citing the file:line or command output that decided it.

      Subtask: {subtask}

      Result to verify:
      {result}
      """;

  // Run subtasks as parallel subagents, then run a second verification wave over
  // the results, and return both. maxTotalSubtasks bounds how many the model can
  // queue; maxConcurrent bounds how many run at once.
  async Task<(string Output, bool IsError)> RunWorkflow(JsonElement rawSubtasks)
  {
      var allSubtasks = NormalizeSubtasks(rawSubtasks);
      List<string> subtasks = [.. allSubtasks.Take(maxTotalSubtasks)];
      var dropped = allSubtasks.Count - subtasks.Count;
      if (subtasks.Count == 0)
      {
          return ("Workflow error: no usable subtasks were provided.", true);
      }
      Console.Error.WriteLine($"[workflow] fanning out {subtasks.Count} agents");

      using SemaphoreSlim gate = new(maxConcurrent);
      async Task<string> RunOne(string prompt)
      {
          await gate.WaitAsync();
          try
          {
              return await Journaled(prompt, () => RunSubagent(prompt));
          }
          catch (Exception error)
          {
              // Isolation boundary: one bad subagent should not end the run.
              return $"(subagent failed: {error.GetType().Name}: {error.Message})";
          }
          finally
          {
              gate.Release();
          }
      }

      var results = await Task.WhenAll(subtasks.Select(RunOne));
      Console.Error.WriteLine($"[workflow] verifying {results.Length} results");
      var verdicts = await Task.WhenAll(subtasks.Zip(results, VerifyPromptFor).Select(RunOne));

      var joined = string.Join("\n\n", subtasks.Select((task, index) => $"""
          [agent {index + 1}: {task}]
          {results[index]}

          [verify {index + 1}]
          {verdicts[index]}
          """));
      if (dropped > 0)
      {
          joined = $"""
              (note: {dropped} subtasks beyond maxTotalSubtasks={maxTotalSubtasks} were not run; rerun them in a follow-up Workflow call)

              {joined}
              """;
      }
      return (joined, false);
  }
  ```

  ```go Go
  // normalizeSubtasks accepts the subtasks input in whatever shape the model emits: an
  // array, the array JSON-encoded as a single string, or a newline-separated list.
  func normalizeSubtasks(raw json.RawMessage) []string {
  	var tasks []string
  	if err := json.Unmarshal(raw, &tasks); err != nil {
  		var single string
  		if err := json.Unmarshal(raw, &single); err != nil {
  			return nil
  		}
  		if err := json.Unmarshal([]byte(single), &tasks); err != nil {
  			tasks = strings.Split(single, "\n")
  		}
  	}
  	cleaned := make([]string, 0, len(tasks))
  	for _, task := range tasks {
  		if trimmed := strings.TrimSpace(task); trimmed != "" {
  			cleaned = append(cleaned, trimmed)
  		}
  	}
  	return cleaned
  }

  func verifyPromptFor(subtask, result string) string {
  	return "Adversarially verify the subagent result below: try to REFUTE it. Re-derive the " +
  		"claims yourself with bash rather than trusting the result, and look for evidence " +
  		"that contradicts them. Default to refuted if uncertain. Call report_findings with " +
  		"summary 'refuted: <why>' or 'confirmed: <why>', citing the file:line or command " +
  		"output that decided it.\n\n" +
  		fmt.Sprintf(`Subtask: %s

  Result to verify:
  %s`, subtask, result)
  }

  // mapWithLimit runs task over items with at most limit goroutines in flight.
  func mapWithLimit(items []string, limit int, task func(string) string) []string {
  	results := make([]string, len(items))
  	semaphore := make(chan struct{}, limit)
  	var waitGroup sync.WaitGroup
  	for index, item := range items {
  		semaphore <- struct{}{}
  		waitGroup.Go(func() {
  			defer func() { <-semaphore }()
  			results[index] = task(item)
  		})
  	}
  	waitGroup.Wait()
  	return results
  }

  // runWorkflow runs subtasks as parallel subagents, then runs a second verification wave
  // over the results, and returns both. maxTotalSubtasks bounds how many the model can
  // queue; maxConcurrent bounds how many run at once.
  func runWorkflow(ctx context.Context, model string, rawSubtasks json.RawMessage) (string, bool) {
  	allSubtasks := normalizeSubtasks(rawSubtasks)
  	subtasks := allSubtasks[:min(len(allSubtasks), maxTotalSubtasks)]
  	dropped := len(allSubtasks) - len(subtasks)
  	if len(subtasks) == 0 {
  		return "Workflow error: no usable subtasks were provided.", true
  	}
  	fmt.Fprintf(os.Stderr, "[workflow] fanning out %d agents\n", len(subtasks))

  	runOne := func(prompt string) string {
  		report, err := journaled(prompt, func() (string, error) { return runSubagent(ctx, model, prompt) })
  		if err != nil {
  			// Isolation boundary: one bad subagent should not end the run.
  			return fmt.Sprintf("(subagent failed: %s)", err)
  		}
  		return report
  	}

  	results := mapWithLimit(subtasks, maxConcurrent, runOne)
  	fmt.Fprintf(os.Stderr, "[workflow] verifying %d results\n", len(results))
  	verifyPrompts := make([]string, len(subtasks))
  	for index, task := range subtasks {
  		verifyPrompts[index] = verifyPromptFor(task, results[index])
  	}
  	verdicts := mapWithLimit(verifyPrompts, maxConcurrent, runOne)

  	sections := make([]string, len(subtasks))
  	for index, task := range subtasks {
  		sections[index] = fmt.Sprintf(`[agent %d: %s]
  %s

  [verify %d]
  %s`,
  			index+1, task, results[index], index+1, verdicts[index])
  	}
  	joined := strings.Join(sections, "\n\n")
  	if dropped > 0 {
  		joined = fmt.Sprintf("(note: %d subtasks beyond maxTotalSubtasks=%d were not run; "+
  			"rerun them in a follow-up Workflow call)\n\n", dropped, maxTotalSubtasks) + joined
  	}
  	return joined, false
  }
  ```

  ```java Java
  // Accept the subtasks input in whatever shape the model emits: an array, the array
  // JSON-encoded as a single string, or a newline-separated list.
  List<String> normalizeSubtasks(JsonValue rawSubtasks) {
      List<String> tasks = switch (rawSubtasks) {
          case JsonArray array -> array.values().stream()
              .map(item -> item instanceof JsonString text ? text.value() : item.toString())
              .toList();
          case JsonString string -> parseSubtaskString(string.value());
          default -> List.of();
      };
      return tasks.stream()
          .filter(Objects::nonNull)
          .map(String::strip)
          .filter(task -> !task.isEmpty())
          .toList();
  }

  List<String> parseSubtaskString(String encoded) {
      try {
          String[] parsed = new ObjectMapper().readValue(encoded, String[].class);
          return parsed == null ? List.of() : Arrays.asList(parsed);
      } catch (JsonProcessingException _) {
          return encoded.lines().toList();
      }
  }

  String verifyPromptFor(String subtask, String result) {
      return """
          Adversarially verify the subagent result below: try to REFUTE it. Re-derive the \
          claims yourself with bash rather than trusting the result, and look for evidence \
          that contradicts them. Default to refuted if uncertain. Call report_findings with \
          summary 'refuted: <why>' or 'confirmed: <why>', citing the file:line or command \
          output that decided it.

          Subtask: %s

          Result to verify:
          %s""".formatted(subtask, result);
  }

  // invokeAll waits for every job, so each future is finished when it is read here.
  List<String> runAll(ExecutorService pool, List<String> prompts, Model model) throws InterruptedException {
      List<Callable<String>> jobs = prompts.stream()
          .<Callable<String>>map(prompt -> () -> journaled(prompt, () -> runSubagent(model, prompt)))
          .toList();
      return pool.invokeAll(jobs).stream()
          .map(future -> switch (future.state()) {
              case SUCCESS -> future.resultNow();
              // Isolation boundary: one bad subagent should not end the run.
              case FAILED -> "(subagent failed: " + future.exceptionNow() + ")";
              case CANCELLED, RUNNING -> "(subagent failed: cancelled)";
          })
          .toList();
  }

  // Run subtasks as parallel subagents, then run a second verification wave over
  // the results, and return both. MAX_TOTAL_SUBTASKS bounds how many the model can
  // queue; MAX_CONCURRENT bounds how many run at once.
  ToolOutput runWorkflow(Model model, JsonValue rawSubtasks) throws InterruptedException {
      List<String> allSubtasks = normalizeSubtasks(rawSubtasks);
      List<String> subtasks = allSubtasks.stream().limit(MAX_TOTAL_SUBTASKS).toList();
      int dropped = allSubtasks.size() - subtasks.size();
      if (subtasks.isEmpty()) {
          return new ToolOutput("Workflow error: no usable subtasks were provided.", true);
      }
      System.err.println("[workflow] fanning out " + subtasks.size() + " agents");

      List<String> results;
      List<String> verdicts;
      try (ExecutorService pool = Executors.newFixedThreadPool(MAX_CONCURRENT, Thread.ofVirtual().factory())) {
          results = runAll(pool, subtasks, model);
          System.err.println("[workflow] verifying " + results.size() + " results");
          List<String> verifyPrompts = IntStream.range(0, subtasks.size())
              .mapToObj(index -> verifyPromptFor(subtasks.get(index), results.get(index)))
              .toList();
          verdicts = runAll(pool, verifyPrompts, model);
      }
      String joined = IntStream.range(0, subtasks.size())
          .mapToObj(index -> """
              [agent %d: %s]
              %s

              [verify %d]
              %s""".formatted(index + 1, subtasks.get(index), results.get(index), index + 1, verdicts.get(index)))
          .collect(Collectors.joining("\n\n"));
      if (dropped > 0) {
          joined = """
              (note: %d subtasks beyond MAX_TOTAL_SUBTASKS=%d were not run; rerun them in a follow-up Workflow call)

              %s""".formatted(dropped, MAX_TOTAL_SUBTASKS, joined);
      }
      return new ToolOutput(joined, false);
  }
  ```

  ```php PHP
  /**
   * Accept the subtasks input in whatever shape the model emits: an array, the array
   * JSON-encoded as a single string, or a newline-separated list.
   */
  function normalizeSubtasks(mixed $raw): array
  {
      if (is_string($raw)) {
          try {
              $raw = json_decode($raw, true, flags: JSON_THROW_ON_ERROR);
          } catch (\JsonException) {
              $raw = str_contains($raw, "\n") ? explode("\n", $raw) : [$raw];
          }
      }
      if (!is_array($raw)) {
          return [];
      }
      $tasks = array_map('trim', array_filter($raw, 'is_string'));
      return array_values(array_filter($tasks, fn ($task) => $task !== ''));
  }

  function verifyPromptFor(string $subtask, string $result): string
  {
      return 'Adversarially verify the subagent result below: try to REFUTE it. Re-derive the '
          . 'claims yourself with bash rather than trusting the result, and look for evidence '
          . 'that contradicts them. Default to refuted if uncertain. Call report_findings with '
          . "summary 'refuted: <why>' or 'confirmed: <why>', citing the file:line or command "
          . "output that decided it.\n\n"
          . <<<PROMPT
              Subtask: {$subtask}

              Result to verify:
              {$result}
              PROMPT;
  }

  /**
   * Run subtasks through the journal, then run a second verification wave over the
   * results, and return both. PHP's standard runtime has no lightweight thread pool,
   * so both waves run sequentially here (MAX_CONCURRENT is unused); the SDK examples
   * in other languages fan them out in parallel.
   */
  function runWorkflow(Client $client, string $model, mixed $rawSubtasks): array
  {
      $allSubtasks = normalizeSubtasks($rawSubtasks);
      $subtasks = array_slice($allSubtasks, 0, MAX_TOTAL_SUBTASKS);
      $dropped = count($allSubtasks) - count($subtasks);
      if ($subtasks === []) {
          return ['Workflow error: no usable subtasks were provided.', true];
      }
      fwrite(STDERR, '[workflow] running ' . count($subtasks) . " agents\n");

      $runOne = function (string $prompt) use ($client, $model): string {
          try {
              return journaled($prompt, fn () => runSubagent($client, $model, $prompt));
          } catch (\Throwable $error) {
              // Isolation boundary: one bad subagent should not end the run.
              return '(subagent failed: ' . $error::class . ': ' . $error->getMessage() . ')';
          }
      };

      $results = array_map($runOne, $subtasks);
      fwrite(STDERR, '[workflow] verifying ' . count($results) . " results\n");
      $verifyPrompts = array_map(verifyPromptFor(...), $subtasks, $results);
      $verdicts = array_map($runOne, $verifyPrompts);

      $sections = [];
      foreach ($subtasks as $index => $task) {
          $sections[] = '[agent ' . ($index + 1) . ": {$task}]\n{$results[$index]}"
              . "\n\n[verify " . ($index + 1) . "]\n{$verdicts[$index]}";
      }
      $joined = implode("\n\n", $sections);
      if ($dropped > 0) {
          $joined = '(note: ' . $dropped . ' subtasks beyond MAX_TOTAL_SUBTASKS=' . MAX_TOTAL_SUBTASKS
              . " were not run; rerun them in a follow-up Workflow call)\n\n" . $joined;
      }
      return [$joined, false];
  }
  ```

  ```ruby Ruby
  # Accept the subtasks input in whatever shape the model emits: an array, the array
  # JSON-encoded as a single string, or a newline-separated list.
  def normalize_subtasks(raw)
    if raw.is_a?(String)
      begin
        raw = JSON.parse(raw)
      rescue JSON::ParserError
        raw = raw.include?("\n") ? raw.split("\n") : [raw]
      end
    end
    return [] unless raw.is_a?(Array)
    raw.select { |task| task.is_a?(String) }.map(&:strip).reject(&:empty?)
  end

  def verify_prompt_for(subtask, result)
    "Adversarially verify the subagent result below: try to REFUTE it. Re-derive the " \
      "claims yourself with bash rather than trusting the result, and look for evidence " \
      "that contradicts them. Default to refuted if uncertain. Call report_findings with " \
      "summary 'refuted: <why>' or 'confirmed: <why>', citing the file:line or command " \
      "output that decided it.\n\n" +
      <<~PROMPT.chomp
        Subtask: #{subtask}

        Result to verify:
        #{result}
      PROMPT
  end

  # Map with a concurrency limit: at most `limit` threads are in flight at once.
  def map_with_limit(items, limit)
    results = Array.new(items.length)
    queue = Queue.new
    items.each_with_index { |item, index| queue << [index, item] }
    workers = Array.new([limit, items.length].min) do
      Thread.new do
        until queue.empty?
          index, item = queue.pop(true) rescue break
          results[index] = yield item
        end
      end
    end
    workers.each(&:join)
    results
  end

  # Run subtasks as parallel subagents, then run a second verification wave over
  # the results, and return both. MAX_TOTAL_SUBTASKS bounds how many the model can
  # queue; MAX_CONCURRENT bounds how many run at once.
  def run_workflow(model, raw_subtasks)
    all_subtasks = normalize_subtasks(raw_subtasks)
    subtasks = all_subtasks.first(MAX_TOTAL_SUBTASKS)
    dropped = all_subtasks.length - subtasks.length
    return ["Workflow error: no usable subtasks were provided.", true] if subtasks.empty?

    warn "[workflow] fanning out #{subtasks.length} agents"
    run_one = lambda do |prompt|
      journaled(prompt) { run_subagent(model, prompt) }
    rescue => error # isolation boundary: one bad subagent should not end the run
      "(subagent failed: #{error.class}: #{error.message})"
    end

    results = map_with_limit(subtasks, MAX_CONCURRENT, &run_one)
    warn "[workflow] verifying #{results.length} results"
    verify_prompts = subtasks.zip(results).map { |task, result| verify_prompt_for(task, result) }
    verdicts = map_with_limit(verify_prompts, MAX_CONCURRENT, &run_one)

    joined = subtasks.each_with_index.map do |task, index|
      <<~ENTRY.chomp
        [agent #{index + 1}: #{task}]
        #{results[index]}

        [verify #{index + 1}]
        #{verdicts[index]}
      ENTRY
    end.join("\n\n")
    if dropped > 0
      joined =
        "(note: #{dropped} subtasks beyond MAX_TOTAL_SUBTASKS=#{MAX_TOTAL_SUBTASKS} were not " \
        "run; rerun them in a follow-up Workflow call)\n\n#{joined}"
    end
    [joined, false]
  end
  ```

  ```rust Rust
  /// Accepts the subtasks input in whatever shape the model emits: an array, the array
  /// JSON-encoded as a single string, or a newline-separated list.
  fn normalize_subtasks(raw: &Value) -> Vec<String> {
      let tasks: Vec<&str> = match raw {
          Value::Array(items) => items.iter().filter_map(Value::as_str).collect(),
          Value::String(text) => match serde_json::from_str(text) {
              Ok(decoded) => return normalize_subtasks(&decoded),
              Err(_) => text.lines().collect(),
          },
          _ => Vec::new(),
      };
      tasks
          .into_iter()
          .map(|task| task.trim().to_owned())
          .filter(|task| !task.is_empty())
          .collect()
  }

  fn verify_prompt_for(subtask: &str, result: &str) -> String {
      format!(
          "Adversarially verify the subagent result below: try to REFUTE it. Re-derive the \
           claims yourself with bash rather than trusting the result, and look for evidence \
           that contradicts them. Default to refuted if uncertain. Call report_findings with \
           summary 'refuted: <why>' or 'confirmed: <why>', citing the file:line or command \
           output that decided it.

  Subtask: {subtask}

  Result to verify:
  {result}"
      )
  }

  async fn run_wave(client: &Client, prompts: &[String]) -> Vec<String> {
      stream::iter(prompts)
          .map(|prompt| journaled(prompt, run_subagent(client, prompt)))
          .buffered(MAX_CONCURRENT)
          // One failed subagent must not end the run
          .map(|result| result.unwrap_or_else(|error| format!("(subagent failed: {error})")))
          .collect()
          .await
  }

  /// Runs subtasks as parallel subagents, then runs a second verification wave over
  /// the results, and returns both. MAX_TOTAL_SUBTASKS bounds how many the model can
  /// queue; MAX_CONCURRENT bounds how many run at once.
  async fn run_workflow(client: &Client, call: &ToolUseBlock) -> ToolResultBlockParam {
      let mut subtasks = normalize_subtasks(&call.input["subtasks"]);
      let limit = *MAX_TOTAL_SUBTASKS;
      let dropped = subtasks.len().saturating_sub(limit);
      subtasks.truncate(limit);
      if subtasks.is_empty() {
          return call.error_result("Workflow error: no usable subtasks were provided.");
      }
      eprintln!("[workflow] fanning out {} agents", subtasks.len());
      let results = run_wave(client, &subtasks).await;

      eprintln!("[workflow] verifying {} results", results.len());
      let verify_prompts: Vec<_> = subtasks
          .iter()
          .zip(&results)
          .map(|(task, result)| verify_prompt_for(task, result))
          .collect();
      let verdicts = run_wave(client, &verify_prompts).await;

      let mut sections = Vec::new();
      if dropped > 0 {
          sections.push(format!(
              "(note: {dropped} subtasks beyond MAX_TOTAL_SUBTASKS={limit} were not \
               run; rerun them in a follow-up Workflow call)"
          ));
      }
      for (index, task) in subtasks.iter().enumerate() {
          let number = index + 1;
          sections.push(format!("[agent {number}: {task}]\n{}", results[index]));
          sections.push(format!("[verify {number}]\n{}", verdicts[index]));
      }
      call.result(sections.join("\n\n"))
  }
  ```
</CodeGroup>

## Toggle the mode with mid-conversation system messages

The agent appends the user’s message first, then any system messages that are due: the exit notice, the full mode text on entry, or the periodic refresher. Placing the system message after the user turn keeps every cached byte ahead of it untouched, and satisfies the placement rule that a system message follows a user turn.

<CodeGroup>
  ```bash cURL
  # One turn with the mode on. The response stops at the first tool call. This request
  # shortens the Workflow description and leaves out the agent loop that runs tool calls
  # and fans out subagents. To run the full example, use the Anthropic SDK.
  curl --fail-with-body -sS https://api.anthropic.com/v1/messages \
    -H "x-api-key: $ANTHROPIC_API_KEY" \
    -H "anthropic-version: 2026-10-21" \
    -H "content-type: application/json" \
    -d '{
      "model": "claude-opus-5-6",
      "max_tokens": 64000,
      "system": "You are a helpful general-purpose agent. Answer the request from the user directly.",
      "output_config": {"effort": "xhigh"},
      "tools": [
        {
          "name": "Workflow",
          "description": "Orchestrate a multiagent workflow: split a large task into independent subtasks and run them as parallel agents, then collect their results. Opt-in: only use this tool when the user explicitly asks for a workflow, or when a system message confirms that orchestration mode is on. Granularity: scope each subtask to a distinct concern rather than per line or file section; a review of a small module rarely needs more than about ten. Standing consent: while a system message confirms orchestration mode is on, author and run a workflow for every substantive task by default; work solo only on conversational turns or trivial mechanical edits.",
          "input_schema": {
            "type": "object",
            "properties": {
              "subtasks": {
                "type": "array",
                "items": {"type": "string"},
                "description": "Independent subtask prompts to run as parallel agents"
              }
            },
            "required": ["subtasks"]
          }
        },
        {"type": "bash_20250124", "name": "bash"}
      ],
      "messages": [
        {
          "role": "user",
          "content": "Explore the current directory, then give a thorough review: what it does, code-quality issues, and concrete improvements."
        },
        {
          "role": "system",
          "content": "Orchestration mode is on: optimize for the most exhaustive, correct answer rather than the fastest one. Use the Workflow tool on every substantive task, sized to the natural decomposition of the problem rather than the maximum the tool allows. See the description of the Workflow tool for standing consent, granularity guidance, and quality patterns. Work solo only on conversational or trivial turns."
        }
      ]
    }'
  ```

  ```bash CLI
  # One turn with the mode on. The response stops at the first tool call. This request
  # shortens the Workflow description and leaves out the agent loop that runs tool calls
  # and fans out subagents. To run the full example, use the Anthropic SDK.
  ant messages create <<'YAML'
  model: claude-opus-5-6
  max_tokens: 64000
  system: You are a helpful general-purpose agent. Answer the user's request directly.
  output_config: {effort: xhigh}
  tools:
    - name: Workflow
      description: >-
        Orchestrate a multiagent workflow: split a large task into independent
        subtasks and run them as parallel agents, then collect their results.
        Opt-in: only use this tool when the user explicitly asks for a workflow,
        or when a system message confirms that orchestration mode is on.
        Granularity: scope each subtask to a distinct concern rather than per
        line or file section; a review of a small module rarely needs more than
        about ten. Standing consent: while a system message confirms
        orchestration mode is on, author and run a workflow for every
        substantive task by default; work solo only on conversational turns or
        trivial mechanical edits.
      input_schema:
        type: object
        properties:
          subtasks:
            type: array
            items: {type: string}
            description: Independent subtask prompts to run as parallel agents
        required: [subtasks]
    - {type: bash_20250124, name: bash}
  messages:
    - role: user
      content: >-
        Explore the current directory, then give a thorough review: what it
        does, code-quality issues, and concrete improvements.
    - role: system
      content: >-
        Orchestration mode is on: optimize for the most exhaustive, correct
        answer rather than the fastest one. Use the Workflow tool on every
        substantive task, sized to the problem's natural decomposition rather
        than the maximum the tool allows. See the Workflow tool's description
        for standing consent, granularity guidance, and quality patterns. Work
        solo only on conversational or trivial turns.
  YAML
  ```

  ```python Python
  class ModeAgent:
      """An agent loop whose orchestration mode is toggled with mid-conversation system messages."""

      def __init__(self, model: str, mode_on: bool = True):
          self.model = model
          self.mode_on = mode_on
          self.messages: list[dict] = []
          self._mode_announced = False
          self._exit_pending = False
          self._turns_since_reminder = 0

      def set_mode(self, mode_on: bool) -> None:
          """Turn the mode on or off. The notice is delivered with the next user turn."""
          if mode_on == self.mode_on:
              return
          if not mode_on:
              if self._mode_announced:
                  self._exit_pending = True
          else:
              self._exit_pending = False
          self.mode_on = mode_on

      def _due_system_messages(self) -> list[dict]:
          """System messages owed on this turn: an exit notice, the full mode text on entry,
          or a one-line refresher every TURNS_BETWEEN_REFRESHERS user turns."""
          due = []
          if self._exit_pending:
              self._exit_pending = False
              self._mode_announced = False
              due.append({"role": "system", "content": MODE_EXIT})
          if self.mode_on:
              if not self._mode_announced:
                  self._mode_announced = True
                  self._turns_since_reminder = 0
                  due.append({"role": "system", "content": MODE_ENTER})
              elif self._turns_since_reminder >= TURNS_BETWEEN_REFRESHERS:
                  self._turns_since_reminder = 0
                  due.append({"role": "system", "content": MODE_REFRESH})
          return due

      def turn(self, user_input: str) -> str:
          # Mid-conversation system messages follow the user turn they apply to, which keeps
          # the cached prefix ahead of them untouched.
          self.messages.append({"role": "user", "content": user_input})
          self.messages.extend(self._due_system_messages())
          self._turns_since_reminder += 1

          for _ in range(MAX_MAIN_TURNS):
              with client.messages.stream(
                  model=self.model,
                  max_tokens=64000,
                  system=SYSTEM_PROMPT,  # static for the whole session
                  output_config={"effort": EFFORT},
                  tools=[WORKFLOW_TOOL, BASH_TOOL],
                  messages=self.messages,
                  timeout=REQUEST_TIMEOUT_SECONDS,
              ) as stream:
                  response = stream.get_final_message()
              self.messages.append({"role": "assistant", "content": response.content})

              if response.stop_reason == "pause_turn":
                  continue
              calls = any(block.type == "tool_use" for block in response.content)
              if response.stop_reason not in ("tool_use", "max_tokens") or not calls:
                  text = "".join(
                      block.text for block in response.content if block.type == "text"
                  )
                  return text

              tool_results = []
              for block in response.content:
                  if block.type != "tool_use":
                      continue
                  match block.name:
                      case _ if response.stop_reason == "max_tokens":
                          output, is_error = "cut off at max_tokens, so not run", True
                      case "Workflow":
                          output, is_error = run_workflow(
                              self.model, block.input.get("subtasks", [])
                          )
                      case "bash":
                          output, is_error = handle_bash_block(block)
                      case _:
                          output, is_error = f"unknown tool: {block.name}", True
                  tool_results.append(
                      {
                          "type": "tool_result",
                          "tool_use_id": block.id,
                          "content": output,
                          "is_error": is_error,
                      }
                  )
              self.messages.append({"role": "user", "content": tool_results})
          return "(hit the main loop turn limit before finishing)"
  ```

  ```typescript TypeScript
  // An agent loop whose orchestration mode is toggled with mid-conversation system messages.
  class ModeAgent {
    readonly #model: string;
    readonly #messages: Anthropic.MessageParam[] = [];
    #modeOn: boolean;
    #modeAnnounced = false;
    #exitPending = false;
    #turnsSinceReminder = 0;

    constructor(model: string, modeOn = true) {
      this.#model = model;
      this.#modeOn = modeOn;
    }

    // Turn the mode on or off. The notice is delivered with the next user turn.
    setMode(modeOn: boolean): void {
      if (modeOn === this.#modeOn) {
        return;
      }
      // An exit notice is only owed if the model was told the mode was on.
      this.#exitPending = !modeOn && this.#modeAnnounced;
      this.#modeOn = modeOn;
    }

    // System messages owed on this turn: an exit notice, the full mode text on entry,
    // or a one-line refresher every TURNS_BETWEEN_REFRESHERS user turns.
    #dueSystemMessages(): Anthropic.MessageParam[] {
      const due: Anthropic.MessageParam[] = [];
      if (this.#exitPending) {
        this.#exitPending = false;
        this.#modeAnnounced = false;
        due.push({ role: "system", content: MODE_EXIT });
      }
      if (this.#modeOn) {
        if (!this.#modeAnnounced) {
          this.#modeAnnounced = true;
          this.#turnsSinceReminder = 0;
          due.push({ role: "system", content: MODE_ENTER });
        } else if (this.#turnsSinceReminder >= TURNS_BETWEEN_REFRESHERS) {
          this.#turnsSinceReminder = 0;
          due.push({ role: "system", content: MODE_REFRESH });
        }
      }
      return due;
    }

    async turn(userInput: string): Promise<string> {
      // Mid-conversation system messages follow the user turn they apply to, which keeps
      // the cached prefix ahead of them untouched.
      this.#messages.push({ role: "user", content: userInput }, ...this.#dueSystemMessages());
      this.#turnsSinceReminder += 1;

      for (let turn = 0; turn < MAX_MAIN_TURNS; turn++) {
        const response = await client.messages
          .stream(
            {
              model: this.#model,
              max_tokens: 64000,
              system: SYSTEM_PROMPT, // static for the whole session
              output_config: { effort: EFFORT },
              tools: [WORKFLOW_TOOL, BASH_TOOL],
              messages: this.#messages
            },
            { signal: AbortSignal.timeout(REQUEST_TIMEOUT_SECONDS * 1000) }
          )
          .finalMessage();
        this.#messages.push({ role: "assistant", content: response.content });

        if (response.stop_reason === "pause_turn") {
          continue;
        }
        const calls = response.content.some((block) => block.type === "tool_use");
        if (
          (response.stop_reason !== "tool_use" && response.stop_reason !== "max_tokens") ||
          !calls
        ) {
          const text = response.content
            .flatMap((block) => (block.type === "text" ? [block.text] : []))
            .join("");
          return text;
        }

        const toolResults: Anthropic.ToolResultBlockParam[] = [];
        for (const block of response.content) {
          if (block.type !== "tool_use") {
            continue;
          }
          if (response.stop_reason === "max_tokens") {
            toolResults.push({
              type: "tool_result",
              tool_use_id: block.id,
              content: "cut off at max_tokens, so not run",
              is_error: true
            });
            continue;
          }
          let outcome: ToolOutcome;
          switch (block.name) {
            case "Workflow": {
              const { subtasks } = block.input as { subtasks?: unknown };
              outcome = await runWorkflow(this.#model, subtasks);
              break;
            }
            case "bash":
              outcome = await handleBashBlock(block);
              break;
            default:
              outcome = { output: `unknown tool: ${block.name}`, isError: true };
          }
          toolResults.push({
            type: "tool_result",
            tool_use_id: block.id,
            content: outcome.output,
            is_error: outcome.isError
          });
        }
        this.#messages.push({ role: "user", content: toolResults });
      }
      return "(hit the main loop turn limit before finishing)";
    }
  }
  ```

  ```csharp C#
  // An agent loop whose orchestration mode is toggled with mid-conversation system messages.
  List<MessageParam> messages = [];
  var modeOn = true;
  var modeAnnounced = false;
  var exitPending = false;
  var turnsSinceReminder = 0;

  // Turn the mode on or off. The notice is delivered with the next user turn.
  void SetMode(bool nextModeOn)
  {
      if (nextModeOn == modeOn)
      {
          return;
      }
      // An exit notice is owed only if the model was told the mode was on.
      exitPending = !nextModeOn && modeAnnounced;
      modeOn = nextModeOn;
  }

  MessageParam SystemMessage(string content) => new SystemMessageParam { Content = content };

  // System messages owed on this turn: an exit notice, the full mode text on entry,
  // or a one-line refresher every turnsBetweenRefreshers user turns.
  List<MessageParam> DueSystemMessages()
  {
      List<MessageParam> due = [];
      if (exitPending)
      {
          exitPending = false;
          modeAnnounced = false;
          due.Add(SystemMessage(modeExit));
      }
      if (modeOn)
      {
          if (!modeAnnounced)
          {
              modeAnnounced = true;
              turnsSinceReminder = 0;
              due.Add(SystemMessage(modeEnter));
          }
          else if (turnsSinceReminder >= turnsBetweenRefreshers)
          {
              turnsSinceReminder = 0;
              due.Add(SystemMessage(modeRefresh));
          }
      }
      return due;
  }

  // Send one user turn through the loop, running tool calls until the model stops.
  async Task<string> Turn(string userInput)
  {
      // Mid-conversation system messages follow the user turn they apply to, which keeps
      // the cached prefix ahead of them untouched.
      messages.Add(new UserMessageParam { Content = userInput });
      messages.AddRange(DueSystemMessages());
      turnsSinceReminder++;

      for (var turn = 0; turn < maxMainTurns; turn++)
      {
          using var deadline = new CancellationTokenSource(TimeSpan.FromSeconds(requestTimeoutSeconds));
          var response = await client.Messages.CreateStreaming(new MessageCreateParams
          {
              Model = model,
              MaxTokens = 64000,
              System = systemPrompt, // static for the whole session
              OutputConfig = new OutputConfig { Effort = effort },
              Tools = [workflowTool, bashTool],
              Messages = messages,
          }, cancellationToken: deadline.Token).Aggregate();
          messages.Add(new AssistantMessageParam
          {
              Content = response.Content.Select(block => new ContentBlockParam(block.Json)).ToList(),
          });

          if (response.StopReason == StopReason.PauseTurn)
          {
              continue;
          }
          var calls = response.Content.Any(block => block.TryPickToolUse(out _));
          if ((response.StopReason != StopReason.ToolUse && response.StopReason != StopReason.MaxTokens) || !calls)
          {
              var text = string.Concat(
                  response.Content.Select(block => block.TryPickText(out var textBlock) ? textBlock.Text : ""));
              return text;
          }

          List<ContentBlockParam> toolResults = [];
          foreach (var block in response.Content)
          {
              if (!block.TryPickToolUse(out var toolUse))
              {
                  continue;
              }
              var (output, isError) = toolUse.Name switch
              {
                  _ when response.StopReason == StopReason.MaxTokens => ("cut off at max_tokens, so not run", true),
                  "Workflow" => await RunWorkflow(toolUse.Input.GetValueOrDefault("subtasks")),
                  "bash" => await HandleBashBlock(toolUse),
                  _ => ($"unknown tool: {toolUse.Name}", true),
              };
              toolResults.Add(new ToolResultBlockParam(toolUse.ID) { Content = output, IsError = isError });
          }
          messages.Add(new UserMessageParam { Content = toolResults });
      }
      return "(hit the main loop turn limit before finishing)";
  }
  ```

  ```go Go
  // modeAgent is an agent loop whose orchestration mode is toggled with mid-conversation
  // system messages.
  type modeAgent struct {
  	model              string
  	modeOn             bool
  	messages           []anthropic.MessageParam
  	modeAnnounced      bool
  	exitPending        bool
  	turnsSinceReminder int
  }

  func newModeAgent(model string) *modeAgent {
  	return &modeAgent{model: model, modeOn: true}
  }

  // setMode turns the mode on or off. The notice is delivered with the next user turn.
  func (agent *modeAgent) setMode(modeOn bool) {
  	if modeOn == agent.modeOn {
  		return
  	}
  	if !modeOn {
  		if agent.modeAnnounced {
  			agent.exitPending = true
  		}
  	} else {
  		agent.exitPending = false
  	}
  	agent.modeOn = modeOn
  }

  // dueSystemMessages returns the system messages owed on this turn: an exit notice, the
  // full mode text on entry, or a one-line refresher every turnsBetweenRefreshers user turns.
  func (agent *modeAgent) dueSystemMessages() []anthropic.MessageParam {
  	systemMessage := func(content string) anthropic.MessageParam {
  		return anthropic.MessageParam{OfSystem: &anthropic.SystemMessageParam{
  			Content: []anthropic.TextBlockParam{{Text: content}},
  		}}
  	}
  	var due []anthropic.MessageParam
  	if agent.exitPending {
  		agent.exitPending = false
  		agent.modeAnnounced = false
  		due = append(due, systemMessage(modeExit))
  	}
  	if agent.modeOn {
  		if !agent.modeAnnounced {
  			agent.modeAnnounced = true
  			agent.turnsSinceReminder = 0
  			due = append(due, systemMessage(modeEnter))
  		} else if agent.turnsSinceReminder >= turnsBetweenRefreshers {
  			agent.turnsSinceReminder = 0
  			due = append(due, systemMessage(modeRefresh))
  		}
  	}
  	return due
  }

  // turn sends one user turn through the loop, running tool calls until the model stops.
  func (agent *modeAgent) turn(ctx context.Context, userInput string) (string, error) {
  	// Mid-conversation system messages follow the user turn they apply to, which keeps
  	// the cached prefix ahead of them untouched.
  	agent.messages = append(agent.messages, anthropic.NewUserMessage(anthropic.NewTextBlock(userInput)))
  	agent.messages = append(agent.messages, agent.dueSystemMessages()...)
  	agent.turnsSinceReminder++

  	for range maxMainTurns {
  		response, err := streamMessage(ctx, anthropic.MessageNewParams{
  			Model:        agent.model,
  			MaxTokens:    64000,
  			System:       []anthropic.TextBlockParam{{Text: systemPrompt}}, // static for the whole session
  			OutputConfig: anthropic.OutputConfigParam{Effort: effort},
  			Tools:        []anthropic.ToolUnionParam{workflowTool, bashTool},
  			Messages:     agent.messages,
  		})
  		if err != nil {
  			return "", err
  		}
  		agent.messages = append(agent.messages, response.ToParam())

  		switch response.StopReason {
  		case anthropic.StopReasonPauseTurn:
  			continue
  		case anthropic.StopReasonToolUse, anthropic.StopReasonMaxTokens:
  		default:
  			return textOf(response), nil
  		}

  		var toolResults []anthropic.ContentBlockParamUnion
  		for _, block := range response.Content {
  			toolUse, ok := block.AsAny().(anthropic.ToolUseBlock)
  			if !ok {
  				continue
  			}
  			if response.StopReason == anthropic.StopReasonMaxTokens {
  				toolResults = append(toolResults, anthropic.NewToolResultBlock(toolUse.ID, "cut off at max_tokens, so not run", true))
  				continue
  			}
  			var output string
  			var isError bool
  			switch toolUse.Name {
  			case "Workflow":
  				var input struct {
  					Subtasks json.RawMessage `json:"subtasks"`
  				}
  				if err := json.Unmarshal(toolUse.Input, &input); err != nil {
  					output, isError = fmt.Sprintf("Workflow error: could not parse input: %s", err), true
  				} else {
  					output, isError = runWorkflow(ctx, agent.model, input.Subtasks)
  				}
  			case "bash":
  				output, isError = handleBashBlock(ctx, toolUse)
  			default:
  				output, isError = "unknown tool: "+toolUse.Name, true
  			}
  			toolResults = append(toolResults, anthropic.NewToolResultBlock(toolUse.ID, output, isError))
  		}
  		if len(toolResults) == 0 {
  			return textOf(response), nil
  		}
  		agent.messages = append(agent.messages, anthropic.NewUserMessage(toolResults...))
  	}
  	return "(hit the main loop turn limit before finishing)", nil
  }
  ```

  ```java Java
  // An agent loop whose orchestration mode is toggled with mid-conversation system messages.
  class ModeAgent {
      private final Model model;
      private final List<MessageParam> messages = new ArrayList<>();
      private boolean modeOn;
      private boolean modeAnnounced;
      private boolean exitPending;
      private int turnsSinceReminder;

      ModeAgent(Model model) {
          this(model, true);
      }

      ModeAgent(Model model, boolean modeOn) {
          this.model = model;
          this.modeOn = modeOn;
      }

      // Turn the mode on or off. The notice is delivered with the next user turn:
      // an exit notice is owed only if the model was told the mode was on.
      void setMode(boolean modeOn) {
          if (modeOn == this.modeOn) {
              return;
          }
          exitPending = !modeOn && modeAnnounced;
          this.modeOn = modeOn;
      }

      // System messages owed on this turn: an exit notice, the full mode text on entry,
      // or a one-line refresher every TURNS_BETWEEN_REFRESHERS user turns.
      private List<MessageParam> dueSystemMessages() {
          List<MessageParam> due = new ArrayList<>();
          if (exitPending) {
              exitPending = false;
              modeAnnounced = false;
              due.add(systemMessage(MODE_EXIT));
          }
          if (modeOn) {
              if (!modeAnnounced) {
                  modeAnnounced = true;
                  turnsSinceReminder = 0;
                  due.add(systemMessage(MODE_ENTER));
              } else if (turnsSinceReminder >= TURNS_BETWEEN_REFRESHERS) {
                  turnsSinceReminder = 0;
                  due.add(systemMessage(MODE_REFRESH));
              }
          }
          return due;
      }

      private MessageParam systemMessage(String content) {
          return MessageParam.ofSystem(content);
      }

      // Send one user turn through the loop, running tool calls until the model stops.
      String turn(String userInput) throws InterruptedException {
          // Mid-conversation system messages follow the user turn they apply to, which keeps
          // the cached prefix ahead of them untouched.
          messages.add(MessageParam.ofUser(userInput));
          messages.addAll(dueSystemMessages());
          turnsSinceReminder++;

          for (int turn = 0; turn < MAX_MAIN_TURNS; turn++) {
              MessageCreateParams params = MessageCreateParams.builder()
                  .model(model)
                  .maxTokens(64000L)
                  .system(SYSTEM_PROMPT) // static for the whole session
                  .outputConfig(OutputConfig.builder()
                      .effort(EFFORT)
                      .build())
                  .addTool(WORKFLOW_TOOL)
                  .addTool(BASH_TOOL)
                  .messages(messages)
                  .build();
              MessageAccumulator accumulator = MessageAccumulator.create();
              try (var stream = client.messages().createStreaming(params, REQUEST_OPTIONS)) {
                  stream.stream().forEach(accumulator::accumulate);
              }
              Message response = accumulator.message();
              messages.add(response.toParam());

              StopReason stopReason = response.stopReason().orElse(null);
              if (StopReason.PAUSE_TURN.equals(stopReason)) {
                  continue;
              }
              boolean calls = response.content().stream().anyMatch(block -> block.toolUse().isPresent());
              if (!(StopReason.TOOL_USE.equals(stopReason) || StopReason.MAX_TOKENS.equals(stopReason)) || !calls) {
                  String text = response.content().stream()
                      .flatMap(block -> block.text().stream())
                      .map(TextBlock::text)
                      .collect(Collectors.joining());
                  return text;
              }

              List<ToolUseBlock> toolUses = response.content().stream()
                  .flatMap(block -> block.toolUse().stream())
                  .toList();
              List<ContentBlockParam> toolResults = new ArrayList<>();
              for (ToolUseBlock toolUse : toolUses) {
                  ToolOutput result = StopReason.MAX_TOKENS.equals(stopReason)
                      ? new ToolOutput("cut off at max_tokens, so not run", true)
                      : switch (toolUse.name()) {
                          case "Workflow" -> runWorkflow(model,
                              toolInput(toolUse).getOrDefault("subtasks", JsonValue.from(List.of())));
                          case "bash" -> handleBashBlock(toolUse);
                          default -> new ToolOutput("unknown tool: " + toolUse.name(), true);
                      };
                  toolResults.add(ContentBlockParam.ofToolResult(ToolResultBlockParam.builder()
                      .toolUseId(toolUse.id())
                      .content(result.output())
                      .isError(result.isError())
                      .build()));
              }
              messages.add(MessageParam.ofUserOfContentBlockParams(toolResults));
          }
          return "(hit the main loop turn limit before finishing)";
      }
  }
  ```

  ```php PHP
  /** An agent loop whose orchestration mode is toggled with mid-conversation system messages. */
  class ModeAgent
  {
      private array $messages = [];
      private bool $modeAnnounced = false;
      private bool $exitPending = false;
      private int $turnsSinceReminder = 0;

      public function __construct(
          private readonly Client $client,
          private readonly string $model,
          private bool $modeOn = true,
      ) {
      }

      /** Turn the mode on or off. The notice is delivered with the next user turn. */
      public function setMode(bool $modeOn): void
      {
          if ($modeOn === $this->modeOn) {
              return;
          }
          if ($modeOn) {
              $this->exitPending = false;
          } elseif ($this->modeAnnounced) {
              $this->exitPending = true;
          }
          $this->modeOn = $modeOn;
      }

      public function turn(string $userInput): string
      {
          // Mid-conversation system messages follow the user turn they apply to, which keeps
          // the cached prefix ahead of them untouched.
          $this->messages[] = ['role' => 'user', 'content' => $userInput];
          array_push($this->messages, ...$this->dueSystemMessages());
          $this->turnsSinceReminder++;

          for ($turn = 0; $turn < MAX_MAIN_TURNS; $turn++) {
              $stream = $this->client->messages->createStream(
                  model: $this->model,
                  maxTokens: 64000,
                  system: SYSTEM_PROMPT, // static for the whole session
                  outputConfig: ['effort' => EFFORT],
                  tools: [WORKFLOW_TOOL, BASH_TOOL],
                  messages: $this->messages,
                  requestOptions: ['timeout' => REQUEST_TIMEOUT_SECONDS],
              );
              [$content, $stopReason] = drainMessageStream($stream);
              $this->messages[] = ['role' => 'assistant', 'content' => $content];

              if ($stopReason === 'pause_turn') {
                  continue;
              }
              $calls = array_filter($content, fn ($block) => $block instanceof \Anthropic\Messages\ToolUseBlock);
              if (!in_array($stopReason, ['tool_use', 'max_tokens'], true) || $calls === []) {
                  $text = '';
                  foreach ($content as $block) {
                      if ($block instanceof \Anthropic\Messages\TextBlock) {
                          $text .= $block->text;
                      }
                  }
                  return $text;
              }

              $toolResults = [];
              foreach ($content as $block) {
                  if (!$block instanceof \Anthropic\Messages\ToolUseBlock) {
                      continue;
                  }
                  if ($stopReason === 'max_tokens') {
                      $output = 'cut off at max_tokens, so not run';
                      $isError = true;
                  } elseif ($block->name === 'Workflow') {
                      [$output, $isError] =
                          runWorkflow($this->client, $this->model, $block->input['subtasks'] ?? []);
                  } elseif ($block->name === 'bash') {
                      [$output, $isError] = handleBashBlock($block);
                  } else {
                      $output = "unknown tool: {$block->name}";
                      $isError = true;
                  }
                  $toolResults[] = [
                      'type' => 'tool_result',
                      'tool_use_id' => $block->id,
                      'content' => $output,
                      'is_error' => $isError,
                  ];
              }
              $this->messages[] = ['role' => 'user', 'content' => $toolResults];
          }
          return '(hit the main loop turn limit before finishing)';
      }

      /**
       * System messages owed on this turn: an exit notice, the full mode text on entry,
       * or a one-line refresher every TURNS_BETWEEN_REFRESHERS user turns.
       */
      private function dueSystemMessages(): array
      {
          $due = [];
          if ($this->exitPending) {
              $this->exitPending = false;
              $this->modeAnnounced = false;
              $due[] = ['role' => 'system', 'content' => MODE_EXIT];
          }
          if ($this->modeOn) {
              if (!$this->modeAnnounced) {
                  $this->modeAnnounced = true;
                  $this->turnsSinceReminder = 0;
                  $due[] = ['role' => 'system', 'content' => MODE_ENTER];
              } elseif ($this->turnsSinceReminder >= TURNS_BETWEEN_REFRESHERS) {
                  $this->turnsSinceReminder = 0;
                  $due[] = ['role' => 'system', 'content' => MODE_REFRESH];
              }
          }
          return $due;
      }
  }
  ```

  ```ruby Ruby
  # An agent loop whose orchestration mode is toggled with mid-conversation system messages.
  class ModeAgent
    def initialize(model, mode_on: true)
      @model = model
      @mode_on = mode_on
      @messages = []
      @mode_announced = false
      @exit_pending = false
      @turns_since_reminder = 0
    end

    # Turn the mode on or off. The notice is delivered with the next user turn.
    def set_mode(mode_on)
      return if mode_on == @mode_on

      if mode_on
        @exit_pending = false
      else
        @exit_pending = true if @mode_announced
      end
      @mode_on = mode_on
    end

    def turn(user_input)
      # Mid-conversation system messages follow the user turn they apply to, which keeps
      # the cached prefix ahead of them untouched.
      @messages << {role: "user", content: user_input}
      @messages.concat(due_system_messages)
      @turns_since_reminder += 1

      MAX_MAIN_TURNS.times do
        stream = CLIENT.messages.stream(
          model: @model,
          max_tokens: 64_000,
          system_: SYSTEM_PROMPT, # static for the whole session
          output_config: {effort: EFFORT},
          tools: [WORKFLOW_TOOL, BASH_TOOL],
          messages: @messages,
          request_options: {timeout: REQUEST_TIMEOUT_SECONDS}
        )
        response = stream.accumulated_message
        @messages << {role: "assistant", content: assistant_content_param(response.content)}

        next if response.stop_reason == :pause_turn

        calls = response.content.any? { |block| block.type == :tool_use }
        unless %i[tool_use max_tokens].include?(response.stop_reason) && calls
          text = response.content.select { |block| block.type == :text }.map(&:text).join
          return text
        end

        tool_results = []
        response.content.each do |block|
          next unless block.type == :tool_use

          if response.stop_reason == :max_tokens
            tool_results << {
              type: "tool_result",
              tool_use_id: block.id,
              content: "cut off at max_tokens, so not run",
              is_error: true
            }
            next
          end

          input = parse_tool_input(block.input)
          case block.name
          when "Workflow"
            output, is_error = run_workflow(@model, input["subtasks"] || [])
          when "bash"
            output, is_error = handle_bash_block(block)
          else
            output, is_error = "unknown tool: #{block.name}", true
          end
          tool_results << {
            type: "tool_result",
            tool_use_id: block.id,
            content: output,
            is_error: is_error
          }
        end
        @messages << {role: "user", content: tool_results}
      end
      "(hit the main loop turn limit before finishing)"
    end

    private

    # System messages owed on this turn: an exit notice, the full mode text on entry,
    # or a one-line refresher every TURNS_BETWEEN_REFRESHERS user turns.
    def due_system_messages
      due = []
      if @exit_pending
        @exit_pending = false
        @mode_announced = false
        due << {role: "system", content: MODE_EXIT}
      end
      if @mode_on
        if !@mode_announced
          @mode_announced = true
          @turns_since_reminder = 0
          due << {role: "system", content: MODE_ENTER}
        elsif @turns_since_reminder >= TURNS_BETWEEN_REFRESHERS
          @turns_since_reminder = 0
          due << {role: "system", content: MODE_REFRESH}
        end
      end
      due
    end
  end
  ```

  ```rust Rust
  /// An agent loop whose orchestration mode is toggled with mid-conversation system messages.
  struct ModeAgent {
      client: Client,
      params: MessageCreateParams,
      mode_on: bool,
      mode_announced: bool,
      turns_since_reminder: u32,
  }

  impl ModeAgent {
      fn new(client: Client) -> Self {
          let params = MessageCreateParams::builder()
              .model(MODEL)
              .max_tokens(64_000)
              .messages([])
              .system(SYSTEM_PROMPT) // static for the whole session
              .output_config(OutputConfig::new().effort(EFFORT))
              .add_tool(workflow_tool())
              .add_tool(ToolBash20250124::new())
              .build();
          Self {
              client,
              params,
              mode_on: true,
              mode_announced: false,
              turns_since_reminder: 0,
          }
      }

      /// Turns the mode on or off. The notice is delivered with the next user turn.
      fn set_mode(&mut self, mode_on: bool) {
          self.mode_on = mode_on;
      }

      /// The system message owed on this turn: an exit notice, the full mode text on entry,
      /// or a one-line refresher every TURNS_BETWEEN_REFRESHERS user turns.
      fn due_system_message(&mut self) -> Option<MessageParam> {
          let text = match (self.mode_on, self.mode_announced) {
              (false, true) => MODE_EXIT,
              (true, false) => MODE_ENTER,
              (true, true) if self.turns_since_reminder >= TURNS_BETWEEN_REFRESHERS => MODE_REFRESH,
              _ => return None,
          };
          self.mode_announced = self.mode_on;
          self.turns_since_reminder = 0;
          Some(MessageParam::system(text))
      }

      async fn turn(&mut self, user_input: &str) -> anthropic::Result<String> {
          // Mid-conversation system messages follow the user turn they apply to, which keeps
          // the cached prefix ahead of them untouched.
          self.params.messages.push(MessageParam::user(user_input));
          if let Some(reminder) = self.due_system_message() {
              self.params.messages.push(reminder);
          }
          self.turns_since_reminder += 1;

          for _ in 0..*MAX_MAIN_TURNS {
              let request = self.client.messages().create_stream(&self.params);
              let stream = request.timeout(REQUEST_TIMEOUT).accumulate().await?;
              let response = stream.final_message().await?;
              self.params.messages.push(response.clone().into());

              let calls = response.tool_uses().next().is_some();
              match response.stop_reason {
                  Some(StopReason::ToolUse | StopReason::MaxTokens) if calls => {}
                  Some(StopReason::PauseTurn) => continue,
                  _ => return Ok(response.text()),
              }

              let mut tool_results = Vec::new();
              for call in response.tool_uses() {
                  tool_results.push(match call.name.as_str() {
                      _ if response.stop_reason == Some(StopReason::MaxTokens) => {
                          call.error_result("cut off at max_tokens, so not run")
                      }
                      "Workflow" => run_workflow(&self.client, call).await,
                      "bash" => handle_bash_block(call).await,
                      name => call.error_result(format!("unknown tool: {name}")),
                  });
              }
              self.params.messages.push(MessageParam::user(tool_results));
          }
          Ok("(hit the main loop turn limit before finishing)".into())
      }
  }
  ```
</CodeGroup>

## Run it

<Warning>
  The bash tool in this example runs model-written commands directly on your machine with no sandbox, and the fan-out runs several of those agents in parallel. Run it in a directory and environment you are comfortable exposing, and add sandboxing before adapting it for anything beyond local experimentation.
</Warning>

<CodeGroup exclude="shell:cURL, shell:CLI">
  <CodeGroupItem language="cURL">
    The full example needs more logic than a single shell command. Use the [Anthropic SDK](https://platform.claude.com/docs/en/cli-sdks-libraries/overview) to run it.
  </CodeGroupItem>

  <CodeGroupItem language="CLI">
    The full example needs more logic than a single shell command. Use the [Anthropic SDK](https://platform.claude.com/docs/en/cli-sdks-libraries/overview) to run it.
  </CodeGroupItem>

  ```python Python
  if __name__ == "__main__":
      task = (
          sys.argv[1]
          if len(sys.argv) > 1
          else "Explore the current directory, then give a thorough review: what it does, "
          "code-quality issues, and concrete improvements."
      )
      agent = ModeAgent(MODEL)
      print(agent.turn(task))
      agent.set_mode(False)
      print(agent.turn("Briefly summarize what you found above, no fan-out needed."))
  ```

  ```typescript TypeScript
  const task =
    process.argv[2] ??
    "Explore the current directory, then give a thorough review: what it does, " +
      "code-quality issues, and concrete improvements.";
  const agent = new ModeAgent(MODEL);
  console.log(await agent.turn(task));
  agent.setMode(false);
  console.log(await agent.turn("Briefly summarize what you found above, no fan-out needed."));
  ```

  ```csharp C#
  var task = args.Length > 0
      ? args[0]
      : "Explore the current directory, then give a thorough review: what it does, "
          + "code-quality issues, and concrete improvements.";
  Console.WriteLine(await Turn(task));
  SetMode(false);
  Console.WriteLine(await Turn("Briefly summarize what you found above, no fan-out needed."));
  ```

  ```go Go
  func main() {
  	if err := run(context.Background()); err != nil {
  		log.Fatal(err)
  	}
  }

  func run(ctx context.Context) error {
  	if docTestMode {
  		defer os.RemoveAll(workDir)
  	}
  	task := "Explore the current directory, then give a thorough review: what it does, " +
  		"code-quality issues, and concrete improvements."
  	if len(os.Args) > 1 {
  		task = os.Args[1]
  	}
  	agent := newModeAgent(modelID)
  	answer, err := agent.turn(ctx, task)
  	if err != nil {
  		return err
  	}
  	fmt.Println(answer)

  	agent.setMode(false)
  	summary, err := agent.turn(ctx, "Briefly summarize what you found above, no fan-out needed.")
  	if err != nil {
  		return err
  	}
  	fmt.Println(summary)
  	return nil
  }
  ```

  ```java Java
  void main(String[] args) throws InterruptedException {
      String task = args.length > 0 ? args[0] : """
          Explore the current directory, then give a thorough review: what it does, \
          code-quality issues, and concrete improvements.""";
      ModeAgent agent = new ModeAgent(MODEL);
      IO.println(agent.turn(task));
      agent.setMode(false);
      IO.println(agent.turn("Briefly summarize what you found above, no fan-out needed."));
  }
  ```

  ```php PHP
  $task = $argv[1] ??
      'Explore the current directory, then give a thorough review: what it does, '
      . 'code-quality issues, and concrete improvements.';
  $agent = new ModeAgent($client, MODEL);
  echo $agent->turn($task), PHP_EOL;
  $agent->setMode(false);
  echo $agent->turn('Briefly summarize what you found above, no fan-out needed.'), PHP_EOL;
  ```

  ```ruby Ruby
  task = ARGV[0] ||
    "Explore the current directory, then give a thorough review: what it does, " \
    "code-quality issues, and concrete improvements."
  agent = ModeAgent.new(MODEL)
  puts agent.turn(task)
  agent.set_mode(false)
  puts agent.turn("Briefly summarize what you found above, no fan-out needed.")
  ```

  ```rust Rust
  #[tokio::main]
  async fn main() -> anthropic::Result<()> {
      let default_task = "Explore the current directory, then give a thorough review: what it does, \
                          code-quality issues, and concrete improvements.";
      let task = env::args().nth(1).unwrap_or(default_task.into());

      let _fixture_dir = DOC_TEST_MODE.then(enter_fixture_dir).transpose()?;
      let mut agent = ModeAgent::new(Client::from_env()?);
      println!("{}", agent.turn(&task).await?);
      agent.set_mode(false);
      let follow_up = "Briefly summarize what you found above, no fan-out needed.";
      println!("{}", agent.turn(follow_up).await?);
      Ok(())
  }
  ```
</CodeGroup>

Start the example from the directory you want the agents to work in, for example the root of a repository to review:

```bash
python orchestration_mode.py "Review this repository for flaky tests and propose fixes."
```

With the mode on, expect the model to scout with a few bash commands, dispatch the Workflow tool unprompted, and synthesize the subagent reports into a final answer. Trivial or conversational requests stay solo, as the reminder instructs.

## Toward a production harness

This example is deliberately small. A harness meant for real workloads would typically add:

* **Sandboxed orchestration scripts:** let the model emit a short orchestration program (branching, loops, and reduce steps) and run it inside an isolated interpreter, rather than accepting only a flat list of subtask strings.
* **Durable journaling:** replace the local JSON file with a store that survives process restarts and is safe under concurrent writers across machines.
* **Budget enforcement:** track total subagents launched across the whole session, not just for each Workflow call, and refuse to exceed a hard cap so a runaway plan cannot exhaust your quota.

The patterns in this example (the mode reminders, standing consent in the tool description, journaling, and a verification wave) carry over unchanged; only the execution substrate around them gets more robust.

## Related

<CardGroup cols={2}>
  <Card title="Mid-conversation system messages" icon="message" href="https://platform.claude.com/docs/en/build-with-claude/mid-conversation-system-messages">
    The mechanism the mode reminders use, and how it interacts with prompt caching.
  </Card>

  <Card title="Effort" icon="gauge" href="https://platform.claude.com/docs/en/build-with-claude/effort">
    The effort levels the API accepts and how to choose one.
  </Card>

  <Card title="Tool use with Claude" icon="wrench" href="https://platform.claude.com/docs/en/agents-and-tools/tool-use/overview">
    Defining tools, handling tool calls, and tool results.
  </Card>

  <Card title="Bash tool" icon="terminal" href="https://platform.claude.com/docs/en/agents-and-tools/tool-use/bash-tool">
    The Anthropic-defined bash tool this example runs locally.
  </Card>
</CardGroup>