---
title: Cache diagnostics
url: https://platform.claude.com/docs/en/build-with-claude/cache-diagnostics
description: Diagnose unexpected prompt cache misses by comparing consecutive requests and identifying exactly where the prompt prefix diverged.
featureMetadata:
  status: stable
  zdr:
    eligibility: qualified
    note: Restrictions apply to [Covered Models](https://platform.claude.com/docs/en/manage-claude/api-and-data-retention#model-specific-data-retention-requirements). Your prompts and Claude's outputs are not stored. A fingerprint of cryptographic hashes and token-count estimates is retained briefly to allow comparison against the next request.
  supportedModels:
    - claude-fable-5-2
    - claude-mythos-5-2
    - claude-fable-5-1
    - claude-mythos-5-1
    - claude-fable-5
    - claude-mythos-5
    - claude-mythos-preview
    - claude-opus-5-6
    - claude-opus-5-5
    - claude-opus-5
    - claude-sonnet-5-6
    - claude-sonnet-5-5
    - claude-sonnet-5
    - claude-haiku-5-5
    - claude-haiku-4-5-20251001
    - claude-opus-4-8
    - claude-opus-4-7
    - claude-opus-4-6
    - claude-sonnet-4-6
    - claude-opus-4-5-20251101
  supportedPlatforms:
    Claude API: stable
    Claude Models on Google Cloud (Anthropic managed): stable
---

[Prompt caching](https://platform.claude.com/docs/en/build-with-claude/prompt-caching) cuts latency and cost significantly, but only when the beginning of your prompt is byte-for-byte identical to a recent request. A reordered tool, a timestamp interpolated into your system prompt, or an edit to an earlier message can silently invalidate the cache. Without cache diagnostics, the only signal is `usage.cache_read_input_tokens` dropping to zero, with no indication of what changed.

Cache diagnostics closes that gap. Pass the `id` of your previous response, and the API compares the two requests. It tells you where they diverged (the model, the system prompt, the tools, or the message history), so you can fix the root cause instead of guessing.

## How cache diagnostics works

For each request that includes the `diagnostics` object, the API stores a lightweight fingerprint keyed by the response `id`. It stores nothing for requests that omit the object. On your next request, include the previous response’s `id` as `diagnostics.previous_message_id`. The API rebuilds the fingerprint for the new request, compares it against the stored one, and attaches a `diagnostics` object to the response describing the first point of divergence.

The comparison is about request structure, independent of whether the cache actually hit. See [Reading diagnostics alongside usage](https://platform.claude.com/docs/en/build-with-claude/cache-diagnostics#reading-diagnostics-alongside-usage) for how to combine the `diagnostics` result with `usage.cache_read_input_tokens`.

Fingerprints contain only hashes and token-count estimates (never raw prompt content), are retained for a limited time, are scoped to your organization and workspace, and are not used for any other purpose.

## Basic usage

Include the `diagnostics` object on every turn. The object is the opt-in: the API stores a fingerprint only for requests that include it. On the first turn, pass `"previous_message_id": null` to opt in without a prior message to compare against. On subsequent turns, pass the `id` from the previous response.

<CodeGroup>
  ```bash cURL
  # Turn 1: establish the cache and opt in to diagnostics
  curl -sS --fail-with-body https://api.anthropic.com/v1/messages \
    -H "x-api-key: $ANTHROPIC_API_KEY" \
    -H "anthropic-version: 2026-10-21" \
    -H "content-type: application/json" \
    -d '{
      "model": "claude-opus-5-6",
      "max_tokens": 1024,
      "cache_control": {"type": "ephemeral"},
      "system": "You are an AI assistant analyzing a large document. <document>...</document>",
      "messages": [{"role": "user", "content": "Summarize section 1."}],
      "diagnostics": {"previous_message_id": null}
    }'

  # Turn 2: pass the id from the turn 1 response as previous_message_id, so the API can compare prefixes.
  # In the response, diagnostics: null means no divergence was found.
  curl -sS --fail-with-body https://api.anthropic.com/v1/messages \
    -H "x-api-key: $ANTHROPIC_API_KEY" \
    -H "anthropic-version: 2026-10-21" \
    -H "content-type: application/json" \
    -d '{
      "model": "claude-opus-5-6",
      "max_tokens": 1024,
      "cache_control": {"type": "ephemeral"},
      "system": "You are an AI assistant analyzing a large document. <document>...</document>",
      "messages": [
        {"role": "user", "content": "Summarize section 1."},
        {"role": "assistant", "content": "Section 1 covers..."},
        {"role": "user", "content": "Now summarize section 2."}
      ],
      "diagnostics": {"previous_message_id": "'"$message_id"'"}
    }'
  ```

  ```bash CLI
  # Turn 1: establish the cache and opt in to diagnostics
  ant beta:messages create <<'YAML'
  model: claude-opus-5-6
  max_tokens: 1024
  cache_control:
    type: ephemeral
  system: "You are an AI assistant analyzing a large document. <document>...</document>"
  messages:
    - role: user
      content: Summarize section 1.
  diagnostics:
    previous_message_id: null
  YAML

  # Turn 2: pass the id from the turn 1 response as previous_message_id
  ant beta:messages create <<YAML
  model: claude-opus-5-6
  max_tokens: 1024
  cache_control:
    type: ephemeral
  system: "You are an AI assistant analyzing a large document. <document>...</document>"
  messages:
    - role: user
      content: Summarize section 1.
    - role: assistant
      content: Section 1 covers...
    - role: user
      content: Now summarize section 2.
  diagnostics:
    previous_message_id: $message_id
  YAML
  ```

  ```python Python
  client = anthropic.Anthropic()

  SYSTEM = "You are an AI assistant analyzing a large document. <document>...</document>"

  # Turn 1: opt in with previous_message_id=None
  r1 = client.beta.messages.create(
      model="claude-opus-5-6",
      max_tokens=1024,
      cache_control={"type": "ephemeral"},
      system=SYSTEM,
      messages=[{"role": "user", "content": "Summarize section 1."}],
      diagnostics={"previous_message_id": None},
  )

  # Turn 2: reference the previous response id
  r2 = client.beta.messages.create(
      model="claude-opus-5-6",
      max_tokens=1024,
      cache_control={"type": "ephemeral"},
      system=SYSTEM,
      messages=[
          {"role": "user", "content": "Summarize section 1."},
          {"role": "assistant", "content": r1.content},
          {"role": "user", "content": "Now summarize section 2."},
      ],
      diagnostics={"previous_message_id": r1.id},
  )

  diagnostics = r2.diagnostics
  if diagnostics is None:
      print("No divergence detected.")
  elif diagnostics.cache_miss_reason is None:
      print("Comparison still pending.")
  else:
      print(f"cache_miss_reason: {diagnostics.cache_miss_reason.type}")
  ```

  ```typescript TypeScript
  const client = new Anthropic();

  const SYSTEM = "You are an AI assistant analyzing a large document. <document>...</document>";

  // Turn 1: opt in with previous_message_id: null
  const r1 = await client.beta.messages.create({
    model: "claude-opus-5-6",
    max_tokens: 1024,
    cache_control: { type: "ephemeral" },
    system: SYSTEM,
    messages: [{ role: "user", content: "Summarize section 1." }],
    diagnostics: { previous_message_id: null }
  });

  // Turn 2: reference the previous response id
  const r2 = await client.beta.messages.create({
    model: "claude-opus-5-6",
    max_tokens: 1024,
    cache_control: { type: "ephemeral" },
    system: SYSTEM,
    messages: [
      { role: "user", content: "Summarize section 1." },
      { role: "assistant", content: r1.content },
      { role: "user", content: "Now summarize section 2." }
    ],
    diagnostics: { previous_message_id: r1.id }
  });

  if (r2.diagnostics === null) {
    console.log("No divergence detected.");
  } else if (r2.diagnostics.cache_miss_reason === null) {
    console.log("Comparison still pending.");
  } else {
    console.log(`cache_miss_reason: ${r2.diagnostics.cache_miss_reason.type}`);
  }
  ```

  ```csharp C#
  using Anthropic.Models.Beta;
  using Anthropic.Models.Beta.Messages;
  using Messages = Anthropic.Models.Messages;

  AnthropicClient client = new();

  var system = "You are an AI assistant analyzing a large document. <document>...</document>";

  var r1 = await client.Beta.Messages.Create(
      new()
      {
          Model = Messages::Model.ClaudeOpus5_6,
          MaxTokens = 1024,
          CacheControl = new(),
          System = system,
          Messages = [new BetaUserMessageParam { Content = "Summarize section 1." }],
          Diagnostics = new() { PreviousMessageID = null },
      }
  );

  var r2 = await client.Beta.Messages.Create(
      new()
      {
          Model = Messages::Model.ClaudeOpus5_6,
          MaxTokens = 1024,
          CacheControl = new(),
          System = system,
          Messages =
          [
              new BetaUserMessageParam { Content = "Summarize section 1." },
              new BetaAssistantMessageParam
              {
                  Content = r1.Content.Select(block => new BetaContentBlockParam(block.Json)).ToList(),
              },
              new BetaUserMessageParam { Content = "Now summarize section 2." },
          ],
          Diagnostics = new() { PreviousMessageID = r1.ID },
      }
  );

  Console.WriteLine(r2.Diagnostics switch
  {
      null => "No divergence detected.",
      { CacheMissReason: null } => "Comparison still pending.",
      { CacheMissReason.Type: var type } => $"cache_miss_reason: {type.Raw()}",
  });
  ```

  ```go Go
  client := anthropic.NewClient()
  ctx := context.Background()

  system := []anthropic.BetaTextBlockParam{
  	{Text: "You are an AI assistant analyzing a large document. <document>...</document>"},
  }

  r1, err := client.Beta.Messages.New(ctx, anthropic.BetaMessageNewParams{
  	Model:        anthropic.ModelClaudeOpus5_6,
  	MaxTokens:    1024,
  	CacheControl: anthropic.BetaCacheControlEphemeralParam{},
  	System:       system,
  	Messages: []anthropic.BetaMessageParam{
  		anthropic.NewBetaUserMessage(anthropic.NewBetaTextBlock("Summarize section 1.")),
  	},
  	Diagnostics: anthropic.BetaDiagnosticsParam{
  		PreviousMessageID: param.Null[string](),
  	},
  })
  if err != nil {
  	panic(err)
  }

  r2, err := client.Beta.Messages.New(ctx, anthropic.BetaMessageNewParams{
  	Model:        anthropic.ModelClaudeOpus5_6,
  	MaxTokens:    1024,
  	CacheControl: anthropic.BetaCacheControlEphemeralParam{},
  	System:       system,
  	Messages: []anthropic.BetaMessageParam{
  		anthropic.NewBetaUserMessage(anthropic.NewBetaTextBlock("Summarize section 1.")),
  		r1.ToParam(),
  		anthropic.NewBetaUserMessage(anthropic.NewBetaTextBlock("Now summarize section 2.")),
  	},
  	Diagnostics: anthropic.BetaDiagnosticsParam{
  		PreviousMessageID: anthropic.String(r1.ID),
  	},
  })
  if err != nil {
  	panic(err)
  }

  switch {
  case !r2.JSON.Diagnostics.Valid():
  	fmt.Println("No divergence detected.")
  case !r2.Diagnostics.JSON.CacheMissReason.Valid():
  	fmt.Println("Comparison still pending.")
  default:
  	fmt.Printf("cache_miss_reason: %s\n", r2.Diagnostics.CacheMissReason.Type)
  }
  ```

  ```java Java
  import com.anthropic.models.beta.messages.BetaCacheControlEphemeral;
  import com.anthropic.models.beta.messages.BetaDiagnosticsParam;
  import com.anthropic.models.beta.messages.MessageCreateParams;
  import com.anthropic.models.messages.Model;

  void main() {
      var client = AnthropicOkHttpClient.fromEnv();

      var system = "You are an AI assistant analyzing a large document. <document>...</document>";

      var r1 = client.beta().messages().create(
          MessageCreateParams.builder()
              .model(Model.CLAUDE_OPUS_5_6)
              .maxTokens(1024)
              .cacheControl(BetaCacheControlEphemeral.builder().build())
              .system(system)
              .addUserMessage("Summarize section 1.")
              // Pass null on the first turn to opt in without a prior message to compare.
              .diagnostics(BetaDiagnosticsParam.builder().previousMessageId((String) null).build())
              .build()
      );

      var r2 = client.beta().messages().create(
          MessageCreateParams.builder()
              .model(Model.CLAUDE_OPUS_5_6)
              .maxTokens(1024)
              .cacheControl(BetaCacheControlEphemeral.builder().build())
              .system(system)
              .addUserMessage("Summarize section 1.")
              .addMessage(r1)
              .addUserMessage("Now summarize section 2.")
              .diagnostics(BetaDiagnosticsParam.builder().previousMessageId(r1.id()).build())
              .build()
      );

      if (r2.diagnostics().isEmpty()) {
          IO.println("No divergence detected.");
      } else if (r2.diagnostics().get().cacheMissReason().isEmpty()) {
          IO.println("Comparison still pending.");
      } else {
          var reason = r2.diagnostics().get().cacheMissReason().get();
          IO.println("cache_miss_reason: " + reason.type().asString());
      }
  }
  ```

  ```php PHP
  use Anthropic\Beta\Messages\BetaCacheControlEphemeral;
  use Anthropic\Beta\Messages\BetaDiagnosticsParam;
  use Anthropic\Messages\Model;

  $client = new Client();

  $system = 'You are an AI assistant analyzing a large document. <document>...</document>';

  $r1 = $client->beta->messages->create(
      model: Model::CLAUDE_OPUS_5_6,
      maxTokens: 1024,
      cacheControl: new BetaCacheControlEphemeral,
      system: $system,
      messages: [
          ['role' => 'user', 'content' => 'Summarize section 1.'],
      ],
      diagnostics: (new BetaDiagnosticsParam)->withPreviousMessageID(null),
  );

  $r2 = $client->beta->messages->create(
      model: Model::CLAUDE_OPUS_5_6,
      maxTokens: 1024,
      cacheControl: new BetaCacheControlEphemeral,
      system: $system,
      messages: [
          ['role' => 'user', 'content' => 'Summarize section 1.'],
          ['role' => 'assistant', 'content' => $r1->content],
          ['role' => 'user', 'content' => 'Now summarize section 2.'],
      ],
      diagnostics: (new BetaDiagnosticsParam)->withPreviousMessageID($r1->id),
  );

  echo match (true) {
      $r2->diagnostics === null => "No divergence detected.\n",
      $r2->diagnostics->cacheMissReason === null => "Comparison still pending.\n",
      default => "cache_miss_reason: {$r2->diagnostics->cacheMissReason->type}\n",
  };
  ```

  ```ruby Ruby
  client = Anthropic::Client.new

  SYSTEM = "You are an AI assistant analyzing a large document. <document>...</document>"

  r1 = client.beta.messages.create(
    model: Anthropic::Model::CLAUDE_OPUS_5_6,
    max_tokens: 1024,
    cache_control: {type: "ephemeral"},
    system_: SYSTEM,
    messages: [
      {role: "user", content: "Summarize section 1."}
    ],
    diagnostics: {previous_message_id: nil}
  )

  r2 = client.beta.messages.create(
    model: Anthropic::Model::CLAUDE_OPUS_5_6,
    max_tokens: 1024,
    cache_control: {type: "ephemeral"},
    system_: SYSTEM,
    messages: [
      {role: "user", content: "Summarize section 1."},
      {role: "assistant", content: r1.content},
      {role: "user", content: "Now summarize section 2."}
    ],
    diagnostics: {previous_message_id: r1.id}
  )

  case r2.diagnostics
  in nil
    puts "No divergence detected."
  in {cache_miss_reason: nil}
    puts "Comparison still pending."
  in {cache_miss_reason: {type:}}
    puts "cache_miss_reason: #{type}"
  end
  ```

  ```rust Rust
  use anthropic::{
      Client, Nullable,
      types::{
          beta::messages::{
              BetaCacheControl, BetaDiagnosticsParam, BetaMessageParam, MessageCreateParams,
          },
          messages::Model,
      },
  };

  #[tokio::main]
  async fn main() -> anthropic::Result<()> {
      let client = Client::from_env()?;

      let system = "You are an AI assistant analyzing a large document. <document>...</document>";

      // Turn 1: opt in with a previous_message_id of null
      let question = BetaMessageParam::user("Summarize section 1.");
      let params = MessageCreateParams::builder()
          .model(Model::ClaudeOpus5_6)
          .max_tokens(1024)
          .messages([question])
          .cache_control(BetaCacheControl::ephemeral())
          .system(system)
          .diagnostics(BetaDiagnosticsParam::new().previous_message_id(Nullable::Null))
          .build();
      let first = client.beta().messages().create(&params).await?;

      // Turn 2: reference the previous response id
      let params = params
          .diagnostics(BetaDiagnosticsParam::new().previous_message_id(&first.id))
          .add_message(first)
          .add_message(BetaMessageParam::user("Now summarize section 2."));
      let second = client.beta().messages().create(params).await?;

      match second.diagnostics {
          None => println!("No divergence detected."),
          Some(diagnostics) => match diagnostics.cache_miss_reason {
              None => println!("Comparison still pending."),
              Some(reason) => println!("cache_miss_reason: {}", reason.kind()),
          },
      }
      Ok(())
  }
  ```
</CodeGroup>

## Streaming

In streaming responses, `diagnostics` appears on the `message_start` event.

<CodeGroup>
  ```bash cURL
  # Turn 2: stream the response. diagnostics arrives on the message_start event;
  # a null value means no divergence was found.
  curl -sS --fail-with-body https://api.anthropic.com/v1/messages \
    -H "x-api-key: $ANTHROPIC_API_KEY" \
    -H "anthropic-version: 2026-10-21" \
    -H "content-type: application/json" \
    -d '{
      "model": "claude-opus-5-6",
      "max_tokens": 1024,
      "stream": true,
      "cache_control": {"type": "ephemeral"},
      "system": "You are an AI assistant analyzing a large document. <document>...</document>",
      "messages": [
        {"role": "user", "content": "Summarize section 1."},
        {"role": "assistant", "content": "Section 1 covers..."},
        {"role": "user", "content": "Now summarize section 2."}
      ],
      "diagnostics": {"previous_message_id": "'"$message_id"'"}
    }'
  ```

  ```bash CLI
  # Turn 2: stream. With --stream the CLI emits each SSE event as one JSON object.
  # diagnostics arrives on the message_start event.
  ant beta:messages create --stream <<YAML
  model: claude-opus-5-6
  max_tokens: 1024
  cache_control:
    type: ephemeral
  system: "You are an AI assistant analyzing a large document. <document>...</document>"
  messages:
    - role: user
      content: Summarize section 1.
    - role: assistant
      content: Section 1 covers...
    - role: user
      content: Now summarize section 2.
  diagnostics:
    previous_message_id: $message_id
  YAML
  ```

  ```python Python
  # Turn 2: stream, referencing the previous response id
  with client.beta.messages.stream(
      model="claude-opus-5-6",
      max_tokens=1024,
      cache_control={"type": "ephemeral"},
      system=SYSTEM,
      messages=[
          {"role": "user", "content": "Summarize section 1."},
          {"role": "assistant", "content": r1.content},
          {"role": "user", "content": "Now summarize section 2."},
      ],
      diagnostics={"previous_message_id": r1.id},
  ) as stream:
      for text in stream.text_stream:
          print(text, end="", flush=True)
      print()
      r2 = stream.get_final_message()

  diagnostics = r2.diagnostics
  if diagnostics is None:
      print("No divergence detected.")
  elif diagnostics.cache_miss_reason is None:
      print("Comparison still pending.")
  else:
      print(f"cache_miss_reason: {diagnostics.cache_miss_reason.type}")
  ```

  ```typescript TypeScript
  const stream = client.beta.messages.stream({
    model: "claude-opus-5-6",
    max_tokens: 1024,
    cache_control: { type: "ephemeral" },
    system: SYSTEM,
    messages: [
      { role: "user", content: "Summarize section 1." },
      { role: "assistant", content: r1.content },
      { role: "user", content: "Now summarize section 2." }
    ],
    diagnostics: { previous_message_id: r1.id }
  });

  for await (const event of stream) {
    if (event.type === "content_block_delta" && event.delta.type === "text_delta") {
      process.stdout.write(event.delta.text);
    }
  }
  process.stdout.write("\n");

  // diagnostics arrives on message_start and is carried through to the final message
  const r2 = await stream.finalMessage();

  if (r2.diagnostics === null) {
    console.log("No divergence detected.");
  } else if (r2.diagnostics.cache_miss_reason === null) {
    console.log("Comparison still pending.");
  } else {
    console.log(`cache_miss_reason: ${r2.diagnostics.cache_miss_reason.type}`);
  }
  ```

  ```csharp C#
  // Turn 2: stream, referencing the previous response id
  BetaDiagnostics? diagnostics = null;

  var stream = client.Beta.Messages.CreateStreaming(
      new()
      {
          Model = Messages::Model.ClaudeOpus5_6,
          MaxTokens = 1024,
          CacheControl = new(),
          System = system,
          Messages =
          [
              new BetaUserMessageParam { Content = "Summarize section 1." },
              new BetaAssistantMessageParam
              {
                  Content = r1.Content.Select(block => new BetaContentBlockParam(block.Json)).ToList(),
              },
              new BetaUserMessageParam { Content = "Now summarize section 2." },
          ],
          Diagnostics = new() { PreviousMessageID = r1.ID },
      }
  );

  await foreach (var streamEvent in stream)
  {
      if (streamEvent.TryPickStart(out var start))
      {
          // diagnostics arrives on the message_start event
          diagnostics = start.Message.Diagnostics;
      }
      else if (streamEvent.TryPickContentBlockDelta(out var delta) && delta.Delta.TryPickText(out var textDelta))
      {
          Console.Write(textDelta.Text);
      }
  }
  Console.WriteLine();

  Console.WriteLine(diagnostics switch
  {
      null => "No divergence detected.",
      { CacheMissReason: null } => "Comparison still pending.",
      { CacheMissReason.Type: var type } => $"cache_miss_reason: {type.Raw()}",
  });
  ```

  ```go Go
  // Turn 2: stream, referencing the previous response id
  stream := client.Beta.Messages.NewStreaming(ctx, anthropic.BetaMessageNewParams{
  	Model:        anthropic.ModelClaudeOpus5_6,
  	MaxTokens:    1024,
  	CacheControl: anthropic.BetaCacheControlEphemeralParam{},
  	System:       system,
  	Messages: []anthropic.BetaMessageParam{
  		anthropic.NewBetaUserMessage(anthropic.NewBetaTextBlock("Summarize section 1.")),
  		r1.ToParam(),
  		anthropic.NewBetaUserMessage(anthropic.NewBetaTextBlock("Now summarize section 2.")),
  	},
  	Diagnostics: anthropic.BetaDiagnosticsParam{
  		PreviousMessageID: anthropic.String(r1.ID),
  	},
  })
  defer stream.Close()

  // diagnostics arrives on message_start; Accumulate carries it into r2
  var r2 anthropic.BetaMessage
  for stream.Next() {
  	if err := r2.Accumulate(stream.Current()); err != nil {
  		panic(err)
  	}
  }
  if err := stream.Err(); err != nil {
  	panic(err)
  }

  switch {
  case !r2.JSON.Diagnostics.Valid():
  	fmt.Println("No divergence detected.")
  case !r2.Diagnostics.JSON.CacheMissReason.Valid():
  	fmt.Println("Comparison still pending.")
  default:
  	fmt.Printf("cache_miss_reason: %s\n", r2.Diagnostics.CacheMissReason.Type)
  }
  ```

  ```java Java
  // Turn 2: stream, referencing the previous response id
  var params = MessageCreateParams.builder()
      .model(Model.CLAUDE_OPUS_5_6)
      .maxTokens(1024)
      .cacheControl(BetaCacheControlEphemeral.builder().build())
      .system(system)
      .addUserMessage("Summarize section 1.")
      .addMessage(r1)
      .addUserMessage("Now summarize section 2.")
      .diagnostics(BetaDiagnosticsParam.builder().previousMessageId(r1.id()).build())
      .build();

  var accumulator = BetaMessageAccumulator.create();
  try (var streamResponse = client.beta().messages().createStreaming(params)) {
      streamResponse.stream()
          .peek(accumulator::accumulate)
          .flatMap(event -> event.contentBlockDelta().stream())
          .flatMap(deltaEvent -> deltaEvent.delta().text().stream())
          .forEach(textDelta -> IO.print(textDelta.text()));
      IO.println("");
  }

  // diagnostics arrives on message_start and is carried through to the accumulated message
  var diagnostics = accumulator.message().diagnostics();
  if (diagnostics.isEmpty()) {
      IO.println("No divergence detected.");
  } else if (diagnostics.get().cacheMissReason().isEmpty()) {
      IO.println("Comparison still pending.");
  } else {
      var reason = diagnostics.get().cacheMissReason().get();
      IO.println("cache_miss_reason: " + reason.type().asString());
  }
  ```

  ```php PHP
  // Turn 2: stream, referencing the previous response id
  $stream = $client->beta->messages->createStream(
      model: Model::CLAUDE_OPUS_5_6,
      maxTokens: 1024,
      cacheControl: new BetaCacheControlEphemeral,
      system: $system,
      messages: [
          ['role' => 'user', 'content' => 'Summarize section 1.'],
          ['role' => 'assistant', 'content' => $r1->content],
          ['role' => 'user', 'content' => 'Now summarize section 2.'],
      ],
      diagnostics: (new BetaDiagnosticsParam)->withPreviousMessageID($r1->id),
  );

  $diagnostics = null;
  foreach ($stream as $event) {
      switch (true) {
          case $event instanceof \Anthropic\Beta\Messages\BetaRawMessageStartEvent:
              // diagnostics arrives on the message_start event's embedded BetaMessage
              $diagnostics = $event->message->diagnostics;
              break;
          case $event instanceof \Anthropic\Beta\Messages\BetaRawContentBlockDeltaEvent:
              if ($event->delta instanceof \Anthropic\Beta\Messages\BetaTextDelta) {
                  echo $event->delta->text;
              }
              break;
      }
  }
  echo PHP_EOL;

  echo match (true) {
      $diagnostics === null => "No divergence detected.\n",
      $diagnostics->cacheMissReason === null => "Comparison still pending.\n",
      default => "cache_miss_reason: {$diagnostics->cacheMissReason->type}\n",
  };
  ```

  ```ruby Ruby
  # Turn 2: stream, referencing the previous response id
  stream = client.beta.messages.stream(
    model: Anthropic::Model::CLAUDE_OPUS_5_6,
    max_tokens: 1024,
    cache_control: {type: "ephemeral"},
    system_: SYSTEM,
    messages: [
      {role: "user", content: "Summarize section 1."},
      {role: "assistant", content: r1.content},
      {role: "user", content: "Now summarize section 2."}
    ],
    diagnostics: {previous_message_id: r1.id}
  )

  stream.each do |event|
    print(event.text) if event.is_a?(Anthropic::Streaming::TextEvent)
  end
  puts

  # diagnostics arrives on message_start and is retained on the accumulated message
  r2 = stream.accumulated_message

  case r2.diagnostics
  in nil
    puts "No divergence detected."
  in {cache_miss_reason: nil}
    puts "Comparison still pending."
  in {cache_miss_reason: {type:}}
    puts "cache_miss_reason: #{type}"
  end
  ```

  ```rust Rust
  // Turn 2: stream, referencing the previous response id
  let params = params
      .diagnostics(BetaDiagnosticsParam::new().previous_message_id(&first.id))
      .add_message(first)
      .add_message(BetaMessageParam::user("Now summarize section 2."));
  let call = client.beta().messages().create_stream(params);
  let mut stream = call.accumulate().await?;
  while let Some(event) = stream.try_next().await? {
      if let Some(text) = event.text_delta() {
          print!("{text}");
          stdout().flush()?;
      }
  }
  println!();
  let second = stream.final_message().await?;

  match second.diagnostics {
      None => println!("No divergence detected."),
      Some(diagnostics) => match diagnostics.cache_miss_reason {
          None => println!("Comparison still pending."),
          Some(reason) => println!("cache_miss_reason: {}", reason.kind()),
      },
  }
  ```
</CodeGroup>

The `message_start` event carries the full `diagnostics` field; see [Response format](https://platform.claude.com/docs/en/build-with-claude/cache-diagnostics#response-format) for the possible values.

## Threading diagnostics through a conversation loop

In a multi-turn conversation, carry the latest response `id` forward as `previous_message_id` on every turn. The first iteration passes `null` to opt in; each subsequent iteration passes the `id` from the previous response.

<CodeGroup exclude="shell:cURL, shell:CLI">
  <CodeGroupItem language="cURL">
    This workflow needs more logic than a single shell command. Use the Anthropic SDK to run the loop. Each turn sends the same HTTP request as in [Basic usage](https://platform.claude.com/docs/en/build-with-claude/cache-diagnostics#basic-usage).
  </CodeGroupItem>

  <CodeGroupItem language="CLI">
    This workflow needs more logic than a single shell command. Use the Anthropic SDK to run the loop. Each turn sends the same request as in [Basic usage](https://platform.claude.com/docs/en/build-with-claude/cache-diagnostics#basic-usage).
  </CodeGroupItem>

  ```python Python
  client = anthropic.Anthropic()

  SYSTEM = "You are an AI assistant analyzing a large document. <document>...</document>"

  messages = []
  prev_id = None

  for turn, user_message in enumerate(
      ["Summarize section 1.", "Now section 2.", "Now section 3."]
  ):
      messages.append({"role": "user", "content": user_message})

      response = client.beta.messages.create(
          model="claude-opus-5-6",
          max_tokens=1024,
          cache_control={"type": "ephemeral"},
          system=SYSTEM,
          messages=messages,
          diagnostics={"previous_message_id": prev_id},
      )

      if (
          response.diagnostics is not None
          and response.diagnostics.cache_miss_reason is not None
      ):
          print(
              f"Turn {turn + 1} cache_miss_reason: {response.diagnostics.cache_miss_reason.type}"
          )

      messages.append({"role": "assistant", "content": response.content})
      prev_id = response.id
  ```

  ```typescript TypeScript
  import type { BetaMessage, BetaMessageParam } from "@anthropic-ai/sdk/resources/beta";

  const client = new Anthropic();

  const SYSTEM = "You are an AI assistant analyzing a large document. <document>...</document>";

  const prompts = ["Summarize section 1.", "Now section 2.", "Now section 3."];

  const messages: BetaMessageParam[] = [];
  let prevId: string | null = null;

  for (const [turn, prompt] of prompts.entries()) {
    messages.push({ role: "user", content: prompt });

    const response: BetaMessage = await client.beta.messages.create({
      model: "claude-opus-5-6",
      max_tokens: 1024,
      cache_control: { type: "ephemeral" },
      system: SYSTEM,
      messages,
      diagnostics: { previous_message_id: prevId }
    });

    if (response.diagnostics?.cache_miss_reason) {
      console.log(
        `Turn ${turn + 1} cache_miss_reason: ${response.diagnostics.cache_miss_reason.type}`
      );
    }

    messages.push({ role: "assistant", content: response.content });
    prevId = response.id;
  }
  ```

  ```csharp C#
  using Anthropic.Models.Beta;
  using Anthropic.Models.Beta.Messages;
  using Messages = Anthropic.Models.Messages;

  AnthropicClient client = new();

  var system = "You are an AI assistant analyzing a large document. <document>...</document>";

  List<BetaMessageParam> messages = [];
  string? prevId = null;
  string[] prompts = ["Summarize section 1.", "Now section 2.", "Now section 3."];

  for (int turn = 0; turn < prompts.Length; turn++)
  {
      messages.Add(new BetaUserMessageParam { Content = prompts[turn] });

      var response = await client.Beta.Messages.Create(
          new()
          {
              Model = Messages::Model.ClaudeOpus5_6,
              MaxTokens = 1024,
              CacheControl = new(),
              System = system,
              Messages = messages,
              Diagnostics = new() { PreviousMessageID = prevId },
          }
      );

      if (response.Diagnostics?.CacheMissReason is { Type: var type })
      {
          Console.WriteLine($"Turn {turn + 1} cache_miss_reason: {type.Raw()}");
      }

      messages.Add(
          new BetaAssistantMessageParam
          {
              Content = response.Content.Select(block => new BetaContentBlockParam(block.Json)).ToList(),
          }
      );
      prevId = response.ID;
  }
  ```

  ```go Go
  client := anthropic.NewClient()
  ctx := context.Background()

  system := []anthropic.BetaTextBlockParam{
  	{Text: "You are an AI assistant analyzing a large document. <document>...</document>"},
  }

  prompts := []string{"Summarize section 1.", "Now section 2.", "Now section 3."}

  var messages []anthropic.BetaMessageParam
  prevID := param.Null[string]()

  for turn, prompt := range prompts {
  	messages = append(messages, anthropic.NewBetaUserMessage(anthropic.NewBetaTextBlock(prompt)))

  	response, err := client.Beta.Messages.New(ctx, anthropic.BetaMessageNewParams{
  		Model:        anthropic.ModelClaudeOpus5_6,
  		MaxTokens:    1024,
  		CacheControl: anthropic.BetaCacheControlEphemeralParam{},
  		System:       system,
  		Messages:     messages,
  		Diagnostics: anthropic.BetaDiagnosticsParam{
  			PreviousMessageID: prevID,
  		},
  	})
  	if err != nil {
  		panic(err)
  	}

  	if response.JSON.Diagnostics.Valid() && response.Diagnostics.JSON.CacheMissReason.Valid() {
  		fmt.Printf("Turn %d cache_miss_reason: %s\n", turn+1, response.Diagnostics.CacheMissReason.Type)
  	}

  	messages = append(messages, response.ToParam())
  	prevID = anthropic.String(response.ID)
  }
  ```

  ```java Java
  import com.anthropic.models.beta.messages.BetaCacheControlEphemeral;
  import com.anthropic.models.beta.messages.BetaDiagnosticsParam;
  import com.anthropic.models.beta.messages.BetaMessageParam;
  import com.anthropic.models.beta.messages.MessageCreateParams;
  import com.anthropic.models.messages.Model;

  void main() {
      var client = AnthropicOkHttpClient.fromEnv();

      var system = "You are an AI assistant analyzing a large document. <document>...</document>";
      var prompts = List.of("Summarize section 1.", "Now section 2.", "Now section 3.");

      var messages = new ArrayList<BetaMessageParam>();
      String prevId = null;

      for (var turn = 0; turn < prompts.size(); turn++) {
          messages.add(BetaMessageParam.ofUser(prompts.get(turn)));

          var response = client.beta().messages().create(
              MessageCreateParams.builder()
                  .model(Model.CLAUDE_OPUS_5_6)
                  .maxTokens(1024)
                  .cacheControl(BetaCacheControlEphemeral.builder().build())
                  .system(system)
                  .messages(messages)
                  .diagnostics(BetaDiagnosticsParam.builder().previousMessageId(prevId).build())
                  .build()
          );

          if (response.diagnostics().isPresent() && response.diagnostics().get().cacheMissReason().isPresent()) {
              var reason = response.diagnostics().get().cacheMissReason().get();
              IO.println("Turn " + (turn + 1) + " cache_miss_reason: " + reason.type().asString());
          }

          messages.add(response.toParam());
          prevId = response.id();
      }
  }
  ```

  ```php PHP
  use Anthropic\Beta\Messages\BetaCacheControlEphemeral;
  use Anthropic\Beta\Messages\BetaDiagnosticsParam;
  use Anthropic\Messages\Model;

  $client = new Client();

  $system = 'You are an AI assistant analyzing a large document. <document>...</document>';

  $messages = [];
  $prevId = null;

  foreach (['Summarize section 1.', 'Now section 2.', 'Now section 3.'] as $index => $userMsg) {
      $turn = $index + 1;
      $messages[] = ['role' => 'user', 'content' => $userMsg];

      $response = $client->beta->messages->create(
          model: Model::CLAUDE_OPUS_5_6,
          maxTokens: 1024,
          cacheControl: new BetaCacheControlEphemeral,
          system: $system,
          messages: $messages,
          diagnostics: (new BetaDiagnosticsParam)->withPreviousMessageID($prevId),
      );

      if ($response->diagnostics?->cacheMissReason !== null) {
          echo "Turn {$turn} cache_miss_reason: {$response->diagnostics->cacheMissReason->type}\n";
      }

      $messages[] = ['role' => 'assistant', 'content' => $response->content];
      $prevId = $response->id;
  }
  ```

  ```ruby Ruby
  client = Anthropic::Client.new

  SYSTEM = "You are an AI assistant analyzing a large document. <document>...</document>"

  messages = []
  prev_id = nil

  ["Summarize section 1.", "Now section 2.", "Now section 3."].each_with_index do |user_msg, turn|
    messages << {role: "user", content: user_msg}

    response = client.beta.messages.create(
      model: Anthropic::Model::CLAUDE_OPUS_5_6,
      max_tokens: 1024,
      cache_control: {type: "ephemeral"},
      system_: SYSTEM,
      messages: messages,
      diagnostics: {previous_message_id: prev_id}
    )

    if (reason = response.diagnostics&.cache_miss_reason)
      puts "Turn #{turn + 1} cache_miss_reason: #{reason.type}"
    end

    messages << {role: "assistant", content: response.content}
    prev_id = response.id
  end
  ```

  ```rust Rust
  use anthropic::{
      Client, Nullable,
      types::{
          beta::messages::{
              BetaCacheControl, BetaDiagnosticsParam, BetaMessageParam, MessageCreateParams,
          },
          messages::Model,
      },
  };

  #[tokio::main]
  async fn main() -> anthropic::Result<()> {
      let client = Client::from_env()?;

      let system = "You are an AI assistant analyzing a large document. <document>...</document>";
      let questions = ["Summarize section 1.", "Now section 2.", "Now section 3."];

      let mut params = MessageCreateParams::builder()
          .model(Model::ClaudeOpus5_6)
          .max_tokens(1024)
          .messages([])
          .cache_control(BetaCacheControl::ephemeral())
          .system(system)
          .build();
      let mut previous_id = Nullable::Null;

      for (turn, question) in (1..).zip(questions) {
          params = params
              .add_message(BetaMessageParam::user(question))
              .diagnostics(BetaDiagnosticsParam::new().previous_message_id(previous_id));
          let response = client.beta().messages().create(&params).await?;

          if let Some(diagnostics) = &response.diagnostics
              && let Some(reason) = &diagnostics.cache_miss_reason
          {
              println!("Turn {turn} cache_miss_reason: {}", reason.kind());
          }

          previous_id = Nullable::Some(response.id.clone());
          params = params.add_message(response);
      }
      Ok(())
  }
  ```
</CodeGroup>

## Response format

The `diagnostics` field on the response `Message` has three possible values:

| Value | Meaning |
| ----- | ----- |
| `null` | The request did not include the `diagnostics` object, `previous_message_id` was `null` (first turn, nothing to compare), or nothing diverged before the last breakpoint. |
| `{"cache_miss_reason": null}` | The comparison was still running when the response was serialized. This can occur when the response starts very quickly. Treat it as inconclusive and check the next turn. |
| `{"cache_miss_reason": {...}}` | A `cache_miss_reason` is attached. For `*_changed` types this identifies the first divergence point; `previous_message_not_found` and `unavailable` are cases where no comparison was produced. |

When `cache_miss_reason` is non-null, it looks like this:

```json
{
  "id": "msg_01Xyz...",
  "type": "message",
  "role": "assistant",
  "content": [{ "type": "text", "text": "..." }],
  "usage": {
    "input_tokens": 42,
    "cache_read_input_tokens": 0,
    "cache_creation_input_tokens": 41850,
    "output_tokens": 210
  },
  "diagnostics": {
    "cache_miss_reason": {
      "type": "system_changed",
      "cache_missed_input_tokens": 41850
    }
  }
}
```

## Cache miss reason types

`cache_miss_reason` is a discriminated union on `type`. The response reports the earliest divergence only, so fix it first; later ones might be hidden behind it.

| Type | What it means | What to change |
| ----- | ----- | ----- |
| `model_changed` | The `model` differs from the previous request (for example, a router, A/B test, or fallback selected a different model). The cache is per-model. | Hold the model constant within a cached conversation. |
| `system_changed` | The `system` parameter differs. Typically a timestamp, request ID, or other per-request value was interpolated into the system prompt. | Make the system prompt a byte-stable constant and put the changing value in the `user` message you’re about to send. |
| `tools_changed` | The `tools` array differs: tools were added, removed, or reordered between turns, or tool `input_schema` JSON was serialized non-deterministically. | Send the same tool list on every turn in a fixed order with deterministically serialized schemas (for example, sort keys). |
| `messages_changed` | The model, system, and tools all match, but an earlier entry in `messages` was altered, reordered, or removed rather than appended to. Typically conversation history was truncated or edited, or assistant turns and `tool_result` blocks were re-serialized differently on resend. | Treat the history as append-only; echo assistant `content` and tool results back verbatim. |
| `previous_message_not_found` | No stored fingerprint exists for the supplied `previous_message_id`. This is not evidence that your request changed. Typically the previous request did not include the `diagnostics` object, it came from a different workspace, or too much time has passed since it was sent. | Include the `diagnostics` object on every turn and keep consecutive turns close together in time. |
| `unavailable` | Diagnostic information was not available for this request. This includes the case where `model`, `system`, and `tools` match but another prompt-affecting request parameter (`tool_choice`, `thinking`, `context_management`, `output_config`, `output_format`, or the set of active `anthropic-beta` headers) differs, and very long conversations where the divergence is beyond the comparison horizon. Your request was processed normally. | Keep the prompt-affecting request parameters constant for the lifetime of a cached conversation. If persistent, apply the manual checks under [Troubleshooting common issues](https://platform.claude.com/docs/en/build-with-claude/prompt-caching#troubleshooting-common-issues) on the prompt caching page. |

<Note>
  The four `*_changed` types also carry a `cache_missed_input_tokens` integer: an estimate of how many input tokens fell after the divergence point, giving you a sense of how much cacheable prefix was lost. It is derived from byte lengths before tokenization, so treat it as a magnitude indicator rather than a billing number. It can differ from (and occasionally exceed) `usage.input_tokens`.
</Note>

## Reading diagnostics alongside usage

`diagnostics` tells you whether your request changed, and `usage.cache_read_input_tokens` tells you whether the cache hit. Combining them tells you where to look.

This matrix applies to turns where you passed a real `previous_message_id`. On the first turn (`previous_message_id: null`), `diagnostics` is always `null` and `cache_read_input_tokens` is normally zero because the cache is being written, not read; no troubleshooting is needed. The matrix also does not apply when `cache_miss_reason` is `null` (the comparison is still pending; check the next turn) or when its `type` is `previous_message_not_found` or `unavailable` (no comparison was produced).

| Diagnostics result | Cache read tokens | Interpretation |
| ----- | ----- | ----- |
| `null` | high | The cache hit. |
| `null` | low or zero | Your requests match, but there was no cache entry to read: it had expired, or the prompt is shorter than the [minimum cacheable length](https://platform.claude.com/docs/en/build-with-claude/prompt-caching#cache-limitations). |
| `cache_miss_reason` is a `*_changed` type | low or zero | The request changed; fix the cause indicated by `type`. |
| `cache_miss_reason` is a `*_changed` type | high | Rare. A change occurred late in the prompt but an earlier `cache_control` breakpoint still hit. Worth fixing, but low impact. |

## Limitations

* **Limited retention:** Fingerprints for `previous_message_id` lookup expire after a short period. Run diagnostic comparisons between closely spaced requests.

* **Same workspace:** The previous request must have run in the same organization and workspace. Otherwise, the result is `previous_message_not_found`. How you check that two requests share a workspace depends on the platform:

  * **Claude API:** Compare the `anthropic-workspace-id` [response header](https://platform.claude.com/docs/en/api/overview#response-headers) on the two responses.
  * **Claude Models on Google Cloud (Anthropic managed):** Compare the workspace ID in the two [request URLs](https://platform.claude.com/docs/en/build-with-claude/claude-models-on-google-cloud/anthropic-managed#making-requests).

* **Comparison horizon:** For very long conversations where the only change is deep in the message list, the response might be `unavailable` rather than a precise location.

* **Best-effort:** Diagnostics never blocks or fails your request. If diagnostic information is not available, the response returns `unavailable`, or `cache_miss_reason: null` when the comparison was still running.

## Data retention

Cache diagnostics is ZDR eligible (qualified). Anthropic does not store the raw text of your prompts or Claude’s outputs for this feature.

The API stores a fingerprint only for requests that include the `diagnostics` object. The fingerprint consists only of cryptographic hashes and token-count estimates, keyed by the response `id` and scoped to your organization and workspace. Fingerprints expire after a short period and are not used for any other purpose.

## See also

* [Prompt caching](https://platform.claude.com/docs/en/build-with-claude/prompt-caching)
* [Token counting](https://platform.claude.com/docs/en/build-with-claude/token-counting)

## Availability

Cache diagnostics are available on every model.

### API support

* **[Managed Agents](https://platform.claude.com/docs/en/managed-agents/overview)**: Not available.

#### Claude API, [Claude Models on Google Cloud (Anthropic managed)](https://platform.claude.com/docs/en/build-with-claude/claude-models-on-google-cloud/anthropic-managed)

| API | Status | Models |
| ----- | ----- | ----- |
| [Messages API](https://platform.claude.com/docs/en/build-with-claude/working-with-messages) | Available | [All models](https://platform.claude.com/docs/en/models/overview) |

### Data handling

[Data handling overview](https://platform.claude.com/docs/en/manage-claude/api-and-data-retention#feature-eligibility)

| Item | Zero data retention | HIPAA |
| ----- | ----- | ----- |
| Status | Eligible (qualified; restrictions apply to [Covered Models](https://platform.claude.com/docs/en/manage-claude/api-and-data-retention#model-specific-data-retention-requirements)) | Not eligible |
| Details | Your prompts and Claude’s outputs are not stored. A fingerprint of cryptographic hashes and token-count estimates is retained briefly to allow comparison against the next request. [Learn more](https://platform.claude.com/docs/en/build-with-claude/cache-diagnostics#data-retention) | — |

Applicable endpoints:

* `/v1/messages` with `diagnostics`