---
title: Context editing
url: https://platform.claude.com/docs/en/build-with-claude/context-editing
description: Automatically manage conversation context as it grows with context editing.
featureMetadata:
  status: beta
  betaHeader: context-management-2025-06-27
  zdr:
    eligibility: eligible
    note: Restrictions apply to [Covered Models](https://platform.claude.com/docs/en/manage-claude/api-and-data-retention#model-specific-data-retention-requirements). Context edits (tool use clearing and thinking clearing) are applied in real time.
  supportedModels:
    - claude-fable-5-2
    - claude-mythos-5-2
    - claude-fable-5-1
    - claude-mythos-5-1
    - claude-fable-5
    - claude-mythos-5
    - claude-mythos-preview
    - claude-opus-5-6
    - claude-opus-5-5
    - claude-opus-5
    - claude-sonnet-5-6
    - claude-sonnet-5-5
    - claude-sonnet-5
    - claude-haiku-5-5
    - claude-haiku-4-5-20251001
    - claude-opus-4-8
    - claude-opus-4-7
    - claude-opus-4-6
    - claude-sonnet-4-6
    - claude-opus-4-5-20251101
  supportedPlatforms:
    Claude API: beta
    Amazon Bedrock: beta
    Amazon Bedrock (bedrock-runtime): beta
    Claude Platform on AWS: beta
    Claude Models on Google Cloud (Anthropic managed): beta
    Claude Models on Google Cloud (Google managed): beta
    Microsoft Foundry: beta
---

## Overview

<Note>
  For most use cases, [server-side compaction](https://platform.claude.com/docs/en/build-with-claude/compaction) is the primary strategy for managing context in long-running conversations. The strategies on this page are useful for specific scenarios where you need more fine-grained control over what content is cleared.
</Note>

Context editing allows you to selectively clear specific content from conversation history as it grows. Beyond optimizing costs and staying within limits, this is about actively curating what Claude receives: context is a finite resource with diminishing returns, and irrelevant content degrades model focus. Context editing gives you fine-grained runtime control over that curation. For the broader principles behind context management, see [Effective context engineering](https://www.anthropic.com/engineering/effective-context-engineering-for-ai-agents). This page covers:

* **Tool result clearing:** Best for agentic workflows with heavy tool use where old tool results are no longer needed
* **Thinking block clearing:** For managing thinking blocks from earlier turns, with options to preserve recent thinking for context continuity
* **Client-side SDK compaction:** An SDK-based alternative for summary-based context management (server-side compaction is generally preferred)

| Approach | Where it runs | Strategies | How it works |
| ----- | ----- | ----- | ----- |
| **Server-side** | API | Tool result clearing (`clear_tool_uses_20250919`)<br />Thinking block clearing (`clear_thinking_20251015`) | Applied before the prompt reaches Claude. Clears specific content from conversation history. Each strategy can be configured independently. |
| **Client-side** | SDK | Compaction | Available in [TypeScript and Ruby SDKs](https://platform.claude.com/docs/en/cli-sdks-libraries/overview) when using [`tool_runner`](https://platform.claude.com/docs/en/agents-and-tools/tool-use/tool-runner). Generates a summary and replaces full conversation history. See [Client-side compaction](https://platform.claude.com/docs/en/build-with-claude/context-editing#client-side-compaction-sdk). |

## Server-side strategies

<Note>
  Context editing is in beta with support for tool result clearing and thinking block clearing. To enable it, use the beta header `context-management-2025-06-27` in your API requests.

  Share feedback on this feature through the [feedback form](https://forms.gle/YXC2EKGMhjN1c4L88).
</Note>

### Tool result clearing

The `clear_tool_uses_20250919` strategy clears tool results when conversation context grows beyond your configured threshold. This is particularly useful for agentic workflows with heavy tool use. Older tool results (such as file contents or search results) are no longer needed once Claude has processed them.

When activated, the API automatically clears the oldest tool results in chronological order. The API replaces each cleared result with placeholder text indicating to Claude that it was removed. By default, only tool results are cleared. You can optionally clear both tool results and tool calls (the tool use parameters) by setting `clear_tool_inputs` to `true`.

With [async tools](https://platform.claude.com/docs/en/agents-and-tools/tool-use/async-tools), you can answer a tool call with `status: "running"`. The strategy never clears such a call. It also never clears any of that call’s results even after the call has ended. The strategy doesn’t count such a call for `keep` or for a `trigger` in `tool_uses`, and the call’s tokens stay in the prompt.

### Thinking block clearing

The `clear_thinking_20251015` strategy manages `thinking` blocks from earlier assistant turns. This strategy gives you control over thinking preservation: you can choose to keep more thinking blocks to maintain reasoning continuity, or clear them more aggressively to save context space.

When a request doesn’t include the `clear_thinking_20251015` strategy, the default varies by model class.

| Model class | Keep all prior thinking | Keep thinking only for the turn in progress |
| ----- | ----- | ----- |
| Opus | Claude Opus 4.5 and later | Claude Opus 4.1 and earlier |
| Sonnet | Claude Sonnet 4.6 and later | Claude Sonnet 4.5 and earlier |
| Haiku | Claude Haiku 5.5 and later | Claude Haiku 4.5 and earlier |
| Fable and Mythos | All models | (none) |

Use this strategy to override the default. If your code runs across multiple model classes, include this strategy and set `keep` explicitly rather than relying on the per-model default.

An assistant conversation turn might include multiple content blocks (for example, when using tools) and multiple thinking blocks (for example, with [interleaved thinking](https://platform.claude.com/docs/en/build-with-claude/thinking/interleaved)).

### Context editing occurs server-side

The API edits the context before the prompt reaches Claude. Your application keeps the full, unmodified conversation history, and you don’t need to sync it with the edited version.

On [models with preserved thinking](https://platform.claude.com/docs/en/build-with-claude/preserved-thinking/prefix-checks#outcomes), server-side context management never invalidates thinking blocks. Client-side edits to earlier turns can [invalidate the thinking blocks](https://platform.claude.com/docs/en/build-with-claude/preserved-thinking/prefix-checks#prefix-check) in every later assistant turn.

### Context editing and prompt caching

Context editing’s interaction with [prompt caching](https://platform.claude.com/docs/en/build-with-claude/prompt-caching) varies by strategy:

* **Tool result clearing:** Invalidates cached prompt prefixes when content is cleared. To account for this, clear enough tokens to make the cache invalidation worthwhile. Use the `clear_at_least` parameter to ensure a minimum number of tokens is cleared each time. You’ll incur cache write costs each time content is cleared, but subsequent requests can reuse the newly cached prefix.

* **Thinking block clearing:** When thinking blocks are **kept** in context (not cleared), the prompt cache is preserved, allowing cache hits and reducing input token costs. When thinking blocks are **cleared**, the cache is invalidated at the point where clearing occurs. Configure the `keep` parameter based on whether you want to prioritize cache performance or context window availability.

## Supported models

Context editing is available on all supported Claude models.

## Tool result clearing usage

One way to enable tool result clearing is to specify only the strategy type. All other [configuration options](https://platform.claude.com/docs/en/build-with-claude/context-editing#configuration-options-for-tool-result-clearing) use their default values:

<CodeGroup>
  ```bash cURL
  curl https://api.anthropic.com/v1/messages \
    -H "x-api-key: $ANTHROPIC_API_KEY" \
    -H "anthropic-version: 2026-10-21" \
    -H "content-type: application/json" \
    -H "anthropic-beta: context-management-2025-06-27" \
    -d '{
      "model": "claude-opus-5-6",
      "max_tokens": 4096,
      "messages": [
        {
          "role": "user",
          "content": "Search for recent developments in AI"
        }
      ],
      "tools": [
        {
          "type": "web_search_20250305",
          "name": "web_search"
        }
      ],
      "context_management": {
        "edits": [
          {"type": "clear_tool_uses_20250919"}
        ]
      }
    }'
  ```

  ```bash CLI
  ant beta:messages create --beta context-management-2025-06-27 <<'YAML'
  model: claude-opus-5-6
  max_tokens: 4096
  messages:
    - role: user
      content: Search for recent developments in AI
  tools:
    - type: web_search_20250305
      name: web_search
  context_management:
    edits:
      - type: clear_tool_uses_20250919
  YAML
  ```

  ```python Python
  response = client.beta.messages.create(
      model="claude-opus-5-6",
      max_tokens=4096,
      messages=[{"role": "user", "content": "Search for recent developments in AI"}],
      tools=[{"type": "web_search_20250305", "name": "web_search"}],
      betas=["context-management-2025-06-27"],
      context_management={"edits": [{"type": "clear_tool_uses_20250919"}]},
  )
  ```

  ```typescript TypeScript
  const anthropic = new Anthropic({
    apiKey: process.env.ANTHROPIC_API_KEY
  });

  const response = await anthropic.beta.messages.create({
    model: "claude-opus-5-6",
    max_tokens: 4096,
    messages: [
      {
        role: "user",
        content: "Search for recent developments in AI"
      }
    ],
    tools: [
      {
        type: "web_search_20250305",
        name: "web_search"
      }
    ],
    context_management: {
      edits: [{ type: "clear_tool_uses_20250919" }]
    },
    betas: ["context-management-2025-06-27"]
  });
  ```

  ```csharp C#
  using Anthropic;
  using Anthropic.Models.Beta;
  using Anthropic.Models.Beta.Messages;
  using Messages = Anthropic.Models.Messages;

  AnthropicClient client = new();

  var parameters = new MessageCreateParams
  {
      Model = Messages::Model.ClaudeOpus5_6,
      MaxTokens = 4096,
      Messages = [new BetaUserMessageParam { Content = "Search for recent developments in AI" }],
      Tools = [
          new BetaWebSearchTool20250305()
      ],
      ContextManagement = new BetaContextManagementConfig
      {
          Edits = [new BetaClearToolUses20250919Edit()]
      },
      Betas = [AnthropicBeta.ContextManagement2025_06_27]
  };

  var response = await client.Beta.Messages.Create(parameters);
  Console.WriteLine(response);
  ```

  ```go Go
  client := anthropic.NewClient()

  response, err := client.Beta.Messages.New(context.TODO(), anthropic.BetaMessageNewParams{
  	Model:     anthropic.ModelClaudeOpus5_6,
  	MaxTokens: 4096,
  	Messages: []anthropic.BetaMessageParam{
  		anthropic.NewBetaUserMessage(anthropic.NewBetaTextBlock("Search for recent developments in AI")),
  	},
  	Tools: []anthropic.BetaToolUnionParam{
  		{OfWebSearchTool20250305: &anthropic.BetaWebSearchTool20250305Param{}},
  	},
  	ContextManagement: anthropic.BetaContextManagementConfigParam{
  		Edits: []anthropic.BetaContextManagementConfigEditUnionParam{
  			{OfClearToolUses20250919: &anthropic.BetaClearToolUses20250919EditParam{}},
  		},
  	},
  	Betas: []anthropic.AnthropicBeta{
  		anthropic.AnthropicBetaContextManagement2025_06_27,
  	},
  })
  if err != nil {
  	log.Fatal(err)
  }
  fmt.Println(response)
  ```

  ```java Java
  import com.anthropic.models.beta.messages.BetaWebSearchTool20250305;
  import com.anthropic.models.beta.messages.BetaContextManagementConfig;
  import com.anthropic.models.beta.messages.BetaClearToolUses20250919Edit;
  import com.anthropic.models.beta.AnthropicBeta;
  // ...
  void main() {
      AnthropicClient client = AnthropicOkHttpClient.fromEnv();

      MessageCreateParams params = MessageCreateParams.builder()
          .model(Model.CLAUDE_OPUS_5_6)
          .maxTokens(4096L)
          .addUserMessage("Search for recent developments in AI")
          .addTool(BetaWebSearchTool20250305.builder().build())
          .contextManagement(BetaContextManagementConfig.builder()
              .addEdit(BetaClearToolUses20250919Edit.builder().build())
              .build())
          .addBeta(AnthropicBeta.CONTEXT_MANAGEMENT_2025_06_27)
          .build();

      BetaMessage response = client.beta().messages().create(params);
      IO.println(response);
  }
  ```

  ```php PHP
  $client = new Client();

  $response = $client->beta->messages->create(
      maxTokens: 4096,
      messages: [
          ['role' => 'user', 'content' => 'Search for recent developments in AI']
      ],
      model: Model::CLAUDE_OPUS_5_6,
      betas: ['context-management-2025-06-27'],
      tools: [
          ['type' => 'web_search_20250305', 'name' => 'web_search']
      ],
      contextManagement: [
          'edits' => [
              ['type' => 'clear_tool_uses_20250919']
          ]
      ],
  );

  echo $response;
  ```

  ```ruby Ruby
  client = Anthropic::Client.new

  response = client.beta.messages.create(
    model: Anthropic::Model::CLAUDE_OPUS_5_6,
    max_tokens: 4096,
    messages: [
      { role: "user", content: "Search for recent developments in AI" }
    ],
    tools: [
      { type: "web_search_20250305", name: "web_search" }
    ],
    context_management: {
      edits: [
        { type: "clear_tool_uses_20250919" }
      ]
    },
    betas: ["context-management-2025-06-27"]
  )
  puts response
  ```

  ```rust Rust
  use anthropic::{
      Client,
      types::{
          beta::{
              AnthropicBeta,
              messages::{
                  BetaClearToolUses20250919Edit, BetaContextManagementConfig, BetaMessageParam,
                  BetaWebSearchTool20250305, MessageCreateParams,
              },
          },
          messages::Model,
      },
  };

  #[tokio::main]
  async fn main() -> anthropic::Result<()> {
      let client = Client::from_env()?;

      let edit = BetaClearToolUses20250919Edit::new();
      let question = BetaMessageParam::user("Search for recent developments in AI");
      let params = MessageCreateParams::builder()
          .model(Model::ClaudeOpus5_6)
          .max_tokens(4096)
          .messages([question])
          .add_tool(BetaWebSearchTool20250305::new())
          .add_beta(AnthropicBeta::ContextManagement2025_06_27)
          .context_management(BetaContextManagementConfig::new().add_edit(edit))
          .build();
      let response = client.beta().messages().create(params).await?;
      Ok(())
  }
  ```
</CodeGroup>

### Advanced configuration

You can customize the tool result clearing behavior with additional parameters:

<CodeGroup>
  ```bash cURL
  curl https://api.anthropic.com/v1/messages \
    -H "x-api-key: $ANTHROPIC_API_KEY" \
    -H "anthropic-version: 2026-10-21" \
    -H "content-type: application/json" \
    -H "anthropic-beta: context-management-2025-06-27" \
    -d '{
      "model": "claude-opus-5-6",
      "max_tokens": 4096,
      "messages": [
        {
          "role": "user",
          "content": "Create a simple command line calculator app using Python"
        }
      ],
      "tools": [
        {
          "type": "text_editor_20250728",
          "name": "str_replace_based_edit_tool",
          "max_characters": 10000
        },
        {
          "type": "web_search_20250305",
          "name": "web_search",
          "max_uses": 3
        }
      ],
      "context_management": {
        "edits": [
          {
            "type": "clear_tool_uses_20250919",
            "trigger": {
              "type": "input_tokens",
              "value": 30000
            },
            "keep": {
              "type": "tool_uses",
              "value": 3
            },
            "clear_at_least": {
              "type": "input_tokens",
              "value": 5000
            },
            "exclude_tools": ["web_search"]
          }
        ]
      }
    }'
  ```

  ```bash CLI
  ant beta:messages create --beta context-management-2025-06-27 <<'YAML'
  model: claude-opus-5-6
  max_tokens: 4096
  messages:
    - role: user
      content: Create a simple command line calculator app using Python
  tools:
    - type: text_editor_20250728
      name: str_replace_based_edit_tool
      max_characters: 10000
    - type: web_search_20250305
      name: web_search
      max_uses: 3
  context_management:
    edits:
      - type: clear_tool_uses_20250919
        trigger:
          type: input_tokens
          value: 30000
        keep:
          type: tool_uses
          value: 3
        clear_at_least:
          type: input_tokens
          value: 5000
        exclude_tools:
          - web_search
  YAML
  ```

  ```python Python
  response = client.beta.messages.create(
      model="claude-opus-5-6",
      max_tokens=4096,
      messages=[
          {
              "role": "user",
              "content": "Create a simple command line calculator app using Python",
          }
      ],
      tools=[
          {
              "type": "text_editor_20250728",
              "name": "str_replace_based_edit_tool",
              "max_characters": 10000,
          },
          {"type": "web_search_20250305", "name": "web_search", "max_uses": 3},
      ],
      betas=["context-management-2025-06-27"],
      context_management={
          "edits": [
              {
                  "type": "clear_tool_uses_20250919",
                  # Trigger clearing when threshold is exceeded
                  "trigger": {"type": "input_tokens", "value": 30000},
                  # Number of tool uses to keep after clearing
                  "keep": {"type": "tool_uses", "value": 3},
                  # Optional: Clear at least this many tokens
                  "clear_at_least": {"type": "input_tokens", "value": 5000},
                  # Exclude these tools from being cleared
                  "exclude_tools": ["web_search"],
              }
          ]
      },
  )
  ```

  ```typescript TypeScript
  const anthropic = new Anthropic({
    apiKey: process.env.ANTHROPIC_API_KEY
  });

  const response = await anthropic.beta.messages.create({
    model: "claude-opus-5-6",
    max_tokens: 4096,
    messages: [
      {
        role: "user",
        content: "Create a simple command line calculator app using Python"
      }
    ],
    tools: [
      {
        type: "text_editor_20250728",
        name: "str_replace_based_edit_tool",
        max_characters: 10000
      },
      {
        type: "web_search_20250305",
        name: "web_search",
        max_uses: 3
      }
    ],
    betas: ["context-management-2025-06-27"],
    context_management: {
      edits: [
        {
          type: "clear_tool_uses_20250919",
          // Trigger clearing when threshold is exceeded
          trigger: {
            type: "input_tokens",
            value: 30000
          },
          // Number of tool uses to keep after clearing
          keep: {
            type: "tool_uses",
            value: 3
          },
          // Optional: Clear at least this many tokens
          clear_at_least: {
            type: "input_tokens",
            value: 5000
          },
          // Exclude these tools from being cleared
          exclude_tools: ["web_search"]
        }
      ]
    }
  });
  ```

  ```csharp C#
  using Anthropic;
  using Anthropic.Models.Beta;
  using Anthropic.Models.Beta.Messages;
  using Messages = Anthropic.Models.Messages;

  AnthropicClient client = new();

  var parameters = new MessageCreateParams
  {
      Model = Messages::Model.ClaudeOpus5_6,
      MaxTokens = 4096,
      Messages = [
          new BetaUserMessageParam { Content = "Create a simple command line calculator app using Python" }
      ],
      Tools = [
          new BetaToolTextEditor20250728 { MaxCharacters = 10000 },
          new BetaWebSearchTool20250305 { MaxUses = 3 }
      ],
      Betas = [AnthropicBeta.ContextManagement2025_06_27],
      ContextManagement = new BetaContextManagementConfig
      {
          Edits = [
              new BetaClearToolUses20250919Edit
              {
                  Trigger = new BetaInputTokensTrigger(30000),
                  Keep = new BetaToolUsesKeep(3),
                  ClearAtLeast = new BetaInputTokensClearAtLeast(5000),
                  ExcludeTools = ["web_search"]
              }
          ]
      }
  };

  var response = await client.Beta.Messages.Create(parameters);
  Console.WriteLine(response);
  ```

  ```go Go
  client := anthropic.NewClient()

  response, err := client.Beta.Messages.New(context.TODO(), anthropic.BetaMessageNewParams{
  	Model:     anthropic.ModelClaudeOpus5_6,
  	MaxTokens: 4096,
  	Messages: []anthropic.BetaMessageParam{
  		anthropic.NewBetaUserMessage(anthropic.NewBetaTextBlock("Create a simple command line calculator app using Python")),
  	},
  	Tools: []anthropic.BetaToolUnionParam{
  		{OfTextEditor20250728: &anthropic.BetaToolTextEditor20250728Param{
  			MaxCharacters: anthropic.Int(10000),
  		}},
  		{OfWebSearchTool20250305: &anthropic.BetaWebSearchTool20250305Param{
  			MaxUses: anthropic.Int(3),
  		}},
  	},
  	Betas: []anthropic.AnthropicBeta{anthropic.AnthropicBetaContextManagement2025_06_27},
  	ContextManagement: anthropic.BetaContextManagementConfigParam{
  		Edits: []anthropic.BetaContextManagementConfigEditUnionParam{
  			{OfClearToolUses20250919: &anthropic.BetaClearToolUses20250919EditParam{
  				Trigger: anthropic.BetaClearToolUses20250919EditTriggerUnionParam{
  					OfInputTokens: &anthropic.BetaInputTokensTriggerParam{
  						Value: 30000,
  					},
  				},
  				Keep: anthropic.BetaToolUsesKeepParam{
  					Value: 3,
  				},
  				ClearAtLeast: anthropic.BetaInputTokensClearAtLeastParam{
  					Value: 5000,
  				},
  				ExcludeTools: []string{"web_search"},
  			}},
  		},
  	},
  })
  if err != nil {
  	log.Fatal(err)
  }
  fmt.Println(response)
  ```

  ```java Java
  import com.anthropic.models.beta.messages.BetaToolTextEditor20250728;
  import com.anthropic.models.beta.messages.BetaWebSearchTool20250305;
  import com.anthropic.models.beta.messages.BetaContextManagementConfig;
  import com.anthropic.models.beta.messages.BetaClearToolUses20250919Edit;
  import com.anthropic.models.beta.messages.BetaInputTokensTrigger;
  import com.anthropic.models.beta.messages.BetaInputTokensClearAtLeast;
  import com.anthropic.models.beta.messages.BetaToolUsesKeep;
  import com.anthropic.models.beta.AnthropicBeta;
  // ...
  void main() {
      AnthropicClient client = AnthropicOkHttpClient.fromEnv();

      MessageCreateParams params = MessageCreateParams.builder()
          .model(Model.CLAUDE_OPUS_5_6)
          .maxTokens(4096L)
          .addUserMessage("Create a simple command line calculator app using Python")
          .addTool(BetaToolTextEditor20250728.builder()
              .maxCharacters(10000L)
              .build())
          .addTool(BetaWebSearchTool20250305.builder()
              .maxUses(3L)
              .build())
          .addBeta(AnthropicBeta.CONTEXT_MANAGEMENT_2025_06_27)
          .contextManagement(BetaContextManagementConfig.builder()
              .addEdit(BetaClearToolUses20250919Edit.builder()
                  .trigger(BetaInputTokensTrigger.builder()
                      .value(30000L)
                      .build())
                  .keep(BetaToolUsesKeep.builder()
                      .value(3L)
                      .build())
                  .clearAtLeast(BetaInputTokensClearAtLeast.builder()
                      .value(5000L)
                      .build())
                  .addExcludeTool("web_search")
                  .build())
              .build())
          .build();

      BetaMessage response = client.beta().messages().create(params);
      IO.println(response);
  }
  ```

  ```php PHP
  $client = new Client();

  $response = $client->beta->messages->create(
      maxTokens: 4096,
      messages: [
          [
              'role' => 'user',
              'content' => 'Create a simple command line calculator app using Python'
          ]
      ],
      model: Model::CLAUDE_OPUS_5_6,
      betas: ['context-management-2025-06-27'],
      tools: [
          [
              'type' => 'text_editor_20250728',
              'name' => 'str_replace_based_edit_tool',
              'max_characters' => 10000
          ],
          [
              'type' => 'web_search_20250305',
              'name' => 'web_search',
              'max_uses' => 3
          ]
      ],
      contextManagement: [
          'edits' => [
              [
                  'type' => 'clear_tool_uses_20250919',
                  'trigger' => [
                      'type' => 'input_tokens',
                      'value' => 30000
                  ],
                  'keep' => [
                      'type' => 'tool_uses',
                      'value' => 3
                  ],
                  'clear_at_least' => [
                      'type' => 'input_tokens',
                      'value' => 5000
                  ],
                  'exclude_tools' => ['web_search']
              ]
          ]
      ],
  );

  echo $response;
  ```

  ```ruby Ruby
  client = Anthropic::Client.new

  response = client.beta.messages.create(
    model: Anthropic::Model::CLAUDE_OPUS_5_6,
    max_tokens: 4096,
    messages: [
      {
        role: "user",
        content: "Create a simple command line calculator app using Python"
      }
    ],
    tools: [
      {
        type: "text_editor_20250728",
        name: "str_replace_based_edit_tool",
        max_characters: 10000
      },
      {
        type: "web_search_20250305",
        name: "web_search",
        max_uses: 3
      }
    ],
    betas: ["context-management-2025-06-27"],
    context_management: {
      edits: [
        {
          type: "clear_tool_uses_20250919",
          trigger: {
            type: "input_tokens",
            value: 30000
          },
          keep: {
            type: "tool_uses",
            value: 3
          },
          clear_at_least: {
            type: "input_tokens",
            value: 5000
          },
          exclude_tools: ["web_search"]
        }
      ]
    }
  )
  puts response
  ```

  ```rust Rust
  use anthropic::{
      Client,
      types::{
          beta::{
              AnthropicBeta,
              messages::{
                  BetaClearToolUses20250919Edit, BetaContextManagementConfig,
                  BetaInputTokensClearAtLeast, BetaInputTokensTrigger, BetaMessageParam,
                  BetaToolTextEditor20250728, BetaToolUsesKeep, BetaWebSearchTool20250305,
                  MessageCreateParams,
              },
          },
          messages::Model,
      },
  };

  #[tokio::main]
  async fn main() -> anthropic::Result<()> {
      let client = Client::from_env()?;

      let edit = BetaClearToolUses20250919Edit::new()
          // Trigger clearing when threshold is exceeded
          .trigger(BetaInputTokensTrigger::new(30_000))
          // Number of tool uses to keep after clearing
          .keep(BetaToolUsesKeep::new(3))
          // Optional: Clear at least this many tokens
          .clear_at_least(BetaInputTokensClearAtLeast::new(5000))
          // Exclude these tools from being cleared
          .exclude_tools(["web_search"]);

      let question =
          BetaMessageParam::user("Create a simple command line calculator app using Python");
      let params = MessageCreateParams::builder()
          .model(Model::ClaudeOpus5_6)
          .max_tokens(4096)
          .messages([question])
          .add_tool(BetaToolTextEditor20250728::new().max_characters(10_000))
          .add_tool(BetaWebSearchTool20250305::new().max_uses(3))
          .add_beta(AnthropicBeta::ContextManagement2025_06_27)
          .context_management(BetaContextManagementConfig::new().add_edit(edit))
          .build();
      let response = client.beta().messages().create(params).await?;
      Ok(())
  }
  ```
</CodeGroup>

## Thinking block clearing usage

Use thinking block clearing to manage context and prompt caching in conversations that carry thinking blocks from earlier turns:

<CodeGroup>
  ```bash cURL
  curl https://api.anthropic.com/v1/messages \
    -H "x-api-key: $ANTHROPIC_API_KEY" \
    -H "anthropic-version: 2026-10-21" \
    -H "content-type: application/json" \
    -H "anthropic-beta: context-management-2025-06-27" \
    -d '{
      "model": "claude-opus-5-6",
      "max_tokens": 16000,
      "messages": [{"role": "user", "content": "Hello"}],
      "context_management": {
        "edits": [
          {
            "type": "clear_thinking_20251015",
            "keep": {
              "type": "thinking_turns",
              "value": 2
            }
          }
        ]
      }
    }'
  ```

  ```bash CLI
  ant beta:messages create --beta context-management-2025-06-27 <<'YAML'
  model: claude-opus-5-6
  max_tokens: 16000
  messages:
    - role: user
      content: Hello
  context_management:
    edits:
      - type: clear_thinking_20251015
        keep:
          type: thinking_turns
          value: 2
  YAML
  ```

  ```python Python
  response = client.beta.messages.create(
      model="claude-opus-5-6",
      max_tokens=16000,
      messages=[{"role": "user", "content": "Hello"}],
      betas=["context-management-2025-06-27"],
      context_management={
          "edits": [
              {
                  "type": "clear_thinking_20251015",
                  "keep": {"type": "thinking_turns", "value": 2},
              }
          ]
      },
  )
  ```

  ```typescript TypeScript
  const anthropic = new Anthropic({
    apiKey: process.env.ANTHROPIC_API_KEY
  });

  const response = await anthropic.beta.messages.create({
    model: "claude-opus-5-6",
    max_tokens: 16000,
    messages: [{ role: "user", content: "Hello" }],
    betas: ["context-management-2025-06-27"],
    context_management: {
      edits: [
        {
          type: "clear_thinking_20251015",
          keep: {
            type: "thinking_turns",
            value: 2
          }
        }
      ]
    }
  });
  ```

  ```csharp C#
  using Anthropic;
  using Anthropic.Models.Beta;
  using Anthropic.Models.Beta.Messages;
  using Messages = Anthropic.Models.Messages;

  AnthropicClient client = new();

  var parameters = new MessageCreateParams
  {
      Model = Messages::Model.ClaudeOpus5_6,
      MaxTokens = 16000,
      Messages = [new BetaUserMessageParam { Content = "Hello" }],
      Betas = [AnthropicBeta.ContextManagement2025_06_27],
      ContextManagement = new BetaContextManagementConfig
      {
          Edits = [
              new BetaClearThinking20251015Edit
              {
                  Keep = new BetaThinkingTurns(2)
              }
          ]
      }
  };

  var response = await client.Beta.Messages.Create(parameters);
  Console.WriteLine(response);
  ```

  ```go Go
  client := anthropic.NewClient()

  response, err := client.Beta.Messages.New(context.TODO(), anthropic.BetaMessageNewParams{
  	Model:     anthropic.ModelClaudeOpus5_6,
  	MaxTokens: 16000,
  	Messages: []anthropic.BetaMessageParam{
  		anthropic.NewBetaUserMessage(anthropic.NewBetaTextBlock("Hello")),
  	},
  	Betas: []anthropic.AnthropicBeta{anthropic.AnthropicBetaContextManagement2025_06_27},
  	ContextManagement: anthropic.BetaContextManagementConfigParam{
  		Edits: []anthropic.BetaContextManagementConfigEditUnionParam{
  			{OfClearThinking20251015: &anthropic.BetaClearThinking20251015EditParam{
  				Keep: anthropic.BetaClearThinking20251015EditKeepUnionParam{
  					OfThinkingTurns: &anthropic.BetaThinkingTurnsParam{
  						Value: 2,
  					},
  				},
  			}},
  		},
  	},
  })
  if err != nil {
  	log.Fatal(err)
  }
  fmt.Println(response)
  ```

  ```java Java
  import com.anthropic.models.beta.messages.BetaContextManagementConfig;
  import com.anthropic.models.beta.messages.BetaClearThinking20251015Edit;
  import com.anthropic.models.beta.messages.BetaThinkingTurns;
  import com.anthropic.models.beta.AnthropicBeta;
  // ...
  void main() {
      AnthropicClient client = AnthropicOkHttpClient.fromEnv();

      MessageCreateParams params = MessageCreateParams.builder()
          .model(Model.CLAUDE_OPUS_5_6)
          .maxTokens(16000L)
          .addUserMessage("Hello")
          .addBeta(AnthropicBeta.CONTEXT_MANAGEMENT_2025_06_27)
          .contextManagement(BetaContextManagementConfig.builder()
              .addEdit(BetaClearThinking20251015Edit.builder()
                  .keep(BetaThinkingTurns.builder()
                      .value(2L)
                      .build())
                  .build())
              .build())
          .build();

      BetaMessage response = client.beta().messages().create(params);
      IO.println(response);
  }
  ```

  ```php PHP
  $client = new Client();

  $response = $client->beta->messages->create(
      maxTokens: 16000,
      messages: [
          ['role' => 'user', 'content' => 'Hello']
      ],
      model: Model::CLAUDE_OPUS_5_6,
      betas: ['context-management-2025-06-27'],
      contextManagement: [
          'edits' => [
              [
                  'type' => 'clear_thinking_20251015',
                  'keep' => [
                      'type' => 'thinking_turns',
                      'value' => 2
                  ]
              ]
          ]
      ],
  );

  echo $response;
  ```

  ```ruby Ruby
  client = Anthropic::Client.new

  response = client.beta.messages.create(
    model: Anthropic::Model::CLAUDE_OPUS_5_6,
    max_tokens: 16000,
    messages: [{ role: "user", content: "Hello" }],
    betas: ["context-management-2025-06-27"],
    context_management: {
      edits: [
        {
          type: "clear_thinking_20251015",
          keep: {
            type: "thinking_turns",
            value: 2
          }
        }
      ]
    }
  )
  puts response
  ```

  ```rust Rust
  use anthropic::{
      Client,
      types::{
          beta::{
              AnthropicBeta,
              messages::{
                  BetaClearThinking20251015Edit, BetaContextManagementConfig, BetaMessageParam,
                  BetaThinkingTurns, MessageCreateParams,
              },
          },
          messages::Model,
      },
  };

  #[tokio::main]
  async fn main() -> anthropic::Result<()> {
      let client = Client::from_env()?;

      let edit = BetaClearThinking20251015Edit::new().keep(BetaThinkingTurns::new(2));
      let question = BetaMessageParam::user("Hello");
      let params = MessageCreateParams::builder()
          .model(Model::ClaudeOpus5_6)
          .max_tokens(16_000)
          .messages([question])
          .add_beta(AnthropicBeta::ContextManagement2025_06_27)
          .context_management(BetaContextManagementConfig::new().add_edit(edit))
          .build();
      let response = client.beta().messages().create(params).await?;
      Ok(())
  }
  ```
</CodeGroup>

### Configuration options for thinking block clearing

The `clear_thinking_20251015` strategy supports the following configuration:

| Configuration option | Default | Description |
| ----- | ----- | ----- |
| `keep` | `{type: "thinking_turns", value: 1}` | Defines how many recent assistant turns keep their thinking blocks. Use `{type: "thinking_turns", value: N}` where N must be > 0 to keep the last N turns, or `"all"` to keep all thinking blocks. |

A request that includes this strategy without `keep` gets `{type: "thinking_turns", value: 1}` on every model, including models whose [per-model default](https://platform.claude.com/docs/en/build-with-claude/context-editing#thinking-block-clearing) keeps all thinking. A request without this strategy gets the per-model default.

N counts the assistant turn in progress and turns without thinking blocks. A user message that contains only `tool_result` blocks continues the turn in progress. Any other user message starts a new turn. When a request ends with a message that starts a new turn, a value of 1 clears the thinking from every earlier assistant turn.

**Example configurations:**

Keep thinking blocks from the last 3 assistant turns, counting the turn in progress:

<CodeGroup>
  ```bash cURL
  curl https://api.anthropic.com/v1/messages \
    -H "x-api-key: $ANTHROPIC_API_KEY" \
    -H "anthropic-version: 2026-10-21" \
    -H "content-type: application/json" \
    -H "anthropic-beta: context-management-2025-06-27" \
    -d '{
      "model": "claude-opus-5-6",
      "max_tokens": 16000,
      "messages": [{"role": "user", "content": "Hello"}],
      "context_management": {
        "edits": [
          {
            "type": "clear_thinking_20251015",
            "keep": {
              "type": "thinking_turns",
              "value": 3
            }
          }
        ]
      }
    }'
  ```

  ```bash CLI
  ant beta:messages create --beta context-management-2025-06-27 <<'YAML'
  model: claude-opus-5-6
  max_tokens: 16000
  messages:
    - role: user
      content: Hello
  context_management:
    edits:
      - type: clear_thinking_20251015
        keep:
          type: thinking_turns
          value: 3
  YAML
  ```

  ```python Python
  response = client.beta.messages.create(
      model="claude-opus-5-6",
      max_tokens=16000,
      messages=[{"role": "user", "content": "Hello"}],
      betas=["context-management-2025-06-27"],
      context_management={
          "edits": [
              {
                  "type": "clear_thinking_20251015",
                  "keep": {"type": "thinking_turns", "value": 3},
              }
          ]
      },
  )
  ```

  ```typescript TypeScript
  const anthropic = new Anthropic({
    apiKey: process.env.ANTHROPIC_API_KEY
  });

  const response = await anthropic.beta.messages.create({
    model: "claude-opus-5-6",
    max_tokens: 16000,
    messages: [{ role: "user", content: "Hello" }],
    betas: ["context-management-2025-06-27"],
    context_management: {
      edits: [
        {
          type: "clear_thinking_20251015",
          keep: {
            type: "thinking_turns",
            value: 3
          }
        }
      ]
    }
  });
  ```

  ```csharp C#
  using Anthropic;
  using Anthropic.Models.Beta;
  using Anthropic.Models.Beta.Messages;
  using Messages = Anthropic.Models.Messages;

  AnthropicClient client = new();

  var parameters = new MessageCreateParams
  {
      Model = Messages::Model.ClaudeOpus5_6,
      MaxTokens = 16000,
      Messages = [new BetaUserMessageParam { Content = "Hello" }],
      Betas = [AnthropicBeta.ContextManagement2025_06_27],
      ContextManagement = new BetaContextManagementConfig
      {
          Edits = [
              new BetaClearThinking20251015Edit
              {
                  Keep = new BetaThinkingTurns(3)
              }
          ]
      }
  };

  var response = await client.Beta.Messages.Create(parameters);
  Console.WriteLine(response);
  ```

  ```go Go
  client := anthropic.NewClient()

  response, err := client.Beta.Messages.New(context.TODO(), anthropic.BetaMessageNewParams{
  	Model:     anthropic.ModelClaudeOpus5_6,
  	MaxTokens: 16000,
  	Messages: []anthropic.BetaMessageParam{
  		anthropic.NewBetaUserMessage(anthropic.NewBetaTextBlock("Hello")),
  	},
  	Betas: []anthropic.AnthropicBeta{anthropic.AnthropicBetaContextManagement2025_06_27},
  	ContextManagement: anthropic.BetaContextManagementConfigParam{
  		Edits: []anthropic.BetaContextManagementConfigEditUnionParam{
  			{OfClearThinking20251015: &anthropic.BetaClearThinking20251015EditParam{
  				Keep: anthropic.BetaClearThinking20251015EditKeepUnionParam{
  					OfThinkingTurns: &anthropic.BetaThinkingTurnsParam{
  						Value: 3,
  					},
  				},
  			}},
  		},
  	},
  })
  if err != nil {
  	log.Fatal(err)
  }
  fmt.Println(response)
  ```

  ```java Java
  AnthropicClient client = AnthropicOkHttpClient.fromEnv();

  MessageCreateParams params = MessageCreateParams.builder()
      .model(Model.CLAUDE_OPUS_5_6)
      .maxTokens(16000L)
      .addUserMessage("Hello")
      .addBeta(AnthropicBeta.CONTEXT_MANAGEMENT_2025_06_27)
      .contextManagement(BetaContextManagementConfig.builder()
          .addEdit(BetaClearThinking20251015Edit.builder()
              .keep(BetaThinkingTurns.builder()
                  .value(3L)
                  .build())
              .build())
          .build())
      .build();

  BetaMessage response = client.beta().messages().create(params);
  IO.println(response);
  ```

  ```php PHP
  $client = new Client();

  $response = $client->beta->messages->create(
      maxTokens: 16000,
      messages: [
          ['role' => 'user', 'content' => 'Hello']
      ],
      model: Model::CLAUDE_OPUS_5_6,
      betas: ['context-management-2025-06-27'],
      contextManagement: [
          'edits' => [
              [
                  'type' => 'clear_thinking_20251015',
                  'keep' => [
                      'type' => 'thinking_turns',
                      'value' => 3
                  ]
              ]
          ]
      ],
  );

  echo $response;
  ```

  ```ruby Ruby
  client = Anthropic::Client.new

  response = client.beta.messages.create(
    model: Anthropic::Model::CLAUDE_OPUS_5_6,
    max_tokens: 16000,
    messages: [{ role: "user", content: "Hello" }],
    betas: ["context-management-2025-06-27"],
    context_management: {
      edits: [
        {
          type: "clear_thinking_20251015",
          keep: {
            type: "thinking_turns",
            value: 3
          }
        }
      ]
    }
  )
  puts response
  ```

  ```rust Rust
  use anthropic::{
      Client,
      types::{
          beta::{
              AnthropicBeta,
              messages::{
                  BetaClearThinking20251015Edit, BetaContextManagementConfig, BetaMessageParam,
                  BetaThinkingTurns, MessageCreateParams,
              },
          },
          messages::Model,
      },
  };

  #[tokio::main]
  async fn main() -> anthropic::Result<()> {
      let client = Client::from_env()?;

      let edit = BetaClearThinking20251015Edit::new().keep(BetaThinkingTurns::new(3));
      let question = BetaMessageParam::user("Hello");
      let params = MessageCreateParams::builder()
          .model(Model::ClaudeOpus5_6)
          .max_tokens(16_000)
          .messages([question])
          .add_beta(AnthropicBeta::ContextManagement2025_06_27)
          .context_management(BetaContextManagementConfig::new().add_edit(edit))
          .build();
      let response = client.beta().messages().create(params).await?;
      Ok(())
  }
  ```
</CodeGroup>

Keep all thinking blocks (maximizes cache hits):

<CodeGroup>
  ```bash cURL
  curl https://api.anthropic.com/v1/messages \
    -H "x-api-key: $ANTHROPIC_API_KEY" \
    -H "anthropic-version: 2026-10-21" \
    -H "content-type: application/json" \
    -H "anthropic-beta: context-management-2025-06-27" \
    -d '{
      "model": "claude-opus-5-6",
      "max_tokens": 16000,
      "messages": [{"role": "user", "content": "Hello"}],
      "context_management": {
        "edits": [
          {
            "type": "clear_thinking_20251015",
            "keep": "all"
          }
        ]
      }
    }'
  ```

  ```bash CLI
  ant beta:messages create --beta context-management-2025-06-27 <<'YAML'
  model: claude-opus-5-6
  max_tokens: 16000
  messages:
    - role: user
      content: Hello
  context_management:
    edits:
      - type: clear_thinking_20251015
        keep: all
  YAML
  ```

  ```python Python
  response = client.beta.messages.create(
      model="claude-opus-5-6",
      max_tokens=16000,
      messages=[{"role": "user", "content": "Hello"}],
      betas=["context-management-2025-06-27"],
      context_management={
          "edits": [
              {
                  "type": "clear_thinking_20251015",
                  "keep": "all",
              }
          ]
      },
  )
  ```

  ```typescript TypeScript
  const anthropic = new Anthropic({
    apiKey: process.env.ANTHROPIC_API_KEY
  });

  const response = await anthropic.beta.messages.create({
    model: "claude-opus-5-6",
    max_tokens: 16000,
    messages: [{ role: "user", content: "Hello" }],
    betas: ["context-management-2025-06-27"],
    context_management: {
      edits: [
        {
          type: "clear_thinking_20251015",
          keep: "all"
        }
      ]
    }
  });
  ```

  ```csharp C#
  using Anthropic;
  using Anthropic.Models.Beta;
  using Anthropic.Models.Beta.Messages;
  using Messages = Anthropic.Models.Messages;

  AnthropicClient client = new();

  var parameters = new MessageCreateParams
  {
      Model = Messages::Model.ClaudeOpus5_6,
      MaxTokens = 16000,
      Messages = [new BetaUserMessageParam { Content = "Hello" }],
      Betas = [AnthropicBeta.ContextManagement2025_06_27],
      ContextManagement = new BetaContextManagementConfig
      {
          Edits = [
              new BetaClearThinking20251015Edit
              {
                  Keep = new All()
              }
          ]
      }
  };

  var response = await client.Beta.Messages.Create(parameters);
  Console.WriteLine(response);
  ```

  ```go Go
  client := anthropic.NewClient()

  response, err := client.Beta.Messages.New(context.TODO(), anthropic.BetaMessageNewParams{
  	Model:     anthropic.ModelClaudeOpus5_6,
  	MaxTokens: 16000,
  	Messages: []anthropic.BetaMessageParam{
  		anthropic.NewBetaUserMessage(anthropic.NewBetaTextBlock("Hello")),
  	},
  	Betas: []anthropic.AnthropicBeta{anthropic.AnthropicBetaContextManagement2025_06_27},
  	ContextManagement: anthropic.BetaContextManagementConfigParam{
  		Edits: []anthropic.BetaContextManagementConfigEditUnionParam{
  			{OfClearThinking20251015: &anthropic.BetaClearThinking20251015EditParam{
  				Keep: anthropic.BetaClearThinking20251015EditKeepUnionParam{
  					OfAll: constant.ValueOf[constant.All](),
  				},
  			}},
  		},
  	},
  })
  if err != nil {
  	log.Fatal(err)
  }
  fmt.Println(response)
  ```

  ```java Java
  AnthropicClient client = AnthropicOkHttpClient.fromEnv();

  MessageCreateParams params = MessageCreateParams.builder()
      .model(Model.CLAUDE_OPUS_5_6)
      .maxTokens(16000L)
      .addUserMessage("Hello")
      .addBeta(AnthropicBeta.CONTEXT_MANAGEMENT_2025_06_27)
      .contextManagement(BetaContextManagementConfig.builder()
          .addEdit(BetaClearThinking20251015Edit.builder()
              .keepAll()
              .build())
          .build())
      .build();

  BetaMessage response = client.beta().messages().create(params);
  IO.println(response);
  ```

  ```php PHP
  $client = new Client();

  $response = $client->beta->messages->create(
      maxTokens: 16000,
      messages: [
          ['role' => 'user', 'content' => 'Hello']
      ],
      model: Model::CLAUDE_OPUS_5_6,
      betas: ['context-management-2025-06-27'],
      contextManagement: [
          'edits' => [
              [
                  'type' => 'clear_thinking_20251015',
                  'keep' => 'all'
              ]
          ]
      ],
  );

  echo $response;
  ```

  ```ruby Ruby
  client = Anthropic::Client.new

  response = client.beta.messages.create(
    model: Anthropic::Model::CLAUDE_OPUS_5_6,
    max_tokens: 16000,
    messages: [{ role: "user", content: "Hello" }],
    betas: ["context-management-2025-06-27"],
    context_management: {
      edits: [
        {
          type: "clear_thinking_20251015",
          keep: "all"
        }
      ]
    }
  )
  puts response
  ```

  ```rust Rust
  use anthropic::{
      Client,
      types::{
          beta::{
              AnthropicBeta,
              messages::{
                  BetaClearThinking20251015Edit, BetaClearThinking20251015EditKeep,
                  BetaContextManagementConfig, BetaMessageParam, MessageCreateParams,
              },
          },
          messages::Model,
      },
  };

  #[tokio::main]
  async fn main() -> anthropic::Result<()> {
      let client = Client::from_env()?;

      let edit = BetaClearThinking20251015Edit::new().keep(BetaClearThinking20251015EditKeep::All);
      let question = BetaMessageParam::user("Hello");
      let params = MessageCreateParams::builder()
          .model(Model::ClaudeOpus5_6)
          .max_tokens(16_000)
          .messages([question])
          .add_beta(AnthropicBeta::ContextManagement2025_06_27)
          .context_management(BetaContextManagementConfig::new().add_edit(edit))
          .build();
      let response = client.beta().messages().create(params).await?;
      Ok(())
  }
  ```
</CodeGroup>

### Combining strategies

You can use both thinking block clearing and tool result clearing together:

<Note>
  When using multiple strategies, you must list the `clear_thinking_20251015` strategy first in the `edits` array.
</Note>

<CodeGroup>
  ```bash cURL
  curl https://api.anthropic.com/v1/messages \
    -H "x-api-key: $ANTHROPIC_API_KEY" \
    -H "anthropic-version: 2026-10-21" \
    -H "content-type: application/json" \
    -H "anthropic-beta: context-management-2025-06-27" \
    -d '{
      "model": "claude-opus-5-6",
      "max_tokens": 16000,
      "messages": [
        {
          "role": "user",
          "content": "Search for the latest developments in quantum error correction and summarize the key breakthroughs."
        }
      ],
      "tools": [
        {
          "type": "web_search_20250305",
          "name": "web_search",
          "max_uses": 5
        }
      ],
      "context_management": {
        "edits": [
          {
            "type": "clear_thinking_20251015",
            "keep": {
              "type": "thinking_turns",
              "value": 2
            }
          },
          {
            "type": "clear_tool_uses_20250919",
            "trigger": {
              "type": "input_tokens",
              "value": 50000
            },
            "keep": {
              "type": "tool_uses",
              "value": 5
            }
          }
        ]
      }
    }'
  ```

  ```bash CLI
  ant beta:messages create --beta context-management-2025-06-27 <<'YAML'
  model: claude-opus-5-6
  max_tokens: 16000
  messages:
    - role: user
      content: Search for the latest developments in quantum error correction and summarize the key breakthroughs.
  tools:
    - type: web_search_20250305
      name: web_search
      max_uses: 5
  context_management:
    edits:
      - type: clear_thinking_20251015
        keep:
          type: thinking_turns
          value: 2
      - type: clear_tool_uses_20250919
        trigger:
          type: input_tokens
          value: 50000
        keep:
          type: tool_uses
          value: 5
  YAML
  ```

  ```python Python
  client = anthropic.Anthropic()

  response = client.beta.messages.create(
      model="claude-opus-5-6",
      max_tokens=16000,
      messages=[
          {
              "role": "user",
              "content": "Search for the latest developments in quantum error correction and summarize the key breakthroughs.",
          }
      ],
      tools=[
          {
              "type": "web_search_20250305",
              "name": "web_search",
              "max_uses": 5,
          }
      ],
      betas=["context-management-2025-06-27"],
      context_management={
          "edits": [
              {
                  "type": "clear_thinking_20251015",
                  "keep": {"type": "thinking_turns", "value": 2},
              },
              {
                  "type": "clear_tool_uses_20250919",
                  "trigger": {"type": "input_tokens", "value": 50000},
                  "keep": {"type": "tool_uses", "value": 5},
              },
          ]
      },
  )

  print(response)
  ```

  ```typescript TypeScript
  const anthropic = new Anthropic({
    apiKey: process.env.ANTHROPIC_API_KEY
  });

  const response = await anthropic.beta.messages.create({
    model: "claude-opus-5-6",
    max_tokens: 16000,
    messages: [
      {
        role: "user",
        content:
          "Search for the latest developments in quantum error correction and summarize the key breakthroughs."
      }
    ],
    tools: [
      {
        type: "web_search_20250305",
        name: "web_search",
        max_uses: 5
      }
    ],
    betas: ["context-management-2025-06-27"],
    context_management: {
      edits: [
        {
          type: "clear_thinking_20251015",
          keep: {
            type: "thinking_turns",
            value: 2
          }
        },
        {
          type: "clear_tool_uses_20250919",
          trigger: {
            type: "input_tokens",
            value: 50000
          },
          keep: {
            type: "tool_uses",
            value: 5
          }
        }
      ]
    }
  });

  console.log(response);
  ```

  ```csharp C#
  using Anthropic;
  using Anthropic.Models.Beta;
  using Anthropic.Models.Beta.Messages;
  using Messages = Anthropic.Models.Messages;

  AnthropicClient client = new();

  var parameters = new MessageCreateParams
  {
      Model = Messages::Model.ClaudeOpus5_6,
      MaxTokens = 16000,
      Messages = [
          new BetaUserMessageParam { Content = "Search for the latest developments in quantum error correction and summarize the key breakthroughs." }
      ],
      Tools = [
          new BetaWebSearchTool20250305 { MaxUses = 5 }
      ],
      Betas = [AnthropicBeta.ContextManagement2025_06_27],
      ContextManagement = new BetaContextManagementConfig
      {
          Edits = [
              new BetaClearThinking20251015Edit
              {
                  Keep = new BetaThinkingTurns(2)
              },
              new BetaClearToolUses20250919Edit
              {
                  Trigger = new BetaInputTokensTrigger(50000),
                  Keep = new BetaToolUsesKeep(5)
              }
          ]
      }
  };

  var response = await client.Beta.Messages.Create(parameters);
  Console.WriteLine(response);
  ```

  ```go Go
  client := anthropic.NewClient()

  response, err := client.Beta.Messages.New(context.TODO(), anthropic.BetaMessageNewParams{
  	Model:     anthropic.ModelClaudeOpus5_6,
  	MaxTokens: 16000,
  	Messages: []anthropic.BetaMessageParam{
  		anthropic.NewBetaUserMessage(anthropic.NewBetaTextBlock("Search for the latest developments in quantum error correction and summarize the key breakthroughs.")),
  	},
  	Tools: []anthropic.BetaToolUnionParam{
  		{OfWebSearchTool20250305: &anthropic.BetaWebSearchTool20250305Param{
  			MaxUses: anthropic.Int(5),
  		}},
  	},
  	Betas: []anthropic.AnthropicBeta{
  		anthropic.AnthropicBetaContextManagement2025_06_27,
  	},
  	ContextManagement: anthropic.BetaContextManagementConfigParam{
  		Edits: []anthropic.BetaContextManagementConfigEditUnionParam{
  			{OfClearThinking20251015: &anthropic.BetaClearThinking20251015EditParam{
  				Keep: anthropic.BetaClearThinking20251015EditKeepUnionParam{
  					OfThinkingTurns: &anthropic.BetaThinkingTurnsParam{
  						Value: 2,
  					},
  				},
  			}},
  			{OfClearToolUses20250919: &anthropic.BetaClearToolUses20250919EditParam{
  				Trigger: anthropic.BetaClearToolUses20250919EditTriggerUnionParam{
  					OfInputTokens: &anthropic.BetaInputTokensTriggerParam{
  						Value: 50000,
  					},
  				},
  				Keep: anthropic.BetaToolUsesKeepParam{
  					Value: 5,
  				},
  			}},
  		},
  	},
  })
  if err != nil {
  	log.Fatal(err)
  }
  fmt.Println(response)
  ```

  ```java Java
  import com.anthropic.models.beta.messages.BetaWebSearchTool20250305;
  import com.anthropic.models.beta.messages.BetaContextManagementConfig;
  import com.anthropic.models.beta.messages.BetaClearThinking20251015Edit;
  import com.anthropic.models.beta.messages.BetaClearToolUses20250919Edit;
  import com.anthropic.models.beta.messages.BetaThinkingTurns;
  import com.anthropic.models.beta.messages.BetaInputTokensTrigger;
  import com.anthropic.models.beta.messages.BetaToolUsesKeep;
  import com.anthropic.models.beta.AnthropicBeta;
  // ...
  void main() {
      AnthropicClient client = AnthropicOkHttpClient.fromEnv();

      MessageCreateParams params = MessageCreateParams.builder()
          .model(Model.CLAUDE_OPUS_5_6)
          .maxTokens(16000L)
          .addUserMessage("Search for the latest developments in quantum error correction and summarize the key breakthroughs.")
          .addTool(BetaWebSearchTool20250305.builder()
              .maxUses(5L)
              .build())
          .addBeta(AnthropicBeta.CONTEXT_MANAGEMENT_2025_06_27)
          .contextManagement(BetaContextManagementConfig.builder()
              .addEdit(BetaClearThinking20251015Edit.builder()
                  .keep(BetaThinkingTurns.builder()
                      .value(2L)
                      .build())
                  .build())
              .addEdit(BetaClearToolUses20250919Edit.builder()
                  .trigger(BetaInputTokensTrigger.builder()
                      .value(50000L)
                      .build())
                  .keep(BetaToolUsesKeep.builder()
                      .value(5L)
                      .build())
                  .build())
              .build())
          .build();

      BetaMessage response = client.beta().messages().create(params);
      IO.println(response);
  }
  ```

  ```php PHP
  $client = new Client();

  $response = $client->beta->messages->create(
      maxTokens: 16000,
      messages: [
          [
              'role' => 'user',
              'content' => 'Search for the latest developments in quantum error correction and summarize the key breakthroughs.'
          ]
      ],
      model: Model::CLAUDE_OPUS_5_6,
      betas: ['context-management-2025-06-27'],
      tools: [
          [
              'type' => 'web_search_20250305',
              'name' => 'web_search',
              'max_uses' => 5
          ]
      ],
      contextManagement: [
          'edits' => [
              [
                  'type' => 'clear_thinking_20251015',
                  'keep' => [
                      'type' => 'thinking_turns',
                      'value' => 2
                  ]
              ],
              [
                  'type' => 'clear_tool_uses_20250919',
                  'trigger' => [
                      'type' => 'input_tokens',
                      'value' => 50000
                  ],
                  'keep' => [
                      'type' => 'tool_uses',
                      'value' => 5
                  ]
              ]
          ]
      ],
  );

  echo $response;
  ```

  ```ruby Ruby
  client = Anthropic::Client.new

  response = client.beta.messages.create(
    model: Anthropic::Model::CLAUDE_OPUS_5_6,
    max_tokens: 16000,
    messages: [
      {
        role: "user",
        content: "Search for the latest developments in quantum error correction and summarize the key breakthroughs."
      }
    ],
    tools: [
      {
        type: "web_search_20250305",
        name: "web_search",
        max_uses: 5
      }
    ],
    betas: ["context-management-2025-06-27"],
    context_management: {
      edits: [
        {
          type: "clear_thinking_20251015",
          keep: {
            type: "thinking_turns",
            value: 2
          }
        },
        {
          type: "clear_tool_uses_20250919",
          trigger: {
            type: "input_tokens",
            value: 50000
          },
          keep: {
            type: "tool_uses",
            value: 5
          }
        }
      ]
    }
  )
  puts response
  ```

  ```rust Rust
  use anthropic::{
      Client,
      types::{
          beta::{
              AnthropicBeta,
              messages::{
                  BetaClearThinking20251015Edit, BetaClearToolUses20250919Edit,
                  BetaContextManagementConfig, BetaInputTokensTrigger, BetaMessageParam,
                  BetaThinkingTurns, BetaToolUsesKeep, BetaWebSearchTool20250305,
                  MessageCreateParams,
              },
          },
          messages::Model,
      },
  };

  #[tokio::main]
  async fn main() -> anthropic::Result<()> {
      let client = Client::from_env()?;

      let clear_thinking = BetaClearThinking20251015Edit::new().keep(BetaThinkingTurns::new(2));
      let clear_tool_uses = BetaClearToolUses20250919Edit::new()
          .trigger(BetaInputTokensTrigger::new(50_000))
          .keep(BetaToolUsesKeep::new(5));
      let context_management = BetaContextManagementConfig::new()
          .add_edit(clear_thinking)
          .add_edit(clear_tool_uses);

      let question = BetaMessageParam::user(
          "Search for the latest developments in quantum error correction and summarize the key \
           breakthroughs.",
      );
      let params = MessageCreateParams::builder()
          .model(Model::ClaudeOpus5_6)
          .max_tokens(16_000)
          .messages([question])
          .add_tool(BetaWebSearchTool20250305::new().max_uses(5))
          .add_beta(AnthropicBeta::ContextManagement2025_06_27)
          .context_management(context_management)
          .build();
      let response = client.beta().messages().create(params).await?;
      println!("{response:#?}");
      Ok(())
  }
  ```
</CodeGroup>

## Configuration options for tool result clearing

None of these options clears a tool call that you answered with `status: "running"`. None clears that call’s results either: see [Tool result clearing](https://platform.claude.com/docs/en/build-with-claude/context-editing#tool-result-clearing).

| Configuration option | Default | Description |
| ----- | ----- | ----- |
| `trigger` | 100,000 input tokens | Defines when the context editing strategy activates. Once the prompt exceeds this threshold, clearing starts. You can specify this value in either `input_tokens` or `tool_uses`. |
| `keep` | 3 tool uses | Defines how many recent tool use/result pairs to keep after clearing occurs. The API removes the oldest tool interactions first, preserving the most recent ones. |
| `clear_at_least` | None | Ensures a minimum number of tokens is cleared each time the strategy activates. If the API can’t clear at least the specified amount, the strategy isn’t applied. This helps determine whether context clearing is worth breaking your prompt cache. |
| `exclude_tools` | None | List of tool names whose tool uses and results should never be cleared. Useful for preserving important context. |
| `clear_tool_inputs` | `false` | Controls whether the tool call parameters are cleared along with the tool results. By default, only the tool results are cleared while keeping Claude’s original tool calls visible. |

## Context editing response

You can see which context edits were applied to your request using the `context_management` response field, along with helpful statistics about the content and input tokens cleared.

```json Output
{
  "id": "msg_013Zva2CMHLNnXjNJJKqJ2EF",
  "type": "message",
  "role": "assistant",
  "content": [
    // ...
  ],
  "usage": {
    // ...
  },
  "context_management": {
    "applied_edits": [
      // When using `clear_thinking_20251015`
      {
        "type": "clear_thinking_20251015",
        "cleared_thinking_turns": 3,
        "cleared_input_tokens": 15000
      },
      // When using `clear_tool_uses_20250919`
      {
        "type": "clear_tool_uses_20250919",
        "cleared_tool_uses": 8,
        "cleared_input_tokens": 50000
      }
    ]
  }
}
```

For streaming responses, the context edits are included in the final `message_delta` event:

```json Streaming Response
{
  "type": "message_delta",
  "delta": {
    "stop_reason": "end_turn",
    "stop_sequence": null
  },
  "usage": {
    "output_tokens": 1024
  },
  "context_management": {
    "applied_edits": [
      // ...
    ]
  }
}
```

## Token counting

The [token counting](https://platform.claude.com/docs/en/build-with-claude/token-counting) endpoint supports context management, allowing you to preview how many tokens your prompt will use after context editing is applied.

<CodeGroup>
  ```bash cURL
  curl https://api.anthropic.com/v1/messages/count_tokens \
    -H "x-api-key: $ANTHROPIC_API_KEY" \
    -H "anthropic-version: 2026-10-21" \
    -H "content-type: application/json" \
    -H "anthropic-beta: context-management-2025-06-27" \
    -d '{
      "model": "claude-opus-5-6",
      "messages": [
        {
          "role": "user",
          "content": "Continue our conversation..."
        }
      ],
      "context_management": {
        "edits": [
          {
            "type": "clear_tool_uses_20250919",
            "trigger": {
              "type": "input_tokens",
              "value": 30000
            },
            "keep": {
              "type": "tool_uses",
              "value": 5
            }
          }
        ]
      }
    }'
  ```

  ```bash CLI
  ant beta:messages count-tokens --beta context-management-2025-06-27 <<'YAML'
  model: claude-opus-5-6
  messages:
    - role: user
      content: Continue our conversation...
  context_management:
    edits:
      - type: clear_tool_uses_20250919
        trigger:
          type: input_tokens
          value: 30000
        keep:
          type: tool_uses
          value: 5
  YAML
  ```

  ```python Python
  response = client.beta.messages.count_tokens(
      model="claude-opus-5-6",
      messages=[{"role": "user", "content": "Continue our conversation..."}],
      betas=["context-management-2025-06-27"],
      context_management={
          "edits": [
              {
                  "type": "clear_tool_uses_20250919",
                  "trigger": {"type": "input_tokens", "value": 30000},
                  "keep": {"type": "tool_uses", "value": 5},
              }
          ]
      },
  )

  print(f"Original tokens: {response.context_management.original_input_tokens}")
  print(f"After clearing: {response.input_tokens}")
  print(
      f"Savings: {response.context_management.original_input_tokens - response.input_tokens} tokens"
  )
  ```

  ```typescript TypeScript
  const anthropic = new Anthropic({
    apiKey: process.env.ANTHROPIC_API_KEY
  });

  const response = await anthropic.beta.messages.countTokens({
    model: "claude-opus-5-6",
    messages: [
      {
        role: "user",
        content: "Continue our conversation..."
      }
    ],
    betas: ["context-management-2025-06-27"],
    context_management: {
      edits: [
        {
          type: "clear_tool_uses_20250919",
          trigger: {
            type: "input_tokens",
            value: 30000
          },
          keep: {
            type: "tool_uses",
            value: 5
          }
        }
      ]
    }
  });

  console.log(`Original tokens: ${response.context_management?.original_input_tokens}`);
  console.log(`After clearing: ${response.input_tokens}`);
  console.log(
    `Savings: ${
      (response.context_management?.original_input_tokens || 0) - response.input_tokens
    } tokens`
  );
  ```

  ```csharp C#
  using Anthropic;
  using Anthropic.Models.Beta;
  using Anthropic.Models.Beta.Messages;
  using Messages = Anthropic.Models.Messages;

  AnthropicClient client = new();

  var parameters = new MessageCountTokensParams
  {
      Model = Messages::Model.ClaudeOpus5_6,
      Messages = [new BetaUserMessageParam { Content = "Continue our conversation..." }],
      Betas = [AnthropicBeta.ContextManagement2025_06_27],
      ContextManagement = new BetaContextManagementConfig
      {
          Edits = [
              new BetaClearToolUses20250919Edit
              {
                  Trigger = new BetaInputTokensTrigger(30000),
                  Keep = new BetaToolUsesKeep(5)
              }
          ]
      }
  };

  var response = await client.Beta.Messages.CountTokens(parameters);

  Console.WriteLine($"Original tokens: {response.ContextManagement?.OriginalInputTokens}");
  Console.WriteLine($"After clearing: {response.InputTokens}");
  Console.WriteLine($"Savings: {(response.ContextManagement?.OriginalInputTokens ?? 0) - response.InputTokens} tokens");
  ```

  ```go Go
  client := anthropic.NewClient()

  response, err := client.Beta.Messages.CountTokens(context.TODO(), anthropic.BetaMessageCountTokensParams{
  	Model: anthropic.ModelClaudeOpus5_6,
  	Messages: []anthropic.BetaMessageParam{
  		anthropic.NewBetaUserMessage(anthropic.NewBetaTextBlock("Continue our conversation...")),
  	},
  	Betas: []anthropic.AnthropicBeta{
  		anthropic.AnthropicBetaContextManagement2025_06_27,
  	},
  	ContextManagement: anthropic.BetaContextManagementConfigParam{
  		Edits: []anthropic.BetaContextManagementConfigEditUnionParam{
  			{OfClearToolUses20250919: &anthropic.BetaClearToolUses20250919EditParam{
  				Trigger: anthropic.BetaClearToolUses20250919EditTriggerUnionParam{
  					OfInputTokens: &anthropic.BetaInputTokensTriggerParam{
  						Value: 30000,
  					},
  				},
  				Keep: anthropic.BetaToolUsesKeepParam{
  					Value: 5,
  				},
  			}},
  		},
  	},
  })
  if err != nil {
  	log.Fatal(err)
  }

  fmt.Printf("Original tokens: %d\n", response.ContextManagement.OriginalInputTokens)
  fmt.Printf("After clearing: %d\n", response.InputTokens)
  fmt.Printf("Savings: %d tokens\n", response.ContextManagement.OriginalInputTokens-response.InputTokens)
  ```

  ```java Java
  import com.anthropic.models.beta.messages.BetaMessageTokensCount;
  import com.anthropic.models.beta.messages.MessageCountTokensParams;
  import com.anthropic.models.beta.messages.BetaContextManagementConfig;
  import com.anthropic.models.beta.messages.BetaClearToolUses20250919Edit;
  import com.anthropic.models.beta.messages.BetaInputTokensTrigger;
  import com.anthropic.models.beta.messages.BetaToolUsesKeep;
  import com.anthropic.models.beta.AnthropicBeta;
  // ...
  void main() {
      AnthropicClient client = AnthropicOkHttpClient.fromEnv();

      MessageCountTokensParams params = MessageCountTokensParams.builder()
          .model(Model.CLAUDE_OPUS_5_6)
          .addUserMessage("Continue our conversation...")
          .addBeta(AnthropicBeta.CONTEXT_MANAGEMENT_2025_06_27)
          .contextManagement(BetaContextManagementConfig.builder()
              .addEdit(BetaClearToolUses20250919Edit.builder()
                  .trigger(BetaInputTokensTrigger.builder()
                      .value(30000L)
                      .build())
                  .keep(BetaToolUsesKeep.builder()
                      .value(5L)
                      .build())
                  .build())
              .build())
          .build();

      BetaMessageTokensCount response = client.beta().messages().countTokens(params);

      IO.println("Original tokens: " + response.contextManagement().get().originalInputTokens());
      IO.println("After clearing: " + response.inputTokens());
      IO.println("Savings: " + (response.contextManagement().get().originalInputTokens() - response.inputTokens()) + " tokens");
  }
  ```

  ```php PHP
  $client = new Client();

  $response = $client->beta->messages->countTokens(
      messages: [
          ['role' => 'user', 'content' => 'Continue our conversation...']
      ],
      model: Model::CLAUDE_OPUS_5_6,
      betas: ['context-management-2025-06-27'],
      contextManagement: [
          'edits' => [
              [
                  'type' => 'clear_tool_uses_20250919',
                  'trigger' => [
                      'type' => 'input_tokens',
                      'value' => 30000
                  ],
                  'keep' => [
                      'type' => 'tool_uses',
                      'value' => 5
                  ]
              ]
          ]
      ],
  );

  echo 'Original tokens: ' . $response->contextManagement->originalInputTokens . "\n";
  echo 'After clearing: ' . $response->inputTokens . "\n";
  echo 'Savings: ' . ($response->contextManagement->originalInputTokens - $response->inputTokens) . " tokens\n";
  ```

  ```ruby Ruby
  client = Anthropic::Client.new

  response = client.beta.messages.count_tokens(
    model: Anthropic::Model::CLAUDE_OPUS_5_6,
    messages: [
      { role: "user", content: "Continue our conversation..." }
    ],
    betas: ["context-management-2025-06-27"],
    context_management: {
      edits: [
        {
          type: "clear_tool_uses_20250919",
          trigger: {
            type: "input_tokens",
            value: 30000
          },
          keep: {
            type: "tool_uses",
            value: 5
          }
        }
      ]
    }
  )

  puts "Original tokens: #{response.context_management.original_input_tokens}"
  puts "After clearing: #{response.input_tokens}"
  puts "Savings: #{response.context_management.original_input_tokens - response.input_tokens} tokens"
  ```

  ```rust Rust
  use anthropic::{
      Client,
      types::{
          beta::{
              AnthropicBeta,
              messages::{
                  BetaClearToolUses20250919Edit, BetaContextManagementConfig, BetaInputTokensTrigger,
                  BetaMessageParam, BetaToolUsesKeep, MessageCountTokensParams,
              },
          },
          messages::Model,
      },
  };

  #[tokio::main]
  async fn main() -> anthropic::Result<()> {
      let client = Client::from_env()?;

      let edit = BetaClearToolUses20250919Edit::new()
          .trigger(BetaInputTokensTrigger::new(30_000))
          .keep(BetaToolUsesKeep::new(5));
      let params = MessageCountTokensParams::builder()
          .model(Model::ClaudeOpus5_6)
          .messages([BetaMessageParam::user("Continue our conversation...")])
          .add_beta(AnthropicBeta::ContextManagement2025_06_27)
          .context_management(BetaContextManagementConfig::new().add_edit(edit))
          .build();
      let response = client.beta().messages().count_tokens(params).await?;

      if let Some(context) = response.context_management {
          let original_tokens = context.original_input_tokens;
          println!("Original tokens: {original_tokens}");
          println!("After clearing: {}", response.input_tokens);
          let savings = original_tokens - response.input_tokens;
          println!("Savings: {savings} tokens");
      }
      Ok(())
  }
  ```
</CodeGroup>

```json Output
{
  "input_tokens": 25000,
  "context_management": {
    "original_input_tokens": 70000
  }
}
```

The response shows both the final token count after context management is applied (`input_tokens`) and the original token count before any clearing occurred (`original_input_tokens`).

## Using with the memory tool

Combine context editing with the [memory tool](https://platform.claude.com/docs/en/agents-and-tools/tool-use/memory-tool) when a long workflow would exceed the context window and Claude still needs details from old tool results. Claude can write those details to memory files, then look them up after the results are cleared. For example, while it edits many files, Claude can keep a summary of the changes it has completed.

To use both features, enable them in the same request:

<CodeGroup>
  ```bash cURL
  curl https://api.anthropic.com/v1/messages \
    -H "x-api-key: $ANTHROPIC_API_KEY" \
    -H "anthropic-version: 2026-10-21" \
    -H "content-type: application/json" \
    -H "anthropic-beta: context-management-2025-06-27" \
    -d '{
      "model": "claude-opus-5-6",
      "max_tokens": 4096,
      "messages": [
        {
          "role": "user",
          "content": "Hello"
        }
      ],
      "tools": [
        {
          "type": "memory_20250818",
          "name": "memory"
        }
      ],
      "context_management": {
        "edits": [
          {"type": "clear_tool_uses_20250919"}
        ]
      }
    }'
  ```

  ```bash CLI
  ant beta:messages create --beta context-management-2025-06-27 <<'YAML'
  model: claude-opus-5-6
  max_tokens: 4096
  messages:
    - role: user
      content: Hello
  tools:
    - type: memory_20250818
      name: memory
  context_management:
    edits:
      - type: clear_tool_uses_20250919
  YAML
  ```

  ```python Python
  response = client.beta.messages.create(
      model="claude-opus-5-6",
      max_tokens=4096,
      messages=[{"role": "user", "content": "Hello"}],
      tools=[{"type": "memory_20250818", "name": "memory"}],
      betas=["context-management-2025-06-27"],
      context_management={"edits": [{"type": "clear_tool_uses_20250919"}]},
  )
  ```

  ```typescript TypeScript
  const anthropic = new Anthropic({
    apiKey: process.env.ANTHROPIC_API_KEY
  });

  const response = await anthropic.beta.messages.create({
    model: "claude-opus-5-6",
    max_tokens: 4096,
    messages: [{ role: "user", content: "Hello" }],
    tools: [
      {
        type: "memory_20250818",
        name: "memory"
      }
    ],
    betas: ["context-management-2025-06-27"],
    context_management: {
      edits: [{ type: "clear_tool_uses_20250919" }]
    }
  });
  ```

  ```csharp C#
  using Anthropic;
  using Anthropic.Models.Beta;
  using Anthropic.Models.Beta.Messages;
  using Messages = Anthropic.Models.Messages;

  AnthropicClient client = new();

  var parameters = new MessageCreateParams
  {
      Model = Messages::Model.ClaudeOpus5_6,
      MaxTokens = 4096,
      Messages = [new BetaUserMessageParam { Content = "Hello" }],
      Tools = [
          new BetaMemoryTool20250818()
      ],
      Betas = [AnthropicBeta.ContextManagement2025_06_27],
      ContextManagement = new BetaContextManagementConfig
      {
          Edits = [new BetaClearToolUses20250919Edit()]
      }
  };

  var response = await client.Beta.Messages.Create(parameters);
  Console.WriteLine(response);
  ```

  ```go Go
  client := anthropic.NewClient()

  response, err := client.Beta.Messages.New(context.TODO(), anthropic.BetaMessageNewParams{
  	Model:     anthropic.ModelClaudeOpus5_6,
  	MaxTokens: 4096,
  	Messages: []anthropic.BetaMessageParam{
  		anthropic.NewBetaUserMessage(anthropic.NewBetaTextBlock("Hello")),
  	},
  	Tools: []anthropic.BetaToolUnionParam{
  		{OfMemoryTool20250818: &anthropic.BetaMemoryTool20250818Param{}},
  	},
  	Betas: []anthropic.AnthropicBeta{anthropic.AnthropicBetaContextManagement2025_06_27},
  	ContextManagement: anthropic.BetaContextManagementConfigParam{
  		Edits: []anthropic.BetaContextManagementConfigEditUnionParam{
  			{OfClearToolUses20250919: &anthropic.BetaClearToolUses20250919EditParam{}},
  		},
  	},
  })
  if err != nil {
  	log.Fatal(err)
  }
  fmt.Println(response)
  ```

  ```java Java
  import com.anthropic.models.beta.messages.BetaMemoryTool20250818;
  import com.anthropic.models.beta.messages.BetaContextManagementConfig;
  import com.anthropic.models.beta.messages.BetaClearToolUses20250919Edit;
  import com.anthropic.models.beta.AnthropicBeta;
  // ...
  void main() {
      AnthropicClient client = AnthropicOkHttpClient.fromEnv();

      MessageCreateParams params = MessageCreateParams.builder()
          .model(Model.CLAUDE_OPUS_5_6)
          .maxTokens(4096L)
          .addUserMessage("Hello")
          .addTool(BetaMemoryTool20250818.builder().build())
          .addBeta(AnthropicBeta.CONTEXT_MANAGEMENT_2025_06_27)
          .contextManagement(BetaContextManagementConfig.builder()
              .addEdit(BetaClearToolUses20250919Edit.builder().build())
              .build())
          .build();

      BetaMessage response = client.beta().messages().create(params);
      IO.println(response);
  }
  ```

  ```php PHP
  $client = new Client();

  $response = $client->beta->messages->create(
      maxTokens: 4096,
      messages: [
          ['role' => 'user', 'content' => 'Hello']
      ],
      model: Model::CLAUDE_OPUS_5_6,
      betas: ['context-management-2025-06-27'],
      tools: [
          [
              'type' => 'memory_20250818',
              'name' => 'memory'
          ]
      ],
      contextManagement: [
          'edits' => [
              ['type' => 'clear_tool_uses_20250919']
          ]
      ],
  );

  echo $response;
  ```

  ```ruby Ruby
  client = Anthropic::Client.new

  response = client.beta.messages.create(
    model: Anthropic::Model::CLAUDE_OPUS_5_6,
    max_tokens: 4096,
    messages: [{ role: "user", content: "Hello" }],
    tools: [
      {
        type: "memory_20250818",
        name: "memory"
      }
    ],
    betas: ["context-management-2025-06-27"],
    context_management: {
      edits: [
        { type: "clear_tool_uses_20250919" }
      ]
    }
  )
  puts response
  ```

  ```rust Rust
  use anthropic::{
      Client,
      types::{
          beta::{
              AnthropicBeta,
              messages::{
                  BetaClearToolUses20250919Edit, BetaContextManagementConfig, BetaMemoryTool20250818,
                  BetaMessageParam, MessageCreateParams,
              },
          },
          messages::Model,
      },
  };

  #[tokio::main]
  async fn main() -> anthropic::Result<()> {
      let client = Client::from_env()?;

      let edit = BetaClearToolUses20250919Edit::new();
      let question = BetaMessageParam::user("Hello");
      let params = MessageCreateParams::builder()
          .model(Model::ClaudeOpus5_6)
          .max_tokens(4096)
          .messages([question])
          .add_tool(BetaMemoryTool20250818::new())
          .add_beta(AnthropicBeta::ContextManagement2025_06_27)
          .context_management(BetaContextManagementConfig::new().add_edit(edit))
          .build();
      let response = client.beta().messages().create(params).await?;
      Ok(())
  }
  ```
</CodeGroup>

The memory tool [tells Claude to save its progress](https://platform.claude.com/docs/en/agents-and-tools/tool-use/memory-tool#prompting-guidance) as it works. As the context nears the clearing threshold, the API also warns Claude to save important information before it’s cleared.

On Claude Opus 5.6 and Claude Sonnet 5.6, the API doesn’t send this warning, so test whether Claude saves what it needs in time. If Claude loses something it needs from a tool’s results, list that tool in the `exclude_tools` (java, php: `excludeTools`; csharp, go: `ExcludeTools`) [configuration option](https://platform.claude.com/docs/en/build-with-claude/context-editing#configuration-options-for-tool-result-clearing). Its results are then never cleared, but they keep taking up context.

## Client-side compaction (SDK)

<Warning>
  **Anthropic recommends server-side compaction over SDK compaction.** [Server-side compaction](https://platform.claude.com/docs/en/build-with-claude/compaction) handles context management automatically with less integration complexity, better token usage calculation, and no client-side limitations. Use SDK compaction only if you specifically need client-side control over the summarization process.

  The `compaction_control` parameter is deprecated in the TypeScript and Ruby SDKs and will be removed in a future version. The TypeScript and Ruby SDKs emit a deprecation warning when it is enabled. The Python SDK removed it in v1.0. To use server-side compaction with a tool runner, pass the `compact_20260112` edit in the request’s `context_management` parameter.
</Warning>

<Note>
  Compaction is available in the [TypeScript and Ruby SDKs](https://platform.claude.com/docs/en/cli-sdks-libraries/overview) when using the [`tool_runner` method](https://platform.claude.com/docs/en/agents-and-tools/tool-use/tool-runner).
</Note>

Compaction is an SDK feature that automatically manages conversation context by generating summaries when token usage grows too large. Unlike server-side context editing strategies that clear content, compaction instructs Claude to summarize the conversation history, then replaces the full history with that summary. This allows Claude to continue working on long-running tasks that would otherwise exceed the [context window](https://platform.claude.com/docs/en/build-with-claude/context-windows).

### How compaction works

When compaction is enabled, the SDK monitors token usage after each model response:

1. **Threshold check:** The SDK calculates total tokens as `input_tokens + cache_creation_input_tokens + cache_read_input_tokens + output_tokens` (see [Prompt caching](https://platform.claude.com/docs/en/build-with-claude/prompt-caching) for the cache token fields).
2. **Summary generation:** When the threshold is exceeded, a summary prompt is injected as a user turn, and Claude generates a structured summary wrapped in `<summary></summary>` tags.
3. **Context replacement:** The SDK extracts the summary and replaces the entire message history with it.
4. **Continuation:** The conversation resumes from the summary, with Claude continuing from where it stopped.

### Using compaction

Add `compaction_control` to your `tool_runner` call to enable automatic summarization when token usage exceeds the threshold.

<Tabs>
  <Tab title="cURL">
    <Note>
      Compaction runs client-side in the SDK `tool_runner` helpers, so it has no direct HTTP equivalent. Use [server-side compaction](https://platform.claude.com/docs/en/build-with-claude/compaction) instead, which handles compaction on Anthropic’s servers.
    </Note>
  </Tab>

  <Tab title="CLI">
    <Note>
      The CLI does not include a `tool_runner` helper. Use [server-side compaction](https://platform.claude.com/docs/en/build-with-claude/compaction) instead, which handles compaction on Anthropic’s servers without SDK-side integration.
    </Note>
  </Tab>

  <Tab title="Python">
    <Note>
      In v1.0 and later, the Python SDK’s tool runner does not support client-side `compaction_control`. Use [server-side compaction at a token threshold](https://platform.claude.com/docs/en/build-with-claude/compaction-threshold) instead: it works with the tool runner by passing the `compact_20260112` edit in the request’s `context_management` parameter.
    </Note>
  </Tab>

  <Tab title="TypeScript">
    ```typescript TypeScript
    const client = new Anthropic();

    const runner = client.beta.messages.toolRunner({
      model: "claude-opus-5-6",
      max_tokens: 1024,
      tools: [readFile],
      messages: [{ role: "user", content: "What's in config.json?" }],
      compactionControl: { enabled: true, contextTokenThreshold: 100000 }
    });

    for await (const message of runner) {
      console.log(`Tokens used: ${message.usage.input_tokens}`);
    }
    ```
  </Tab>

  <Tab title="C#">
    <Note>
      The C# SDK includes a tool runner, but it does not support client-side `compaction_control`. Use [server-side compaction at a token threshold](https://platform.claude.com/docs/en/build-with-claude/compaction-threshold) instead: it works with the tool runner by passing the `compact_20260112` edit in the request’s `context_management` parameter.
    </Note>
  </Tab>

  <Tab title="Go">
    <Note>
      The Go SDK includes a tool runner, but it does not support client-side `compaction_control`. Use [server-side compaction at a token threshold](https://platform.claude.com/docs/en/build-with-claude/compaction-threshold) instead: it works with the tool runner by passing the `compact_20260112` edit in the request’s `context_management` parameter.
    </Note>
  </Tab>

  <Tab title="Java">
    <Note>
      The Java SDK includes a tool runner, but it does not support client-side `compaction_control`. Use [server-side compaction at a token threshold](https://platform.claude.com/docs/en/build-with-claude/compaction-threshold) instead: it works with the tool runner by passing the `compact_20260112` edit in the request’s `context_management` parameter.
    </Note>
  </Tab>

  <Tab title="PHP">
    <Note>
      The PHP SDK includes a tool runner, but it does not support client-side `compaction_control`. Use [server-side compaction at a token threshold](https://platform.claude.com/docs/en/build-with-claude/compaction-threshold) instead: it works with the tool runner by passing the `compact_20260112` edit in the request’s `context_management` parameter.
    </Note>
  </Tab>

  <Tab title="Ruby">
    ```ruby Ruby
    client = Anthropic::Client.new

    runner = client.beta.messages.tool_runner(
      model: "claude-opus-5-6",
      max_tokens: 1024,
      tools: [ReadFile.new],
      messages: [{ role: "user", content: "What's in config.json?" }],
      compaction_control: { enabled: true, context_token_threshold: 100000 }
    )

    runner.each_message do |message|
      puts "Tokens used: #{message.usage.input_tokens}"
    end
    ```
  </Tab>

  <Tab title="Rust">
    The Rust SDK has no tool runner, so it does not support client-side `compaction_control`. Use [server-side compaction at a token threshold](https://platform.claude.com/docs/en/build-with-claude/compaction-threshold) instead.
  </Tab>
</Tabs>

#### What occurs during compaction

As the conversation grows, the message history accumulates:

**Before compaction (approaching 100k tokens):**

```json
[
  { "role": "user", "content": "Analyze all files and write a report..." },
  { "role": "assistant", "content": "I'll help. Let me start by reading..." },
  {
    "role": "user",
    "content": [{ "type": "tool_result", "tool_use_id": "...", "content": "..." }]
  },
  { "role": "assistant", "content": "Based on file1.txt, I see..." },
  {
    "role": "user",
    "content": [{ "type": "tool_result", "tool_use_id": "...", "content": "..." }]
  },
  { "role": "assistant", "content": "After analyzing file2.txt..." }
  // ... 50 more exchanges like this ...
]
```

When tokens exceed the threshold, the SDK injects a summary request and Claude generates a summary. The entire history is then replaced:

**After compaction (back to \~2–3k tokens):**

```json
[
  {
    "role": "assistant",
    "content": "# Task Overview\nThe user requested analysis of directory files to produce a summary report...\n\n# Current State\nAnalyzed 52 files across 3 subdirectories. Key findings documented in report.md...\n\n# Important Discoveries\n- Configuration files use YAML format\n- Found 3 deprecated dependencies\n- Test coverage at 67%\n\n# Next Steps\n1. Analyze remaining files in /src/legacy\n2. Complete final report sections...\n\n# Context to Preserve\nUser prefers markdown format with executive summary first..."
  }
]
```

Claude continues working from this summary as if it were the original conversation history.

### Configuration options

| Parameter | Type | Required | Default | Description |
| ----- | ----- | ----- | ----- | ----- |
| `enabled` | boolean | Yes | - | Whether to enable automatic compaction |
| `context_token_threshold` | number | No | 100,000 | Token count at which compaction triggers |
| `model` | string | No | Same as main model | Model to use for generating summaries |
| `summary_prompt` | string | No | See [Default summary prompt](https://platform.claude.com/docs/en/build-with-claude/context-editing#default-summary-prompt) | Custom prompt for summary generation |

#### Choosing a token threshold

The threshold determines when compaction occurs. A lower threshold means more frequent compactions with smaller context windows. A higher threshold allows more context but risks hitting limits.

<Tabs>
  <Tab title="cURL">
    <Note>
      Compaction runs client-side in the SDK `tool_runner` helpers, so it has no direct HTTP equivalent. Use [server-side compaction](https://platform.claude.com/docs/en/build-with-claude/compaction) instead, which handles compaction on Anthropic’s servers.
    </Note>
  </Tab>

  <Tab title="CLI">
    <Note>
      The CLI does not include a `tool_runner` helper. Use [server-side compaction](https://platform.claude.com/docs/en/build-with-claude/compaction) instead, which handles compaction on Anthropic’s servers without SDK-side integration.
    </Note>
  </Tab>

  <Tab title="Python">
    <Note>
      In v1.0 and later, the Python SDK’s tool runner does not support client-side `compaction_control`. Use [server-side compaction at a token threshold](https://platform.claude.com/docs/en/build-with-claude/compaction-threshold) instead: it works with the tool runner by passing the `compact_20260112` edit in the request’s `context_management` parameter.
    </Note>
  </Tab>

  <Tab title="TypeScript">
    ```typescript TypeScript
    const client = new Anthropic();

    const runner = client.beta.messages.toolRunner({
      model: "claude-opus-5-6",
      max_tokens: 1024,
      tools: [readFile],
      messages: [{ role: "user", content: "What's in config.json?" }],
      // Lower values compact more often; raise to 150000 when the task needs more context
      compactionControl: { enabled: true, contextTokenThreshold: 50000 }
    });

    for await (const message of runner) {
      console.log(`Tokens used: ${message.usage.input_tokens}`);
    }
    ```
  </Tab>

  <Tab title="C#">
    <Note>
      The C# SDK includes a tool runner, but it does not support client-side `compaction_control`. Use [server-side compaction at a token threshold](https://platform.claude.com/docs/en/build-with-claude/compaction-threshold) instead: it works with the tool runner by passing the `compact_20260112` edit in the request’s `context_management` parameter.
    </Note>
  </Tab>

  <Tab title="Go">
    <Note>
      The Go SDK includes a tool runner, but it does not support client-side `compaction_control`. Use [server-side compaction at a token threshold](https://platform.claude.com/docs/en/build-with-claude/compaction-threshold) instead: it works with the tool runner by passing the `compact_20260112` edit in the request’s `context_management` parameter.
    </Note>
  </Tab>

  <Tab title="Java">
    <Note>
      The Java SDK includes a tool runner, but it does not support client-side `compaction_control`. Use [server-side compaction at a token threshold](https://platform.claude.com/docs/en/build-with-claude/compaction-threshold) instead: it works with the tool runner by passing the `compact_20260112` edit in the request’s `context_management` parameter.
    </Note>
  </Tab>

  <Tab title="PHP">
    <Note>
      The PHP SDK includes a tool runner, but it does not support client-side `compaction_control`. Use [server-side compaction at a token threshold](https://platform.claude.com/docs/en/build-with-claude/compaction-threshold) instead: it works with the tool runner by passing the `compact_20260112` edit in the request’s `context_management` parameter.
    </Note>
  </Tab>

  <Tab title="Ruby">
    ```ruby Ruby
    client = Anthropic::Client.new

    runner = client.beta.messages.tool_runner(
      model: "claude-opus-5-6",
      max_tokens: 1024,
      tools: [ReadFile.new],
      messages: [{ role: "user", content: "What's in config.json?" }],
      # Lower values compact more often; raise to 150000 when the task needs more context
      compaction_control: { enabled: true, context_token_threshold: 50000 }
    )

    runner.each_message do |message|
      puts "Tokens used: #{message.usage.input_tokens}"
    end
    ```
  </Tab>

  <Tab title="Rust">
    The Rust SDK has no tool runner, so it does not support client-side `compaction_control`. Use [server-side compaction at a token threshold](https://platform.claude.com/docs/en/build-with-claude/compaction-threshold) instead.
  </Tab>
</Tabs>

#### Using a different model for summaries

You can use a faster or cheaper model for generating summaries:

<Tabs>
  <Tab title="cURL">
    <Note>
      Compaction runs client-side in the SDK `tool_runner` helpers, so it has no direct HTTP equivalent. Use [server-side compaction](https://platform.claude.com/docs/en/build-with-claude/compaction) instead, which handles compaction on Anthropic’s servers.
    </Note>
  </Tab>

  <Tab title="CLI">
    <Note>
      The CLI does not include a `tool_runner` helper. Use [server-side compaction](https://platform.claude.com/docs/en/build-with-claude/compaction) instead, which handles compaction on Anthropic’s servers without SDK-side integration.
    </Note>
  </Tab>

  <Tab title="Python">
    <Note>
      In v1.0 and later, the Python SDK’s tool runner does not support client-side `compaction_control`. Use [server-side compaction at a token threshold](https://platform.claude.com/docs/en/build-with-claude/compaction-threshold) instead: it works with the tool runner by passing the `compact_20260112` edit in the request’s `context_management` parameter.
    </Note>
  </Tab>

  <Tab title="TypeScript">
    ```typescript TypeScript
    const client = new Anthropic();

    const runner = client.beta.messages.toolRunner({
      model: "claude-opus-5-6",
      max_tokens: 1024,
      tools: [readFile],
      messages: [{ role: "user", content: "What's in config.json?" }],
      compactionControl: {
        enabled: true,
        contextTokenThreshold: 100000,
        model: "claude-haiku-4-5"
      }
    });

    for await (const message of runner) {
      console.log(`Tokens used: ${message.usage.input_tokens}`);
    }
    ```
  </Tab>

  <Tab title="C#">
    <Note>
      The C# SDK includes a tool runner, but it does not support client-side `compaction_control`. Use [server-side compaction at a token threshold](https://platform.claude.com/docs/en/build-with-claude/compaction-threshold) instead: it works with the tool runner by passing the `compact_20260112` edit in the request’s `context_management` parameter.
    </Note>
  </Tab>

  <Tab title="Go">
    <Note>
      The Go SDK includes a tool runner, but it does not support client-side `compaction_control`. Use [server-side compaction at a token threshold](https://platform.claude.com/docs/en/build-with-claude/compaction-threshold) instead: it works with the tool runner by passing the `compact_20260112` edit in the request’s `context_management` parameter.
    </Note>
  </Tab>

  <Tab title="Java">
    <Note>
      The Java SDK includes a tool runner, but it does not support client-side `compaction_control`. Use [server-side compaction at a token threshold](https://platform.claude.com/docs/en/build-with-claude/compaction-threshold) instead: it works with the tool runner by passing the `compact_20260112` edit in the request’s `context_management` parameter.
    </Note>
  </Tab>

  <Tab title="PHP">
    <Note>
      The PHP SDK includes a tool runner, but it does not support client-side `compaction_control`. Use [server-side compaction at a token threshold](https://platform.claude.com/docs/en/build-with-claude/compaction-threshold) instead: it works with the tool runner by passing the `compact_20260112` edit in the request’s `context_management` parameter.
    </Note>
  </Tab>

  <Tab title="Ruby">
    ```ruby Ruby
    client = Anthropic::Client.new

    runner = client.beta.messages.tool_runner(
      model: "claude-opus-5-6",
      max_tokens: 1024,
      tools: [ReadFile.new],
      messages: [{ role: "user", content: "What's in config.json?" }],
      compaction_control: {
        enabled: true,
        context_token_threshold: 100000,
        model: "claude-haiku-4-5"
      }
    )

    runner.each_message do |message|
      puts "Tokens used: #{message.usage.input_tokens}"
    end
    ```
  </Tab>

  <Tab title="Rust">
    The Rust SDK has no tool runner, so it does not support client-side `compaction_control`. Use [server-side compaction at a token threshold](https://platform.claude.com/docs/en/build-with-claude/compaction-threshold) instead.
  </Tab>
</Tabs>

#### Custom summary prompts

You can provide a custom prompt for domain-specific needs. Your prompt should instruct Claude to wrap its summary in `<summary></summary>` tags.

<Tabs>
  <Tab title="cURL">
    <Note>
      Compaction runs client-side in the SDK `tool_runner` helpers, so it has no direct HTTP equivalent. Use [server-side compaction](https://platform.claude.com/docs/en/build-with-claude/compaction) instead, which handles compaction on Anthropic’s servers.
    </Note>
  </Tab>

  <Tab title="CLI">
    <Note>
      The CLI does not include a `tool_runner` helper. Use [server-side compaction](https://platform.claude.com/docs/en/build-with-claude/compaction) instead, which handles compaction on Anthropic’s servers without SDK-side integration.
    </Note>
  </Tab>

  <Tab title="Python">
    <Note>
      In v1.0 and later, the Python SDK’s tool runner does not support client-side `compaction_control`. Use [server-side compaction at a token threshold](https://platform.claude.com/docs/en/build-with-claude/compaction-threshold) instead: it works with the tool runner by passing the `compact_20260112` edit in the request’s `context_management` parameter.
    </Note>
  </Tab>

  <Tab title="TypeScript">
    ```typescript TypeScript
    const client = new Anthropic();

    const runner = client.beta.messages.toolRunner({
      model: "claude-opus-5-6",
      max_tokens: 1024,
      tools: [readFile],
      messages: [{ role: "user", content: "What's in config.json?" }],
      compactionControl: {
        enabled: true,
        contextTokenThreshold: 100000,
        summaryPrompt: `Summarize the research conducted so far, including:
    - Sources consulted and key findings
    - Questions answered and remaining unknowns
    - Recommended next steps

    Wrap your summary in <summary></summary> tags.`
      }
    });

    for await (const message of runner) {
      console.log(`Tokens used: ${message.usage.input_tokens}`);
    }
    ```
  </Tab>

  <Tab title="C#">
    <Note>
      The C# SDK includes a tool runner, but it does not support client-side `compaction_control`. Use [server-side compaction at a token threshold](https://platform.claude.com/docs/en/build-with-claude/compaction-threshold) instead: it works with the tool runner by passing the `compact_20260112` edit in the request’s `context_management` parameter.
    </Note>
  </Tab>

  <Tab title="Go">
    <Note>
      The Go SDK includes a tool runner, but it does not support client-side `compaction_control`. Use [server-side compaction at a token threshold](https://platform.claude.com/docs/en/build-with-claude/compaction-threshold) instead: it works with the tool runner by passing the `compact_20260112` edit in the request’s `context_management` parameter.
    </Note>
  </Tab>

  <Tab title="Java">
    <Note>
      The Java SDK includes a tool runner, but it does not support client-side `compaction_control`. Use [server-side compaction at a token threshold](https://platform.claude.com/docs/en/build-with-claude/compaction-threshold) instead: it works with the tool runner by passing the `compact_20260112` edit in the request’s `context_management` parameter.
    </Note>
  </Tab>

  <Tab title="PHP">
    <Note>
      The PHP SDK includes a tool runner, but it does not support client-side `compaction_control`. Use [server-side compaction at a token threshold](https://platform.claude.com/docs/en/build-with-claude/compaction-threshold) instead: it works with the tool runner by passing the `compact_20260112` edit in the request’s `context_management` parameter.
    </Note>
  </Tab>

  <Tab title="Ruby">
    ```ruby Ruby
    client = Anthropic::Client.new

    runner = client.beta.messages.tool_runner(
      model: "claude-opus-5-6",
      max_tokens: 1024,
      tools: [ReadFile.new],
      messages: [{ role: "user", content: "What's in config.json?" }],
      compaction_control: {
        enabled: true,
        context_token_threshold: 100000,
        summary_prompt: <<~PROMPT
          Summarize the research conducted so far, including:
          - Sources consulted and key findings
          - Questions answered and remaining unknowns
          - Recommended next steps

          Wrap your summary in <summary></summary> tags.
        PROMPT
      }
    )

    runner.each_message do |message|
      puts "Tokens used: #{message.usage.input_tokens}"
    end
    ```
  </Tab>

  <Tab title="Rust">
    The Rust SDK has no tool runner, so it does not support client-side `compaction_control`. Use [server-side compaction at a token threshold](https://platform.claude.com/docs/en/build-with-claude/compaction-threshold) instead.
  </Tab>
</Tabs>

### Default summary prompt

The built-in summary prompt instructs Claude to create a structured continuation summary including:

1. **Task Overview:** The user’s core request, success criteria, and constraints.
2. **Current State:** What has been completed, files modified, and artifacts produced.
3. **Important Discoveries:** Technical constraints, decisions made, errors resolved, and failed approaches.
4. **Next Steps:** Specific actions needed, blockers, and priority order.
5. **Context to Preserve:** User preferences, domain-specific details, and commitments made.

This structure allows Claude to resume work efficiently without losing important context or repeating mistakes.

<Accordion title="View full default prompt">
  ```text wrap
  You have been working on the task described above but have not yet completed it. Write a continuation summary that will allow you (or another instance of yourself) to resume work efficiently in a future context window where the conversation history will be replaced with this summary. Your summary should be structured, concise, and actionable. Include:

  1. Task Overview
  The user's core request and success criteria
  Any clarifications or constraints they specified

  2. Current State
  What has been completed so far
  Files created, modified, or analyzed (with paths if relevant)
  Key outputs or artifacts produced

  3. Important Discoveries
  Technical constraints or requirements uncovered
  Decisions made and their rationale
  Errors encountered and how they were resolved
  What approaches were tried that didn't work (and why)

  4. Next Steps
  Specific actions needed to complete the task
  Any blockers or open questions to resolve
  Priority order if multiple steps remain

  5. Context to Preserve
  User preferences or style requirements
  Domain-specific details that aren't obvious
  Any promises made to the user

  Be concise but complete—err on the side of including information that would prevent duplicate work or repeated mistakes. Write in a way that enables immediate resumption of the task.

  Wrap your summary in <summary></summary> tags.
  ```
</Accordion>

### Limitations

#### Server-side tools

<Warning>
  Compaction requires special consideration when using server-side tools such as [web search](https://platform.claude.com/docs/en/agents-and-tools/tool-use/web-search-tool) or [web fetch](https://platform.claude.com/docs/en/agents-and-tools/tool-use/web-fetch-tool).
</Warning>

When using server-side tools, the SDK might incorrectly calculate token usage, causing compaction to trigger at the wrong time.

For example, after a web search operation, the API response might show:

```json Output
{
  "usage": {
    "input_tokens": 63000,
    "cache_creation_input_tokens": 0,
    "cache_read_input_tokens": 270000,
    "output_tokens": 1400
  }
}
```

The SDK calculates total usage as 63,000 + 0 + 270,000 + 1,400 = 334,400 tokens. However, the `cache_read_input_tokens` value includes accumulated reads from multiple internal API calls made by the server-side tool, not your actual conversation context. Your real context length might only be the 63,000 `input_tokens`, but the SDK calculates 334k and triggers compaction prematurely.

**Workarounds:**

* Use the [token counting](https://platform.claude.com/docs/en/build-with-claude/token-counting) endpoint to get accurate context length.
* Avoid compaction when using server-side tools extensively.

#### Tool use edge cases

When the SDK triggers compaction while a tool use response is pending, it removes the tool use block from the message history before generating the summary. After resuming from the summary, Claude reissues the tool call if it still needs it.

### Monitoring compaction

Understanding when compaction triggers helps you tune thresholds and verify expected behavior.

<Tabs>
  <Tab title="cURL">
    <Note>
      Compaction runs client-side in the SDK `tool_runner` helpers, so it has no direct HTTP equivalent. Use [server-side compaction](https://platform.claude.com/docs/en/build-with-claude/compaction) instead, which handles compaction on Anthropic’s servers.
    </Note>
  </Tab>

  <Tab title="CLI">
    <Note>
      The CLI does not include a `tool_runner` helper. Use [server-side compaction](https://platform.claude.com/docs/en/build-with-claude/compaction) instead, which handles compaction on Anthropic’s servers without SDK-side integration.
    </Note>
  </Tab>

  <Tab title="Python">
    <Note>
      In v1.0 and later, the Python SDK’s tool runner does not support `compaction_control`. Use [server-side compaction](https://platform.claude.com/docs/en/build-with-claude/compaction) instead.
    </Note>
  </Tab>

  <Tab title="TypeScript">
    The TypeScript SDK’s `toolRunner` supports compaction but does not log events. Detect compaction by watching `runner.params.messages.length` shrink between turns:

    ```typescript TypeScript
    let prevMsgCount = 0;
    for await (const message of runner) {
      const currMsgCount = runner.params.messages.length;
      if (currMsgCount < prevMsgCount) {
        console.log(`Compaction occurred: ${prevMsgCount} -> ${currMsgCount} messages`);
        console.log(`Input tokens after compaction: ${message.usage.input_tokens}`);
      }
      prevMsgCount = currMsgCount;
    }
    ```
  </Tab>

  <Tab title="C#">
    <Note>
      The C# SDK’s tool runner does not support `compaction_control`. Use [server-side compaction](https://platform.claude.com/docs/en/build-with-claude/compaction) instead.
    </Note>
  </Tab>

  <Tab title="Go">
    <Note>
      The Go SDK’s tool runner does not support `compaction_control`. Use [server-side compaction](https://platform.claude.com/docs/en/build-with-claude/compaction) instead.
    </Note>
  </Tab>

  <Tab title="Java">
    <Note>
      The Java SDK’s tool runner does not support `compaction_control`. Use [server-side compaction](https://platform.claude.com/docs/en/build-with-claude/compaction) instead.
    </Note>
  </Tab>

  <Tab title="PHP">
    <Note>
      The PHP SDK’s tool runner does not support `compaction_control`. Use [server-side compaction](https://platform.claude.com/docs/en/build-with-claude/compaction) instead.
    </Note>
  </Tab>

  <Tab title="Ruby">
    The Ruby SDK supports an `on_compact:` callback that fires when compaction occurs. Add it to your `compaction_control` configuration:

    ```ruby Ruby
    client = Anthropic::Client.new

    runner = client.beta.messages.tool_runner(
      model: "claude-opus-5-6",
      max_tokens: 1024,
      tools: [ReadFile.new],
      messages: [{ role: "user", content: "What's in config.json?" }],
      compaction_control: {
        enabled: true,
        context_token_threshold: 100000,
        on_compact: ->(tokens_before, tokens_after) do
          puts "Compaction occurred: #{tokens_before} -> #{tokens_after} tokens"
        end
      }
    )

    runner.each_message do |message|
      puts "Tokens: #{message.usage.input_tokens}"
    end
    ```
  </Tab>

  <Tab title="Rust">
    The Rust SDK has no tool runner, so it does not support `compaction_control`. Use [server-side compaction](https://platform.claude.com/docs/en/build-with-claude/compaction) instead.
  </Tab>
</Tabs>

### When to use compaction

**Good use cases:**

* Long-running agent tasks that process many files or data sources
* Research workflows that accumulate large amounts of information
* Multistep tasks with clear, measurable progress
* Tasks that produce artifacts (files, reports) that persist outside the conversation

**Less ideal use cases:**

* Tasks requiring precise recall of early conversation details
* Workflows using server-side tools extensively
* Tasks that need to maintain exact state across many variables

## Next steps

<CardGroup cols={2}>
  <Card title="Compaction" icon="arrows-clockwise" href="https://platform.claude.com/docs/en/build-with-claude/compaction">
    Manage long conversations with server-side compaction, the recommended strategy for most use cases.
  </Card>

  <Card title="Prompt caching" icon="database" href="https://platform.claude.com/docs/en/build-with-claude/prompt-caching">
    Reduce cost and latency by caching prompt prefixes, and learn how context editing interacts with the cache.
  </Card>
</CardGroup>

## Availability

Context editing is in beta on every model and eligible for zero data retention.

### API support

#### Claude API, [Amazon Bedrock](https://platform.claude.com/docs/en/build-with-claude/claude-in-amazon-bedrock), [Amazon Bedrock (bedrock-runtime)](https://platform.claude.com/docs/en/build-with-claude/claude-on-amazon-bedrock-legacy), [Claude Platform on AWS](https://platform.claude.com/docs/en/build-with-claude/claude-platform-on-aws), [Claude Models on Google Cloud (Anthropic managed)](https://platform.claude.com/docs/en/build-with-claude/claude-models-on-google-cloud/anthropic-managed), [Claude Models on Google Cloud (Google managed)](https://platform.claude.com/docs/en/build-with-claude/claude-models-on-google-cloud/google-managed), [Microsoft Foundry](https://platform.claude.com/docs/en/build-with-claude/claude-in-microsoft-foundry)

| API | Status | Models |
| ----- | ----- | ----- |
| [Messages API](https://platform.claude.com/docs/en/build-with-claude/working-with-messages) | Beta | [All models](https://platform.claude.com/docs/en/models/overview) |

### Required beta headers

[Beta headers overview](https://platform.claude.com/docs/en/api/beta-headers)

Beta headers allow you to access experimental features and new model capabilities before they become part of the standard API.

* `context-management-2025-06-27`

### Data handling

[Data handling overview](https://platform.claude.com/docs/en/manage-claude/api-and-data-retention#feature-eligibility)

| Item | Zero data retention | HIPAA |
| ----- | ----- | ----- |
| Status | Eligible (restrictions apply to [Covered Models](https://platform.claude.com/docs/en/manage-claude/api-and-data-retention#model-specific-data-retention-requirements)) | Not eligible |
| Details | Context edits (tool use clearing and thinking clearing) are applied in real time. | — |

Applicable endpoints:

* `/v1/messages` with `context_management`