---
title: Context windows
url: https://platform.claude.com/docs/en/build-with-claude/context-windows
description: Understand how the context window works, how extended thinking and tool use count toward it, and how to manage context as conversations grow.
---

As conversations grow, you’ll eventually approach context window limits. For long-running conversations and agentic workflows, [server-side compaction](https://platform.claude.com/docs/en/build-with-claude/compaction) is the primary strategy for context management.

## How the context window works

The “context window” refers to all the text a language model can reference when generating a response, including the response itself. This is different from the large corpus of data the language model was trained on, and instead represents a “working memory” for the model. A larger context window allows the model to handle more complex and lengthy prompts, but more context isn’t automatically better. As token count grows, accuracy and recall degrade, a phenomenon known as *context rot*. This makes curating what’s in context just as important as how much space is available.

<Tip>
  For more on why long contexts degrade and how to engineer around it, see [Effective context engineering](https://www.anthropic.com/engineering/effective-context-engineering-for-ai-agents).
</Tip>

The following diagram illustrates the standard context window behavior for API requests<sup>1</sup>:

<Frame>
  ![Diagram of turns accumulating in the context window until the conversation approaches the token limit](https://platform.claude.com/docs/images/context-window.svg)

  * 0 tokens
  * The context window starts empty; each turn's blocks fill it from here down
  * Turns
    * Turn 1
      * Turn 1 input
        * User message
      * Turn 1 output
        * Text response
      * The input and output of turn 1 become part of the input of turn 2
    * Turn 2
      * Turn 2 input
        * User message
        * Text response
        * User message
      * Turn 2 output
        * Text response
      * The input and output of turn 2 become part of the input of turn 3
    * Turn 3
      * Turn 3 input
        * User message
        * Text response
        * User message
        * Text response
        * User message
      * Turn 3 output
        * Text response
  * Context window
  * 1M (or 200k) tokens
  * The context window limit cuts off the output of turn 3
</Frame>

*<sup>1</sup> Chat interfaces such as [claude.ai](https://claude.ai/) can also manage the context window on a rolling “first in, first out” basis.*

* **Progressive token accumulation:** As the conversation advances through turns, each user message and assistant response accumulates within the context window, and previous turns are preserved completely.

* **Context window capacity:** The context window ([up to 1M tokens, depending on the model](https://platform.claude.com/docs/en/build-with-claude/context-windows#context-window-sizes-by-model)) holds the conversation history plus the new output Claude generates.

* **Input-output flow:** Each turn consists of:

  * **Input phase:** Contains all previous conversation history plus the current user message
  * **Output phase:** Generates a text response that becomes part of the input for the next turn

Everything in the request counts toward the context window: the system prompt, every message in `messages` (including tool results, images, and documents), and your tool definitions. The output Claude generates for the turn, including its extended thinking, counts too. Every response reports what the request consumed in its `usage` field. If you use [prompt caching](https://platform.claude.com/docs/en/build-with-claude/prompt-caching), the input count is split across `input_tokens`, `cache_read_input_tokens`, and `cache_creation_input_tokens`, and all three count toward the window. To estimate a request before you send it, use the [token counting API](https://platform.claude.com/docs/en/build-with-claude/token-counting).

## Context window sizes by model

Most Claude models have a 1M-token context window. To find your model’s context window and output limit, see the [All models](https://platform.claude.com/docs/en/models/overview#all-models) table.

Before you send a long request, consider its price and size:

* **Price:** Long-context requests are billed at [standard pricing](https://platform.claude.com/docs/en/about-claude/pricing#long-context-pricing), except on Claude Haiku 5.5, where prompts over 100,000 tokens cost more.
* **Size:** A single request can include up to 600 images or PDF pages (100 for models with a 200k-token context window). If you send many images or large documents, you might reach [request size limits](https://platform.claude.com/docs/en/api/overview#request-size-limits) before the token limit.

## The context window with thinking

With [thinking](https://platform.claude.com/docs/en/build-with-claude/thinking), all input and output tokens, including thinking tokens, count toward the context window limit, with a few nuances in multi-turn situations.

Thinking tokens are a subset of your `max_tokens` parameter, are billed as output tokens, and count toward rate limits. With [adaptive thinking](https://platform.claude.com/docs/en/build-with-claude/thinking), Claude determines its thinking allocation dynamically, so thinking token usage varies from request to request.

Whether thinking blocks from previous assistant turns stay in the context window depends on the model.

The API keeps previous thinking blocks by default on these models, where those blocks count toward the context window like any other input tokens:

* Claude Opus 4.5 and later Opus models
* Claude Sonnet 4.6 and later Sonnet models
* Claude Haiku 5.5
* Claude Fable 5.2, Claude Fable 5.1, and Claude Fable 5
* Claude Mythos 5.2, Claude Mythos 5.1, Claude Mythos 5, and Claude Mythos Preview

On earlier Opus and Sonnet models and all Haiku models through Claude Haiku 4.5, the API automatically strips previous thinking blocks from the conversation history when you pass them back. This preserves token capacity for conversation content. For the per-model defaults, see [blocks kept by model](https://platform.claude.com/docs/en/build-with-claude/thinking/reference/context-and-caching#blocks-kept-by-model). To override the default in either direction, use [thinking block clearing](https://platform.claude.com/docs/en/build-with-claude/context-editing#thinking-block-clearing).

The following diagram shows how tokens are managed when thinking is enabled on a model that strips previous thinking blocks:

<Frame>
  ![Thinking on a model that strips previous thinking: each turn's thinking is generated but not carried into later turns' input](https://platform.claude.com/docs/images/context-window-thinking.svg)

  * 0 tokens
  * The context window starts empty; each turn's blocks fill it from here down
  * Turns
    * Turn 1
      * Turn 1 input
        * System
        * User message
      * Turn 1 output
        * Thinking
        * Text response
      * The input and the text response of turn 1 become part of the input of turn 2; the thinking block does not
    * Turn 2
      * Turn 2 input
        * System
        * User message
        * Text response
        * User message
      * Turn 2 output
        * Thinking
        * Text response
      * The input and the text response of turn 2 become part of the input of turn 3; the thinking block does not
    * Turn 3
      * Turn 3 input
        * System
        * User message
        * Text response
        * User message
        * Text response
        * User message
      * Turn 3 output
        * Thinking
        * Text response
  * Context window
  * 1M (or 200k) tokens
  * The context window limit cuts off the output of turn 3
</Frame>

* **Stripping thinking blocks:** On models that strip previous thinking blocks, thinking blocks (shown in dark gray) are generated during each turn’s output phase but are not carried forward as input tokens for subsequent turns. You do not need to strip the thinking blocks yourself: if you pass them back, the Claude API strips them automatically.
* **Billing:** Thinking tokens are billed as output tokens once, when they are generated. On models that keep previous thinking blocks, the kept blocks are then part of later requests’ input and are billed as input tokens, like the rest of the conversation history.

<Note>
  You can read more about the context window and thinking in the [Thinking](https://platform.claude.com/docs/en/build-with-claude/thinking) guide.
</Note>

## The context window with thinking and tool use

The following diagram illustrates how tokens are managed when you combine thinking with tool use on a model that strips previous thinking blocks:

<Frame>
  ![Thinking with tools on a model that strips previous thinking: thinking stays with its tool result until the next user turn](https://platform.claude.com/docs/images/context-window-thinking-tools.svg)

  * 0 tokens
  * The context window starts empty; each turn's blocks fill it from here down
  * Turns
    * Turn 1
      * Turn 1 input
        * Tools
        * User message
      * Turn 1 output
        * Thinking
        * Text response
        * Tool use
      * The input and output of turn 1, including the thinking block, become part of the input of turn 2
    * Turn 2
      * Turn 2 input
        * Tools
        * User message
        * Thinking
        * Text response
        * Tool use
        * Tool result
      * Turn 2 output
        * Text response
      * The input and output of turn 2, without the thinking block, become part of the input of turn 3
    * Turn 3
      * Turn 3 input
        * Tools
        * User message
        * Text response
        * Tool use
        * Tool result
        * Text response
        * User message
      * Turn 3 output
        * Thinking
        * No text response due to truncation
  * Context window 1M (or 200k) tokens
  * The context window limit cuts off the output of turn 3 during its thinking block
</Frame>

<Steps>
  <Step title="First turn architecture">
    * **Input components:** Tools configuration and user message
    * **Output components:** Thinking + text response + tool use request
    * **Token calculation:** All input and output components count toward the context window, and all output components are billed as output tokens.
  </Step>

  <Step title="Tool result handling (turn 2)">
    * **Input components:** Every block in the first turn and the `tool_result`. Return the thinking block with the corresponding tool results.
    * **Output components:** After tool results have been passed back to Claude, Claude responds with only text (no additional thinking until the next `user` message, unless [interleaved thinking](https://platform.claude.com/docs/en/build-with-claude/thinking/interleaved) is enabled).
    * **Token calculation:** All input and output components count toward the context window, and all output components are billed as output tokens.
  </Step>

  <Step title="New user turn (turn 3)">
    * **Input components:** All inputs and the output from the previous turn are carried forward. The thinking block from the completed tool use cycle no longer has to stay in context: on models that strip previous thinking blocks, the API drops it automatically when you pass it back, and on models that keep previous thinking blocks, it stays unless you clear it with [thinking block clearing](https://platform.claude.com/docs/en/build-with-claude/context-editing#thinking-block-clearing). This is also where you add the next `user` turn.
    * **Output components:** Because there is a new `user` turn outside the tool use cycle, Claude generates a new thinking block and continues from there.
    * **Token calculation:** On models that strip previous thinking blocks, the previous thinking tokens no longer count toward the context window. All other previous blocks still count toward the context window, as does the thinking block in the current `assistant` turn.
  </Step>
</Steps>

* **Considerations for tool use with thinking:**

  * When you post tool results, include the entire unmodified thinking block that accompanies that tool request, including its signature.
  * The API uses cryptographic signatures to verify thinking block authenticity.

<Note>
  [Interleaved thinking](https://platform.claude.com/docs/en/build-with-claude/thinking/interleaved) lets Claude think between tool calls, including after it receives tool results. It is automatic when a request uses adaptive thinking. With manual extended thinking, support depends on the model: see [Interleaving by model](https://platform.claude.com/docs/en/build-with-claude/extended-thinking/reference#interleaving-by-model).
</Note>

For more information about using tools with thinking, see [Thinking with tool use](https://platform.claude.com/docs/en/build-with-claude/thinking/reference/tool-use).

To reduce the context consumed by the tool definitions themselves, see [Manage tool context](https://platform.claude.com/docs/en/agents-and-tools/tool-use/manage-tool-context), or defer tool definitions with the [tool search tool](https://platform.claude.com/docs/en/agents-and-tools/tool-use/tool-search-tool).

## Context awareness

Only Claude Sonnet 4.5 and Claude Haiku 4.5 have **context awareness:** these models track their remaining context window throughout a conversation. This lets the model manage long-running tasks against the space that remains rather than guess how many tokens are left. Context awareness is automatic: there is nothing for you to enable, and you never send the tags shown in this section yourself. The API injects them.

No other model receives these tags. To give a model an explicit budget, use [task budgets](https://platform.claude.com/docs/en/build-with-claude/task-budgets) on a [model that supports them](https://platform.claude.com/docs/en/build-with-claude/task-budgets#feature-availability). Task budgets are in beta.

Claude Sonnet 4.5 is retired on [Anthropic-operated platforms](https://platform.claude.com/docs/en/about-claude/model-deprecations#overview). For its retirement date and recommended replacement, see [Model deprecations](https://platform.claude.com/docs/en/about-claude/model-deprecations#2026-09-30-claude-sonnet-4-5-model). [Partner-operated platforms](https://platform.claude.com/docs/en/about-claude/model-deprecations#overview) set their own retirement schedules.

### How it works

In the system prompt of every request, the API gives Claude its total context window:

```xml
<budget:token_budget>200000</budget:token_budget>
```

This token budget matches the context window available to your request: 200k tokens on both models.

After each tool call, the API gives Claude an update on its remaining capacity:

```xml
<system_warning>Token usage: 35000/200000; 165000 remaining</system_warning>
```

Image tokens are included in these budgets.

<Tip>
  For agents that span multiple sessions, design your state artifacts so that context recovery is fast when a new session starts. The [memory tool’s multisession pattern](https://platform.claude.com/docs/en/agents-and-tools/tool-use/memory-tool#multisession-software-development-pattern) walks through a concrete approach. See also [Effective harnesses for long-running agents](https://www.anthropic.com/engineering/effective-harnesses-for-long-running-agents).
</Tip>

For prompting guidance on using context awareness, see [Prompting best practices](https://platform.claude.com/docs/en/build-with-claude/prompt-engineering/claude-prompting-best-practices#context-awareness-and-multiwindow-workflows).

## Manage context with compaction

If your conversations regularly approach context window limits, use [server-side compaction](https://platform.claude.com/docs/en/build-with-claude/compaction). Compaction automatically summarizes earlier parts of the conversation on the server, so the conversation can continue past the context window limit. It is available in beta for Claude 4.6 and later models and [Claude Mythos Preview](https://anthropic.com/glasswing).

For more specialized needs, [context editing](https://platform.claude.com/docs/en/build-with-claude/context-editing) offers additional strategies:

* **Tool result clearing:** Clear old tool results in agentic workflows
* **Thinking block clearing:** Manage thinking blocks from earlier turns

Cached prompt prefixes still occupy the context window: [prompt caching](https://platform.claude.com/docs/en/build-with-claude/prompt-caching) changes what you pay for those tokens, not whether they count.

## Context window overflow behavior

If the input alone already exceeds the model’s context window, the API returns a 400 `invalid_request_error` (“prompt is too long”) on every model.

On Claude 4.5 models and newer, if input tokens plus `max_tokens` exceeds the context window size, the API accepts the request. If generation then reaches the context window limit, it stops with `stop_reason: "model_context_window_exceeded"`. On earlier models, the API returns a [validation error](https://platform.claude.com/docs/en/api/errors) instead. To opt in to the `model_context_window_exceeded` behavior on those models, use the `model-context-window-exceeded-2025-08-26` beta header. See [Stop reasons and fallback](https://platform.claude.com/docs/en/build-with-claude/handling-stop-reasons) for details.

To stay within context window limits, use the [token counting API](https://platform.claude.com/docs/en/build-with-claude/token-counting) to estimate token usage before sending messages to Claude.

## Next steps

<CardGroup cols={2}>
  <Card title="Compaction" icon="stack" href="https://platform.claude.com/docs/en/build-with-claude/compaction">
    Server-side context compaction for managing long conversations that approach context window limits.
  </Card>

  <Card title="Context editing" icon="edit" href="https://platform.claude.com/docs/en/build-with-claude/context-editing">
    Automatically manage conversation context as it grows with context editing.
  </Card>

  <Card title="All models table" icon="scales" href="https://platform.claude.com/docs/en/models/overview#all-models">
    See the All models table for a list of context window sizes and input/output token pricing by model.
  </Card>

  <Card title="Thinking" icon="settings" href="https://platform.claude.com/docs/en/build-with-claude/thinking">
    Give Claude enhanced reasoning for complex tasks and control how thinking content is returned.
  </Card>
</CardGroup>