---
title: Message threads
url: https://platform.claude.com/docs/en/build-with-claude/message-threads
description: Give long-running agents a faster time to first token, especially in long conversations, by sending only the new messages on each request.
featureMetadata:
  status: beta
  betaHeader: message-threads-2026-08-12
  zdr:
    eligibility: not-eligible
    note: A thread's contents (the conversation, system prompt, and tools) are held in memory, encrypted under a server-managed key, never written to durable storage, and deleted no more than 1 hour after the thread's last use. Using this feature does not affect your use of other ZDR eligible features.
  supportedModels:
    - claude-fable-5-2
    - claude-mythos-5-2
    - claude-fable-5-1
    - claude-mythos-5-1
    - claude-fable-5
    - claude-mythos-5
    - claude-mythos-preview
    - claude-opus-5-6
    - claude-opus-5-5
    - claude-opus-5
    - claude-sonnet-5-6
    - claude-sonnet-5-5
    - claude-sonnet-5
    - claude-haiku-5-5
    - claude-haiku-4-5-20251001
    - claude-opus-4-8
    - claude-opus-4-7
    - claude-opus-4-6
    - claude-sonnet-4-6
    - claude-opus-4-5-20251101
  supportedPlatforms:
    Claude API: beta
    Claude Platform on AWS: beta
    Claude Models on Google Cloud (Anthropic managed): beta
    Microsoft Foundry: beta
---

With a message thread, requests are smaller, and time to first token stays lower and steadier as the conversation grows. Threads help most in long agent loops. Without a thread, every turn uploads the whole conversation again, and the API validates and tokenizes all of it again. With a thread, most of that work covers only the new turn.

A message thread keeps a conversation on the server for a short time. You send the full conversation, your system prompt, and your tools once. On each later turn, you send the new messages and the `id` of the previous response instead of the full conversation. The API rebuilds the conversation before it calls the model. You add the [`thread`](https://platform.claude.com/docs/en/api/beta/messages/create#create.thread) parameter and a beta header to a Messages API request. The response is the usual message.

<Note>
  Message threads are different from [session threads](https://platform.claude.com/docs/en/managed-agents/session-threads) in Claude Managed Agents.
</Note>

## How message threads work

* **Create.** Send your first request as you do today, with the full conversation, `system`, and `tools`. Add `"thread": {"type": "create"}` to the request. The API stores the conversation, including Claude’s reply, under the response `id`.
* **Continue.** Send only the messages since the previous response and add `"thread": {"type": "continue", "previous_message_id": "<previous id>"}`. Leave `system` and `tools` out of the request. The thread keeps the values from the create request. Use each new response `id` for the next turn.
* **Replay.** If the API can no longer continue the thread, a continue request returns a 404 error with the code `thread_not_found`. Send the full conversation, including your new messages, in a new create request with `system` and `tools`. Then, continue from the new response `id`. For the causes and the full steps, see [Recover when a thread can’t be continued](https://platform.claude.com/docs/en/build-with-claude/message-threads#recover). The SDK thread helper does this replay for you (see [How the SDK helper behaves](https://platform.claude.com/docs/en/build-with-claude/message-threads#sdk-helper-handles)).

Your application stays the source of truth for the conversation. Keep your own copy of every message and build the [replay path](https://platform.claude.com/docs/en/build-with-claude/message-threads#recover) from the start. No response to a create or a continue request says whether the API stored that turn. You find out on the next continue request. The SDK thread helper keeps this copy in memory while the helper object exists, and it saves the copy nowhere else. If the conversation has to outlive your process, keep your own copy.

### How long a thread lasts

A thread is best-effort and short-lived. Each time the API stores a response, it sets how long to keep the thread. You can’t set that time yourself.

* **Plan for 5 minutes.** Expect a thread to expire 5 minutes after the last response that the API stored.
* **Don’t rely on more.** The API might set a longer time. That time is at most 1 hour, and it might differ from one response to the next.
* **Be ready for less.** A thread might end within the 5 minutes.

You don’t need a timer. Send the continue request. If it returns `thread_not_found`, replay the conversation (see [Recover when a thread can’t be continued](https://platform.claude.com/docs/en/build-with-claude/message-threads#recover)).

Whatever time the API sets, it deletes every thread no more than 1 hour after its last use. See [Data retention](https://platform.claude.com/docs/en/build-with-claude/message-threads#data-retention).

## Use a thread with the SDK

The SDK has a thread helper that builds each request for you. Create the helper with the same fields as a Messages request. Then send one turn at a time. The helper keeps the full conversation in memory.

This example has two turns. The helper creates a thread on the first turn and continues it on the second, and it adds the beta header for you. The top-level `cache_control` is optional. It asks for prompt caching on each turn (see [Prompt caching on a thread](https://platform.claude.com/docs/en/build-with-claude/message-threads#prompt-caching)). Without it, each later turn still sends only the new messages, but nothing is cached unless you add cache breakpoints yourself.

<CodeGroup exclude="shell">
  ```python Python
  client = anthropic.Anthropic()

  # Create the helper. This call sends no request.
  thread = client.beta.messages.thread(
      model="claude-opus-5-6",
      max_tokens=1024,
      cache_control={"type": "ephemeral"},
      system="You are a support agent for Acme. Keep replies short.",
  )

  # Turn 1: the helper creates a thread and sends the full conversation
  thread.send({"role": "user", "content": "Hi! I have a question about an order."})

  # Turn 2: the helper continues the thread and sends only the new message
  second = thread.send(
      {"role": "user", "content": "How long does standard shipping usually take?"}
  )

  for block in second.content:
      if block.type == "text":
          print(block.text)
  ```

  ```typescript TypeScript
  const client = new Anthropic();

  // Create the helper. This call sends no request.
  const thread = client.beta.messages.thread({
    model: "claude-opus-5-6",
    max_tokens: 1024,
    cache_control: { type: "ephemeral" },
    system: "You are a support agent for Acme. Keep replies short."
  });

  // Turn 1: the helper creates a thread and sends the full conversation
  await thread.send({ role: "user", content: "Hi! I have a question about an order." });

  // Turn 2: the helper continues the thread and sends only the new message
  const second = await thread.send({
    role: "user",
    content: "How long does standard shipping usually take?"
  });

  for (const block of second.content) {
    if (block.type === "text") {
      console.log(block.text);
    }
  }
  ```

  ```csharp C#
  using Anthropic.Helpers.Beta;

  AnthropicClient client = new();

  // Create the helper. This call sends no request.
  var thread = client.Beta.Messages.Thread(
      new ThreadCreateParams
      {
          Model = Messages::Model.ClaudeOpus5_6,
          MaxTokens = 1024,
          Messages = [],
          CacheControl = new(),
          System = "You are a support agent for Acme. Keep replies short.",
      }
  );

  // Turn 1: the helper creates a thread and sends the full conversation
  await thread.Send(
      new BetaUserMessageParam { Content = "Hi! I have a question about an order." }
  );

  // Turn 2: the helper continues the thread and sends only the new message
  var second = await thread.Send(
      new BetaUserMessageParam { Content = "How long does standard shipping usually take?" }
  );

  foreach (var block in second.Content)
  {
      if (block.TryPickText(out var textBlock))
      {
          Console.WriteLine(textBlock.Text);
      }
  }
  ```

  ```go Go
  client := anthropic.NewClient()
  ctx := context.Background()

  // Create the helper. This call sends no request.
  thread := client.Beta.Messages.NewThread(anthropic.BetaMessageThreadCreateParams{
  	Model:        anthropic.ModelClaudeOpus5_6,
  	MaxTokens:    1024,
  	CacheControl: anthropic.NewBetaCacheControlEphemeralParam(),
  	System: []anthropic.BetaTextBlockParam{
  		{Text: "You are a support agent for Acme. Keep replies short."},
  	},
  })

  // Turn 1: the helper creates a thread and sends the full conversation
  _, err := thread.Send(ctx, anthropic.BetaMessageThreadSendParams{
  	Messages: []anthropic.BetaMessageParam{
  		anthropic.NewBetaUserMessage(anthropic.NewBetaTextBlock("Hi! I have a question about an order.")),
  	},
  })
  if err != nil {
  	panic(err)
  }

  // Turn 2: the helper continues the thread and sends only the new message
  second, err := thread.Send(ctx, anthropic.BetaMessageThreadSendParams{
  	Messages: []anthropic.BetaMessageParam{
  		anthropic.NewBetaUserMessage(anthropic.NewBetaTextBlock("How long does standard shipping usually take?")),
  	},
  })
  if err != nil {
  	panic(err)
  }

  for _, block := range second.Content {
  	if textBlock, ok := block.AsAny().(anthropic.BetaTextBlock); ok {
  		fmt.Println(textBlock.Text)
  	}
  }
  ```

  ```java Java
  var client = AnthropicOkHttpClient.fromEnv();

  // Create the helper. This call sends no request.
  var thread = client.beta().messages().thread(
      ThreadCreateParams.builder()
          .model(Model.CLAUDE_OPUS_5_6)
          .maxTokens(1024)
          .cacheControl(BetaCacheControlEphemeral.builder().build())
          .system("You are a support agent for Acme. Keep replies short.")
          .build()
  );

  // Turn 1: the helper creates a thread and sends the full conversation
  thread.send("Hi! I have a question about an order.");

  // Turn 2: the helper continues the thread and sends only the new message
  var second = thread.send("How long does standard shipping usually take?");

  second.content().stream()
      .flatMap(block -> block.text().stream())
      .forEach(textBlock -> IO.println(textBlock.text()));
  ```

  ```php PHP
  $client = new Client();

  // Create the helper. This call sends no request.
  $thread = $client->beta->messages->thread(
      maxTokens: 1024,
      model: Model::CLAUDE_OPUS_5_6,
      cacheControl: new BetaCacheControlEphemeral(),
      system: 'You are a support agent for Acme. Keep replies short.',
  );

  // Turn 1: the helper creates a thread and sends the full conversation
  $thread->send(['role' => 'user', 'content' => 'Hi! I have a question about an order.']);

  // Turn 2: the helper continues the thread and sends only the new message
  $second = $thread->send(['role' => 'user', 'content' => 'How long does standard shipping usually take?']);

  foreach ($second->content as $block) {
      if ($block instanceof \Anthropic\Beta\Messages\BetaTextBlock) {
          echo $block->text, PHP_EOL;
      }
  }
  ```

  ```ruby Ruby
  client = Anthropic::Client.new

  # Create the helper. This call sends no request.
  thread = client.beta.messages.thread(
    model: Anthropic::Model::CLAUDE_OPUS_5_6,
    max_tokens: 1024,
    cache_control: {type: "ephemeral"},
    system_: "You are a support agent for Acme. Keep replies short."
  )

  # Turn 1: the helper creates a thread and sends the full conversation
  thread.send_message({role: "user", content: "Hi! I have a question about an order."})

  # Turn 2: the helper continues the thread and sends only the new message
  second = thread.send_message({role: "user", content: "How long does standard shipping usually take?"})

  second.content.each do |block|
    puts block.text if block.type == :text
  end
  ```

  <CodeGroupItem language="Rust">
    The Rust SDK doesn’t have a thread helper. [Send the `thread` field yourself](https://platform.claude.com/docs/en/build-with-claude/message-threads#send-the-thread-field-yourself) instead.
  </CodeGroupItem>
</CodeGroup>

## Send the `thread` field yourself

Add the `thread` field to each request yourself. You can do this with cURL, with the CLI, or with an ordinary SDK request.

Send the `message-threads-2026-08-12` beta header on every request of a thread.

This example creates a thread on the first turn and continues it on the second. The top-level `cache_control` asks for prompt caching on each turn. Nothing is cached until the full conversation, together with `system` and `tools`, reaches the [minimum cacheable length](https://platform.claude.com/docs/en/build-with-claude/prompt-caching#cache-limitations).

<CodeGroup>
  ```bash cURL
  # Turn 1: send the full conversation and create a thread
  curl -sS --fail-with-body https://api.anthropic.com/v1/messages \
    -H "x-api-key: $ANTHROPIC_API_KEY" \
    -H "anthropic-version: 2026-10-21" \
    -H "anthropic-beta: message-threads-2026-08-12" \
    -H "content-type: application/json" \
    -d '{
      "model": "claude-opus-5-6",
      "max_tokens": 1024,
      "cache_control": {"type": "ephemeral"},
      "system": "You are a support agent for Acme. Keep replies short.",
      "messages": [{"role": "user", "content": "Hi! I have a question about an order."}],
      "thread": {"type": "create"}
    }'

  # Turn 2: send only the new message. Set message_id to the id of the turn 1 response.
  # Leave out system and tools: the thread keeps them.
  curl -sS --fail-with-body https://api.anthropic.com/v1/messages \
    -H "x-api-key: $ANTHROPIC_API_KEY" \
    -H "anthropic-version: 2026-10-21" \
    -H "anthropic-beta: message-threads-2026-08-12" \
    -H "content-type: application/json" \
    -d '{
      "model": "claude-opus-5-6",
      "max_tokens": 1024,
      "cache_control": {"type": "ephemeral"},
      "messages": [{"role": "user", "content": "How long does standard shipping usually take?"}],
      "thread": {"type": "continue", "previous_message_id": "'"$message_id"'"}
    }'
  ```

  ```bash CLI
  # Turn 1: send the full conversation and create a thread
  ant beta:messages create --beta message-threads-2026-08-12 <<'YAML'
  model: claude-opus-5-6
  max_tokens: 1024
  cache_control:
    type: ephemeral
  system: "You are a support agent for Acme. Keep replies short."
  messages:
    - role: user
      content: "Hi! I have a question about an order."
  thread:
    type: create
  YAML

  # Turn 2: send only the new message. Set message_id to the id of the turn 1 response.
  # Leave out system and tools: the thread keeps them.
  ant beta:messages create --beta message-threads-2026-08-12 <<YAML
  model: claude-opus-5-6
  max_tokens: 1024
  cache_control:
    type: ephemeral
  messages:
    - role: user
      content: "How long does standard shipping usually take?"
  thread:
    type: continue
    previous_message_id: $message_id
  YAML
  ```

  ```python Python
  client = anthropic.Anthropic()

  # Turn 1: send the full conversation and create a thread
  first = client.beta.messages.create(
      model="claude-opus-5-6",
      max_tokens=1024,
      cache_control={"type": "ephemeral"},
      system="You are a support agent for Acme. Keep replies short.",
      messages=[{"role": "user", "content": "Hi! I have a question about an order."}],
      thread={"type": "create"},
      betas=["message-threads-2026-08-12"],
  )

  # Turn 2: send only the new message and the id of the turn 1 response.
  # Leave out system and tools: the thread keeps them.
  second = client.beta.messages.create(
      model="claude-opus-5-6",
      max_tokens=1024,
      cache_control={"type": "ephemeral"},
      messages=[
          {"role": "user", "content": "How long does standard shipping usually take?"}
      ],
      thread={"type": "continue", "previous_message_id": first.id},
      betas=["message-threads-2026-08-12"],
  )

  for block in second.content:
      if block.type == "text":
          print(block.text)
  ```

  ```typescript TypeScript
  const client = new Anthropic();

  // Turn 1: send the full conversation and create a thread
  const first = await client.beta.messages.create({
    model: "claude-opus-5-6",
    max_tokens: 1024,
    cache_control: { type: "ephemeral" },
    system: "You are a support agent for Acme. Keep replies short.",
    messages: [{ role: "user", content: "Hi! I have a question about an order." }],
    thread: { type: "create" },
    betas: ["message-threads-2026-08-12"]
  });

  // Turn 2: send only the new message and the id of the turn 1 response.
  // Leave out system and tools: the thread keeps them.
  const second = await client.beta.messages.create({
    model: "claude-opus-5-6",
    max_tokens: 1024,
    cache_control: { type: "ephemeral" },
    messages: [{ role: "user", content: "How long does standard shipping usually take?" }],
    thread: { type: "continue", previous_message_id: first.id },
    betas: ["message-threads-2026-08-12"]
  });

  for (const block of second.content) {
    if (block.type === "text") {
      console.log(block.text);
    }
  }
  ```

  ```csharp C#
  AnthropicClient client = new();

  // Turn 1: send the full conversation and create a thread
  var first = await client.Beta.Messages.Create(
      new()
      {
          Model = Messages::Model.ClaudeOpus5_6,
          MaxTokens = 1024,
          CacheControl = new(),
          System = "You are a support agent for Acme. Keep replies short.",
          Messages =
          [
              new BetaUserMessageParam { Content = "Hi! I have a question about an order." },
          ],
          Thread = new BetaThreadCreateParams(),
          Betas = [AnthropicBeta.MessageThreads2026_08_12],
      }
  );

  // Turn 2: send only the new message and the id of the turn 1 response.
  // Leave out System and Tools: the thread keeps them.
  var second = await client.Beta.Messages.Create(
      new()
      {
          Model = Messages::Model.ClaudeOpus5_6,
          MaxTokens = 1024,
          CacheControl = new(),
          Messages =
          [
              new BetaUserMessageParam { Content = "How long does standard shipping usually take?" },
          ],
          Thread = new BetaThreadContinueParams(first.ID),
          Betas = [AnthropicBeta.MessageThreads2026_08_12],
      }
  );

  foreach (var block in second.Content)
  {
      if (block.TryPickText(out var textBlock))
      {
          Console.WriteLine(textBlock.Text);
      }
  }
  ```

  ```go Go
  client := anthropic.NewClient()
  ctx := context.Background()

  // Turn 1: send the full conversation and create a thread
  threadCreate := anthropic.NewBetaThreadCreateParams()
  first, err := client.Beta.Messages.New(ctx, anthropic.BetaMessageNewParams{
  	Model:        anthropic.ModelClaudeOpus5_6,
  	MaxTokens:    1024,
  	CacheControl: anthropic.NewBetaCacheControlEphemeralParam(),
  	System: []anthropic.BetaTextBlockParam{
  		{Text: "You are a support agent for Acme. Keep replies short."},
  	},
  	Messages: []anthropic.BetaMessageParam{
  		anthropic.NewBetaUserMessage(anthropic.NewBetaTextBlock("Hi! I have a question about an order.")),
  	},
  	Thread: anthropic.BetaMessageThreadParamUnion{OfCreate: &threadCreate},
  	Betas:  []anthropic.AnthropicBeta{anthropic.AnthropicBetaMessageThreads2026_08_12},
  })
  if err != nil {
  	panic(err)
  }

  // Turn 2: send only the new message and the id of the turn 1 response.
  // Leave out System and Tools: the thread keeps them.
  second, err := client.Beta.Messages.New(ctx, anthropic.BetaMessageNewParams{
  	Model:        anthropic.ModelClaudeOpus5_6,
  	MaxTokens:    1024,
  	CacheControl: anthropic.NewBetaCacheControlEphemeralParam(),
  	Messages: []anthropic.BetaMessageParam{
  		anthropic.NewBetaUserMessage(anthropic.NewBetaTextBlock("How long does standard shipping usually take?")),
  	},
  	Thread: anthropic.BetaMessageThreadParamOfContinue(first.ID),
  	Betas:  []anthropic.AnthropicBeta{anthropic.AnthropicBetaMessageThreads2026_08_12},
  })
  if err != nil {
  	panic(err)
  }

  for _, block := range second.Content {
  	if textBlock, ok := block.AsAny().(anthropic.BetaTextBlock); ok {
  		fmt.Println(textBlock.Text)
  	}
  }
  ```

  ```java Java
  var client = AnthropicOkHttpClient.fromEnv();

  // Turn 1: send the full conversation and create a thread
  var first = client.beta().messages().create(
      MessageCreateParams.builder()
          .model(Model.CLAUDE_OPUS_5_6)
          .maxTokens(1024)
          .cacheControl(BetaCacheControlEphemeral.builder().build())
          .system("You are a support agent for Acme. Keep replies short.")
          .addUserMessage("Hi! I have a question about an order.")
          .thread(BetaThreadCreateParams.builder().build())
          .addBeta(AnthropicBeta.MESSAGE_THREADS_2026_08_12)
          .build()
  );

  // Turn 2: send only the new message and the id of the turn 1 response.
  // Leave out system and tools: the thread keeps them.
  var second = client.beta().messages().create(
      MessageCreateParams.builder()
          .model(Model.CLAUDE_OPUS_5_6)
          .maxTokens(1024)
          .cacheControl(BetaCacheControlEphemeral.builder().build())
          .addUserMessage("How long does standard shipping usually take?")
          .continueThread(first.id())
          .addBeta(AnthropicBeta.MESSAGE_THREADS_2026_08_12)
          .build()
  );

  second.content().stream()
      .flatMap(block -> block.text().stream())
      .forEach(textBlock -> IO.println(textBlock.text()));
  ```

  ```php PHP
  $client = new Client();

  // Turn 1: send the full conversation and create a thread
  $first = $client->beta->messages->create(
      model: Model::CLAUDE_OPUS_5_6,
      maxTokens: 1024,
      cacheControl: new BetaCacheControlEphemeral(),
      system: 'You are a support agent for Acme. Keep replies short.',
      messages: [
          ['role' => 'user', 'content' => 'Hi! I have a question about an order.'],
      ],
      thread: BetaThreadCreateParams::with(),
      betas: ['message-threads-2026-08-12'],
  );

  // Turn 2: send only the new message and the id of the turn 1 response.
  // Leave out system and tools: the thread keeps them.
  $second = $client->beta->messages->create(
      model: Model::CLAUDE_OPUS_5_6,
      maxTokens: 1024,
      cacheControl: new BetaCacheControlEphemeral(),
      messages: [
          ['role' => 'user', 'content' => 'How long does standard shipping usually take?'],
      ],
      thread: BetaThreadContinueParams::with(previousMessageID: $first->id),
      betas: ['message-threads-2026-08-12'],
  );

  foreach ($second->content as $block) {
      if ($block instanceof \Anthropic\Beta\Messages\BetaTextBlock) {
          echo $block->text, PHP_EOL;
      }
  }
  ```

  ```ruby Ruby
  client = Anthropic::Client.new

  # Turn 1: send the full conversation and create a thread
  first = client.beta.messages.create(
    model: Anthropic::Model::CLAUDE_OPUS_5_6,
    max_tokens: 1024,
    cache_control: {type: "ephemeral"},
    system_: "You are a support agent for Acme. Keep replies short.",
    messages: [{role: "user", content: "Hi! I have a question about an order."}],
    thread: {type: "create"},
    betas: ["message-threads-2026-08-12"]
  )

  # Turn 2: send only the new message and the id of the turn 1 response.
  # Leave out system_ and tools: the thread keeps them.
  second = client.beta.messages.create(
    model: Anthropic::Model::CLAUDE_OPUS_5_6,
    max_tokens: 1024,
    cache_control: {type: "ephemeral"},
    messages: [{role: "user", content: "How long does standard shipping usually take?"}],
    thread: {type: "continue", previous_message_id: first.id},
    betas: ["message-threads-2026-08-12"]
  )

  second.content.each do |block|
    puts block.text if block.type == :text
  end
  ```

  ```rust Rust
  let client = Client::from_env()?;

  // Turn 1: send the full conversation and create a thread
  let greeting = BetaMessageParam::user("Hi! I have a question about an order.");
  let params = MessageCreateParams::builder()
      .model(Model::ClaudeOpus5_6)
      .max_tokens(1024)
      .messages([greeting])
      .cache_control(BetaCacheControl::ephemeral())
      .system("You are a support agent for Acme. Keep replies short.")
      .thread(BetaMessageThreadParam::create())
      .add_beta(AnthropicBeta::MessageThreads2026_08_12)
      .build();
  let first = client.beta().messages().create(params).await?;

  // Turn 2: send only the new message and the id of the turn 1 response.
  // Leave out system and tools: the thread keeps them.
  let question = BetaMessageParam::user("How long does standard shipping usually take?");
  let params = MessageCreateParams::builder()
      .model(Model::ClaudeOpus5_6)
      .max_tokens(1024)
      .messages([question])
      .cache_control(BetaCacheControl::ephemeral())
      .thread(BetaMessageThreadParam::continue_from(first.id))
      .add_beta(AnthropicBeta::MessageThreads2026_08_12)
      .build();
  let second = client.beta().messages().create(params).await?;
  println!("{}", second.text());
  ```
</CodeGroup>

## What to send on each request

A field’s group sets when you send it and whether it can change:

| Group | Fields | Rule |
| ----- | ----- | ----- |
| Create-only | `system`, `tools` | Send them on the create request only, with any `cache_control` breakpoints on them. Sending either one on a continue request, even as `null`, returns a 400 error. |
| Fixed | `model`, `tool_choice`, `thinking`, `mcp_servers` (apart from each server’s authorization token), `context_management`, `output_config`, the `skills` in `container`, the top-level `cache_control`, and the set of betas in the `anthropic-beta` header | Send them on every request of the thread, with the same values as on the create request. A different value returns a 400 error with the code `thread_fingerprint_mismatch`, and the error message names the fields that differ. |
| Free | `max_tokens`, `stop_sequences`, `stream`, `metadata`, `service_tier`, and other fields not named on this page | These can change from turn to turn. |

The API does not store MCP server URLs, MCP authorization tokens, or the container `id`. Send `mcp_servers` and `container` on every request that uses them. An MCP authorization token can change between requests.

The SDK thread helper leaves `system` and `tools` out of continue requests for you and sends the fixed fields again on every turn.

If you use [server-side fallback](https://platform.claude.com/docs/en/build-with-claude/refusals-and-fallback/server-side-fallback), send the `fallbacks` field on every request of a thread or on none. See [Use fallbacks with a thread](https://platform.claude.com/docs/en/build-with-claude/message-threads#fallbacks).

### Send only the new messages

On a continue request, send only the new messages. They usually start with a `user` message, which holds your next user turn or the `tool_result` blocks that answer a `tool_use` in the previous response.

The API doesn’t check your messages against the ones it already has. A message you send again can appear twice in the conversation, or the request can return an error. For example, a continue request that starts with the previous response returns an error.

A thread is append-only, and each response `id` can be continued once. Always continue from the latest response `id` of the thread. To edit or branch an earlier message, start a new thread with a create request. To replace earlier turns with a summary, see [Compact a conversation](https://platform.claude.com/docs/en/build-with-claude/message-threads#compaction).

If a response stops with [`stop_reason: "pause_turn"`](https://platform.claude.com/docs/en/build-with-claude/handling-stop-reasons#pause-turn), resume it with a continue request from that response’s `id` and an empty `messages` list (`"messages": []`). If that request returns a 404 error, replay the full conversation, including the paused response, in a new create request. Don’t send a new `user` message while the turn is paused: the API rejects it. With the SDK thread helper, call `send()` (go, csharp: `Send()`; ruby: `send_message()`) with no messages: the helper sends this request and replays on a 404 error.

If the request enables Resumable Messages, which are in beta, other steps apply after a `max_tokens`, `server_timeout`, or `pause_turn` stop. Follow [Message threads](https://platform.claude.com/docs/en/build-with-claude/resumption-special-cases#message-threads) in Resumable Messages with other features.

### Change a create-only or fixed field

To change a create-only or fixed field, start a new thread: send the full conversation in a create request with the new values.

If you [change `system` or `tools`](https://platform.claude.com/docs/en/build-with-claude/preserved-thinking/prefix-checks#what-counts-as-an-edit) on a [model with preserved thinking](https://platform.claude.com/docs/en/build-with-claude/preserved-thinking/prefix-checks#outcomes), the conversation’s existing `thinking` and `redacted_thinking` blocks become invalid. Sending them can return a [“bound to a different conversation” 400 error](https://platform.claude.com/docs/en/api/errors#thinking-block-conversation-mismatch), so leave them out of the create request and any later replay. The model then answers without that earlier reasoning.

## Prompt caching on a thread

A thread does not cache your prompt for you. [Prompt caching](https://platform.claude.com/docs/en/build-with-claude/prompt-caching) works as it does without a thread: you choose where the cache breakpoints go.

To cache each turn, send a top-level `cache_control` on every request of the thread as in the earlier example. The API applies it to the last block of each request’s `messages` that can be cached. Each turn then reads the earlier conversation from the cache and writes the new turn to it. The top-level `cache_control` is a fixed field: send the same value on every request.

You can also place `cache_control` breakpoints on blocks yourself:

* Breakpoints that you send on the create request keep working on every later turn if they are on `tools`, on `system`, or on a message block before the last one. A breakpoint on the last block of a request’s `messages` writes the cache on that request. To cache each new turn, send a breakpoint on every request. A request without a breakpoint might still read part of the conversation from the cache.
* You can’t move or remove a breakpoint after you send it, because a continue request can’t send an earlier message again.
* A request with `thread` can carry at most 4 `cache_control` breakpoints. The top-level `cache_control` counts as one. Breakpoints on the `system` and `tools` of the create request count again on every continue request. Breakpoints on earlier stored messages do not count. One breakpoint too many returns a 400 error with the code `thread_unsupported_request`.
* If you place breakpoints on message blocks yourself, remove them from earlier messages and keep one on the last block when you replay the conversation in a new create request. The request then stays within the limit of 4.

## Streaming

Threads work with [streaming](https://platform.claude.com/docs/en/build-with-claude/streaming). The response `id` arrives in the `message_start` event, but continue from it only after you receive the `message_stop` event. A continue request sent earlier can return a 404 error.

If the stream of a continue request drops before `message_stop`, send the same continue request again. If that request returns a `thread_already_continued` or `thread_continue_in_flight` error, replay the full conversation in a new create request.

Your connection might have dropped while the server was still generating the response or after the server saved it. That is why the API can reject the retry. Replaying your exact copy is safe.

The SDK thread helper doesn’t retry the continue request after a dropped stream. See [How the SDK helper behaves](https://platform.claude.com/docs/en/build-with-claude/message-threads#sdk-helper-handles).

## Recover when a thread can’t be continued

A continue request returns a 404 error with `error.details.error_code` set to `thread_not_found` when the API can’t continue the thread. The response does not say why. The causes include the following:

* The thread expired.
* The API served the previous turn but did not store it. For example, the API does not store a response that ends in a tool call cut off by `max_tokens`.
* A fallback model wrote the previous response. See [Use fallbacks with a thread](https://platform.claude.com/docs/en/build-with-claude/message-threads#fallbacks).
* The previous response is still generating.
* The request comes from a different organization or workspace.
* The request comes from a different user or service account from the one that created the thread. A thread created with a [workspace key (legacy)](https://platform.claude.com/docs/en/manage-claude/api-keys#key-types) stays with that key, so use the same key for the whole thread.
* The request adds, changes, or leaves out a `passthrough` user profile ID compared with the create request. If that was a mistake, correct the ID and retry, because a replay [can lose earlier thinking blocks](https://platform.claude.com/docs/en/manage-claude/user-profiles/attribute-requests#if-the-id-changes-during-a-conversation).
* The new messages add something that the stored conversation can’t take. For example, the first image in a conversation that had none can return this error. With [async tools](https://platform.claude.com/docs/en/agents-and-tools/tool-use/async-tools), so can a `tool_result` block with `status: "running"` or a later `tool_result` block for such a call. [Async tools on a message thread](https://platform.claude.com/docs/en/agents-and-tools/tool-use/async-tools-with-other-features#async-tools-on-a-message-thread) lists the cases.
* The previous response contains a `compaction` block, or the new messages contain one that has a summary. See [Message threads in Compaction at a token threshold](https://platform.claude.com/docs/en/build-with-claude/compaction-threshold#message-threads).

To recover, follow these steps:

1. If earlier messages in your own copy of the conversation carry `cache_control` breakpoints, remove them (see [Prompt caching on a thread](https://platform.claude.com/docs/en/build-with-claude/message-threads#prompt-caching)).
2. Send the full conversation from your copy in a new create request with `system` and `tools`. Leave out a response that stopped with `schema_enforcement_failed`.
3. Continue from the new response `id`.

The SDK thread helper sends this create request once by itself. When it does, it leaves out the `cache_control` breakpoints of earlier turns. This request can include a response that stopped with `schema_enforcement_failed`, so see [After output that doesn’t match](https://platform.claude.com/docs/en/build-with-claude/message-threads#after-output-that-does-not-match) first.

If a fallback model wrote the previous response, see [Use fallbacks with a thread](https://platform.claude.com/docs/en/build-with-claude/message-threads#fallbacks).

With async tools, the new messages might have a `tool_result` block with `status: "running"` or a later block for such a call. If so, send them with the conversation in step 2 because a create request accepts every result that a request without `thread` accepts. Such a block in a later request can return the error again even right after a replay. That doesn’t always mean that the API couldn’t store the conversation: [Async tools on a message thread](https://platform.claude.com/docs/en/agents-and-tools/tool-use/async-tools-with-other-features#async-tools-on-a-message-thread) lists the cases.

Some of these causes depend on who sends the request. To rule them out, use the same workspace and the same API key, user, or service account for every request of a thread. Send the same `passthrough` user profile ID on all of those requests or on none. On Claude Platform on AWS, sign every request of a thread with credentials for the IAM role or IAM user that created the thread.

A request for a model that does not exist also returns a 404 error, so check `error.details.error_code` before you replay.

If a continue request still returns a 404 error right after you replay, the API might be unable to store that conversation (for example, a very large one). Send it without `thread`. The SDK thread helper does this when you create it with `unsupported_request_behavior` (typescript, java, php: `unsupportedRequestBehavior`; go, csharp: `UnsupportedRequestBehavior`) set to `continue_unthreaded` (ruby: `:continue_unthreaded`; java: `CONTINUE_UNTHREADED`; csharp: `ContinueUnthreaded`; go: `BetaMessageThreadUnsupportedRequestBehaviorContinueUnthreaded`). Otherwise, the helper replays on every turn.

### After a refusal

When a response has `stop_reason: "refusal"`, do not continue the thread. The API might already hold the refused turn, and a continue request can’t remove it. Start a new thread with a create request that leaves out or rephrases the turn that led to the refusal. See [Refusals and fallback](https://platform.claude.com/docs/en/build-with-claude/refusals-and-fallback). The SDK thread helper does this for you: it doesn’t keep the refused turn, and its next turn starts a new thread.

If the response contains a `compaction` block, the summary was refused and the API stored nothing, so this section doesn’t apply. See [When a thread gets no summary](https://platform.claude.com/docs/en/build-with-claude/compaction-threshold#when-a-thread-gets-no-summary).

### After output that doesn’t match

In rare cases, a response might not match your schema. On models later than Claude 5.5, it can stop with [`schema_enforcement_failed`](https://platform.claude.com/docs/en/build-with-claude/structured-outputs/troubleshooting#schema-enforcement-failed), or with an `error` event if a stream has already sent part of a strict tool call. Don’t run the response’s tool calls, and don’t continue the thread, even if the API stored the response. Do the same after a dropped stream with a strict tool or a JSON output format.

Start a new thread with a create request that leaves out the response and ends with your last message. The SDK thread helper can keep the response. If its params end with that `assistant` message, remove it from `messages` before you create the new thread. See [Other helper methods](https://platform.claude.com/docs/en/build-with-claude/message-threads#sdk-helper-more).

### Use fallbacks with a thread

[Server-side fallback](https://platform.claude.com/docs/en/build-with-claude/refusals-and-fallback/server-side-fallback) is available with threads on the Claude API. Decide when you create the thread: send `fallbacks` on every request of the thread or on none. The value of `fallbacks` can change between requests. A continue request that adds or drops `fallbacks` returns a 400 error with the code `thread_fingerprint_mismatch`.

A thread keeps one model, so the API doesn’t store a turn that a fallback model wrote. You get the response as usual, but you can’t continue from its `id`. After each response, follow these steps:

1. If `stop_reason` is `"refusal"`, follow [After a refusal](https://platform.claude.com/docs/en/build-with-claude/message-threads#after-a-refusal). If it’s `"schema_enforcement_failed"`, follow [After output that doesn’t match](https://platform.claude.com/docs/en/build-with-claude/message-threads#after-output-that-does-not-match).

2. Otherwise, look for a `fallback_message` entry in `usage.iterations`. On a stream, read it from the final `message_delta` event. If there is none, continue the thread as usual.

3. If there is one, a fallback model wrote the response. Send the full conversation, including that response and your next message, in a new create request. Keep the `server-side-fallback-2026-07-01` beta header on it. Choose one of these two requests:

   * **The same request again.** Keep `model`, `fallbacks`, and your other parameters unchanged, as the SDK thread helper does. If the model you requested answers, the API stores the new thread. If a fallback model answers, repeat this step on the next turn. With [sticky routing](https://platform.claude.com/docs/en/build-with-claude/refusals-and-fallback/server-side-fallback/responses#sticky-routing), you might send the full conversation on every turn.
   * **A new thread on the fallback model.** Set `model` to the `model` in that `fallback_message` entry, leave `fallbacks` out, and use parameters that this model accepts. The API stores this thread at once, and it stays on the fallback model. The fallback attempt might have run with different settings from the ones you sent, so the API might reject values copied from your first request.

4. Go back to step 1 with the response to that request. When it has no `fallback_message` entry, continue the new thread from its `id`.

[Sticky routing](https://platform.claude.com/docs/en/build-with-claude/refusals-and-fallback/server-side-fallback/responses#sticky-routing) starts after a request falls back (a create request or a request without `thread`). For about an hour, it might send later create requests for the same conversation that include `fallbacks` straight to the fallback model without trying the model you requested. The API stores none of those turns, and each answered one restarts the hour. A continue request never starts this routing and never uses it. Sticky routing doesn’t apply if your organization or workspace uses zero data retention or customer-managed encryption keys.

If the API can’t rebuild a thread’s conversation for a fallback model, it skips that model without an error. For example, it might skip Claude Opus 5.5 on a Claude Opus 5.6 thread or Claude Sonnet 5.5 on a Claude Sonnet 5.6 thread. If the model you requested refuses and no fallback model is left, you get that refusal. To fall back to a skipped model, send the full conversation without a thread.

## Compact a conversation

A thread is append-only, so you can’t replace its earlier turns with a summary. To compact a conversation, start a new thread from the summary. You can write the summary in your code, or the API can write it when the conversation reaches a token threshold:

* **Write your own summary.** Write the summary in your code and send it as an ordinary message in a new create request with `system` and `tools`. This approach needs no extra beta header. It works on every model and platform that supports threads.
* **Use compaction at a token threshold.** On the Claude API, Claude Platform on AWS, and Claude in Microsoft Foundry, a thread accepts one form of the `compact_20260112` edit. For the steps and the limits, see [Message threads in Compaction at a token threshold](https://platform.claude.com/docs/en/build-with-claude/compaction-threshold#message-threads).

[Compaction on demand](https://platform.claude.com/docs/en/build-with-claude/compaction-on-demand) is not available with threads (see [Features that threads don’t support](https://platform.claude.com/docs/en/build-with-claude/message-threads#unsupported)).

## How the SDK helper behaves

What the helper does for you:

* Adds the `message-threads-2026-08-12` beta header to every request that uses the thread.
* Creates a thread on the first turn and continues it after that, sending only the new messages and leaving out `system` and `tools`.
* Replays the full conversation once in a new create request when a continue request returns `thread_not_found`, `thread_already_continued`, or `thread_continue_in_flight`.
* Resumes a `pause_turn` response when you call `send()` (go, csharp: `Send()`; ruby: `send_message()`) with no messages.
* Starts a new thread after a refusal. You get the `stop_reason: "refusal"` response as usual, but the helper doesn’t keep that turn: it takes back the messages you gave to that call. Messages that you added with `thread.append(...)` (csharp, go: `thread.Append(...)`; php: `$thread->append(...)`) or gave when you created the helper stay staged. Your next turn sends them in a new create request with the conversation from before the refused turn. Send a rephrased message or, if a staged message led to the refusal, start a new thread from the params without that message.
* Sends a new create request after a response from a fallback model. When a response has a `fallback_message` entry in `usage.iterations`, the helper keeps the response and sends the full conversation in a new create request on the next turn. It doesn’t wait for a 404 error. That request keeps the `model` and `fallbacks` that you set.
* Leaves out the `cache_control` breakpoints of earlier turns whenever it sends those turns again (for example, in a replay or in the first turn of a fork). Your newest messages, `system`, `tools`, and the top-level `cache_control` go out as you gave them.

What you handle yourself:

* **Fallbacks.** While the API keeps answering from a fallback model, the helper sends the full conversation in a new create request on every turn because the API stores none of those turns. The helper goes back to continue requests after a response from the model that you requested. To move the conversation to the fallback model instead, start a new thread from the params with that `model` and without `fallbacks` as in [Use fallbacks with a thread](https://platform.claude.com/docs/en/build-with-claude/message-threads#fallbacks).
* **Dropped streams.** If a stream ends partway through a response, the helper keeps the finished blocks and any text that arrived, and the next turn sends the full conversation in a new create request. The helper doesn’t retry by itself: to resend the interrupted turn instead, call `send()` (go, csharp: `Send()`; ruby: `send_message()`) with no messages. If the kept part ends in tool calls, answer them in your next message. With a strict tool or a JSON output format, don’t run those calls. Follow [After output that doesn’t match](https://platform.claude.com/docs/en/build-with-claude/message-threads#after-output-that-does-not-match) instead. If you stop reading a stream after it shows `stop_reason: "refusal"`, the helper treats that turn as a refusal.
* **Compaction at a token threshold.** After a response with `stop_reason: "compaction"`, the helper’s next turn gets a 404 error. It then replays the full conversation, including the block, in a new create request, or stops using `thread` (see **Other errors**). A replay has messages before the block, so the API might not store it. If it doesn’t, the helper replays on every turn or stops using `thread`. To send only the summary, start a new thread from the params, with `messages` set to an `assistant` message that contains only the block. First, check that the block’s `content` is not `null`. If `stop_reason` is `"refusal"`, the helper takes back the messages that you gave to that call, so include them in your next request. See [Message threads in Compaction at a token threshold](https://platform.claude.com/docs/en/build-with-claude/compaction-threshold#message-threads).
* **Other errors.** `thread_fingerprint_mismatch` and `thread_unsupported_request` errors reach your code. To carry on without `thread` after a `thread_unsupported_request` error, create the helper with `unsupported_request_behavior` (typescript, java, php: `unsupportedRequestBehavior`; go, csharp: `UnsupportedRequestBehavior`) set to `continue_unthreaded` (ruby: `:continue_unthreaded`; java: `CONTINUE_UNTHREADED`; csharp: `ContinueUnthreaded`; go: `BetaMessageThreadUnsupportedRequestBehaviorContinueUnthreaded`). With that setting, the helper also stops using `thread` when the first continue request after a replay returns `thread_not_found` again. The API might be unable to store that conversation. Without that setting, the helper replays on every turn. A tool runner that creates its own thread uses that setting by default.
* **Async tools.** The helper’s replay resends two kinds of block as you sent them: a `tool_result` block with `status: "running"` and a later block for such a call. A call to the helper can fail before a response starts, for example, with an API error. The helper then drops the messages you gave to that call, so send them again.

The SDK’s beta tool runner also uses a thread by default. You can turn off this default when you create the runner.

### Other helper methods

| To do this | Use |
| ----- | ----- |
| Stream a turn | `thread.stream(...)` (csharp: `thread.SendStreaming(...)`; go: `thread.SendStreaming(ctx, params)`; java: `thread.sendStreaming(...)`; php: `$thread->sendStream(...)`) |
| Finished response of a streamed turn | `stream.get_final_message()` (typescript: `stream.finalMessage()`; csharp: `thread.LastMessage`; go: `thread.LastMessage()`; java: `thread.lastMessage()`; php: `$thread->lastMessage()`; ruby: `stream.accumulated_message`) |
| Full conversation | `thread.messages` (csharp: `thread.Messages`; go: `thread.Messages()`; java: `thread.messages()`; php: `$thread->messages()`) |
| Response `id` that the next turn continues from | `thread.previous_message_id` (typescript: `thread.previousMessageId`; csharp: `thread.PreviousMessageID`; go: `thread.PreviousMessageID()`; java: `thread.previousMessageId()`; php: `$thread->previousMessageId()`) |
| Add messages without sending | `thread.append(...)` (csharp, go: `thread.Append(...)`; php: `$thread->append(...)`) |
| Change fields for later turns | `thread.update(...)` (csharp: `thread.Update(p => p with { ... })`; go: `thread.Params.MaxTokens = ...`; java: `thread.update(b -> ...)`; php: `$thread->update([...])`) |
| Copy the thread | `thread.fork()` (csharp, go: `thread.Fork()`; php: `$thread->fork()`; ruby: `thread.fork`) |
| Fields and conversation to start a new thread | `thread.params` (csharp, go: `thread.Params`; java: `thread.params()`; php: `$thread->params()`) |
| Tool runner on this thread | `thread.tool_runner()` (typescript, java: `thread.toolRunner()`; csharp: `thread.ToolRunner(tools)`; go: `thread.NewToolRunner(tools)`; php: `$thread->toolRunner()`; ruby: `thread.tool_runner`) |
| Tool runner without a thread | `tool_runner(..., thread=False)` (typescript: `toolRunner({ ..., thread: false })`; csharp: `ToolRunner(parameters, tools, thread: false)`; go: `BetaToolRunnerParams{DisableThread: true}`; java: `ToolRunnerCreateParams.builder().thread(false)`; php: `toolRunner(..., thread: false)`; ruby: `tool_runner(..., thread: false)`) |

**Streaming.** The helper records the response when the stream reaches `message_stop`, so read the stream to its end. If you stop reading early, end the stream so that the thread is free for the next turn:

* Python: leave the `with` block.
* TypeScript: leave the loop or call `abort()`.
* Go: call `Close`.
* Java and Ruby: call `close()`.
* C#: dispose of the enumerator. Leaving `await foreach` does this.
* PHP: call `close()`.

In C#, the request goes out when you start to read the stream.

In C#, Go, Java, and PHP, after a refusal, `thread.LastMessage` (go: `thread.LastMessage()`; java: `thread.lastMessage()`; php: `$thread->lastMessage()`) still returns the previous turn’s response or nothing on a first turn. Read the refusal from the stream’s events.

**Changing fields.** An update sends nothing and applies to every later turn. Once a thread has a response, the helper refuses a turn that changes `system` or `tools`, and the API rejects a change to any fixed field (see [What to send on each request](https://platform.claude.com/docs/en/build-with-claude/message-threads#what-to-send)). To change one of these fields, start a new thread from the params, or fork the thread and update the fork before its first turn. A fork keeps the thinking blocks. If you change `system` or `tools` on a model with preserved thinking, use the params and [leave out the thinking blocks](https://platform.claude.com/docs/en/build-with-claude/message-threads#change-a-field).

**Forking.** A fork copies the conversation, the fields, and the request options, and it sends nothing. Its first turn sends the full conversation in a new create request, and the two threads are independent after that. A fork always starts from the whole conversation, not from an earlier response.

**Params.** The params hold the helper’s fields and the full conversation. Pass them to the method that creates a helper to start a new thread. For example, start one with a different `system` (see [Change a create-only or fixed field](https://platform.claude.com/docs/en/build-with-claude/message-threads#change-a-field)) or with `messages` cut back to drop later turns. A thread that you start from the params sends every message as you gave it, `cache_control` breakpoints included, so keep within the limit of 4 (see [Prompt caching on a thread](https://platform.claude.com/docs/en/build-with-claude/message-threads#prompt-caching)). Except in Ruby, the params leave out the request options, so pass those again.

**Structured output.** Give the output format when you create the helper. A later turn can’t change it. How you get the parsed result depends on the SDK:

* Python and TypeScript: call `thread.parse(...)`.
* C#: create the helper with `client.Beta.Messages.Thread<T>(...)`.
* Go: `Send` unmarshals into the struct that `Params.OutputConfig.Format.Schema` points to.
* Java: create the helper with `thread(...)` and `outputConfig(MyClass.class)`.
* PHP: `send()` sets `parsed` on the text blocks when `outputConfig` names a model class.
* Ruby: pass `output_config: {format: MyModel}` to `thread(...)`, then read `reply.parsed_output`.

## Errors

The API returns the errors in this table before the model runs. The request uses no tokens, and the thread and its expiry time do not change. `error.type` is `invalid_request_error` for the 400 errors and `not_found_error` for the 404 error.

| Status | `error_code` | Meaning | What to do |
| ----- | ----- | ----- | ----- |
| 404 | `thread_not_found` | The API can’t continue the thread. | Send the full conversation in a new create request. |
| 400 | `thread_fingerprint_mismatch` | A fixed field differs from the value stored with the thread. The error message names the fields. | Keep the fixed fields the same or start a new thread to change one. |
| 400 | `thread_already_continued` | Each response `id` can be continued once. | Continue from the latest response `id` of the thread. If your client never received that response, replay. |
| 400 | `thread_continue_in_flight` | Another continue request from this response `id` is still running. This is usually your own earlier attempt. | Let it finish and continue from its response `id`, or replay. |
| 400 | `thread_unsupported_request` | The request uses a feature or an organization setting that threads don’t support. `error.details.unsupported` names it when present. | Remove that feature from the request or send the full conversation without `thread`. |

Some requests with `thread` return a 400 error with no `error_code`. For example, a continue request returns this error if it has no `previous_message_id` or if it includes `system` or `tools`.

The following example shows an error body:

```json
{
  "type": "error",
  "error": {
    "type": "invalid_request_error",
    "message": "thread: a maximum of 4 blocks with cache_control may be provided when `thread` is set. Found 5.",
    "details": {
      "error_code": "thread_unsupported_request",
      "unsupported": ["cache_control"]
    }
  },
  "request_id": "req_011CSHoEeqs5C35K2UUqR7Fy"
}
```

## Features that threads don’t support

Threads don’t support these features:

* [Message Batches](https://platform.claude.com/docs/en/build-with-claude/batch-processing). A request item that includes `thread` ends with an `invalid_request_error` in the batch results.
* [Token counting](https://platform.claude.com/docs/en/build-with-claude/token-counting). A token counting request that includes `thread` returns a 400 error. Count the full conversation instead, with `system` and `tools`.
* [Compaction on demand](https://platform.claude.com/docs/en/build-with-claude/compaction-on-demand). A request that includes `thread` returns a 400 error if it sets the `compaction` parameter or sends a `compaction` block with a `signature`. Only compaction on demand adds a `signature`. You can still send that feature’s `compact-2026-09-04` beta header on a thread. See [Compact a conversation](https://platform.claude.com/docs/en/build-with-claude/message-threads#compaction).
* [Compaction at a token threshold](https://platform.claude.com/docs/en/build-with-claude/compaction-threshold), except one form: the `compact_20260112` edit with `pause_after_compaction` set to `true` (the default is `false`) and no `instructions`. That form is available on the Claude API, Claude Platform on AWS, and Claude in Microsoft Foundry. Any other form returns a 400 error. See [Message threads in Compaction at a token threshold](https://platform.claude.com/docs/en/build-with-claude/compaction-threshold#message-threads).
* [Context editing](https://platform.claude.com/docs/en/build-with-claude/context-editing) except `clear_thinking_20251015` with `keep: "all"`. A request that includes `thread` returns a 400 error if it uses `clear_tool_uses_20250919`, or `clear_thinking_20251015` with another `keep` value or without `keep`.
* Organizations that have [HIPAA readiness](https://platform.claude.com/docs/en/manage-claude/api-and-data-retention#hipaa-readiness) enabled.
* Organizations that have [Inference hooks](https://platform.claude.com/docs/en/manage-claude/inference-hooks) turned on.
* [Async tools](https://platform.claude.com/docs/en/agents-and-tools/tool-use/async-tools) in some cases. A continue request that sends a `tool_result` block with `status: "running"` or a later block for such a call can return a 404 error. [Async tools on a message thread](https://platform.claude.com/docs/en/agents-and-tools/tool-use/async-tools-with-other-features#async-tools-on-a-message-thread) lists the cases.

The API rejects most requests that threads don’t support with a 400 error and the code `thread_unsupported_request`. When `error.details.unsupported` is present, it holds one of these values:

| Value | Meaning |
| ----- | ----- |
| `context_management` | The request uses context management or compaction that threads don’t support. |
| `cache_control` | The request has more than 4 `cache_control` breakpoints. See [Prompt caching on a thread](https://platform.claude.com/docs/en/build-with-claude/message-threads#prompt-caching). |
| `fallbacks` | The request sets `fallbacks`, and your organization can’t use `fallbacks` with threads. |
| `hipaa` | Your organization has HIPAA readiness enabled. |
| `inference_hooks` | Your organization has Inference hooks turned on. |

The API can add values to this list. If you get a value that you don’t recognize, send the full conversation without `thread`. A request that meets several of these conditions gets an error that names only one.

## Limitations

* There is no API to list, read, or delete a thread.
* Threads are available on the Claude API, [Claude Platform on AWS](https://platform.claude.com/docs/en/build-with-claude/claude-platform-on-aws), Claude Models on Google Cloud (Anthropic managed), and [Claude in Microsoft Foundry](https://platform.claude.com/docs/en/build-with-claude/claude-in-microsoft-foundry).

## Pricing and rate limits

Threads do not change pricing or [rate limits](https://platform.claude.com/docs/en/api/rate-limits).

## Data retention

Message threads are not ZDR eligible. Using this feature does not affect your use of other ZDR eligible features. The API holds a thread in memory, encrypted under a server-managed key, never writes it to durable storage, and deletes it no more than 1 hour after its last use.

A thread holds the conversation that the API sends to the model, the `system` and `tools` from the create request, and a fingerprint of the fixed fields, which it uses to check later requests. It holds files by reference, so keep every file the conversation uses available while you use the thread.

For ZDR eligibility across all features, see [API and data retention](https://platform.claude.com/docs/en/manage-claude/api-and-data-retention).

## See also

* [Prompt caching](https://platform.claude.com/docs/en/build-with-claude/prompt-caching)
* [Streaming messages](https://platform.claude.com/docs/en/build-with-claude/streaming)
* [Claude API errors](https://platform.claude.com/docs/en/api/errors)

## Availability

Message threads are in beta on every model.

### API support

#### Claude API, [Claude Platform on AWS](https://platform.claude.com/docs/en/build-with-claude/claude-platform-on-aws), [Claude Models on Google Cloud (Anthropic managed)](https://platform.claude.com/docs/en/build-with-claude/claude-models-on-google-cloud/anthropic-managed), [Microsoft Foundry](https://platform.claude.com/docs/en/build-with-claude/claude-in-microsoft-foundry)

| API | Status | Models |
| ----- | ----- | ----- |
| [Messages API](https://platform.claude.com/docs/en/build-with-claude/working-with-messages) | Beta | [All models](https://platform.claude.com/docs/en/models/overview) |

### Required beta headers

[Beta headers overview](https://platform.claude.com/docs/en/api/beta-headers)

Beta headers allow you to access experimental features and new model capabilities before they become part of the standard API.

* `message-threads-2026-08-12`

### Data handling

[Data handling overview](https://platform.claude.com/docs/en/manage-claude/api-and-data-retention#feature-eligibility)

| Item | Zero data retention | HIPAA |
| ----- | ----- | ----- |
| Status | Not eligible | Not eligible |
| Details | A thread’s contents (the conversation, system prompt, and tools) are held in memory, encrypted under a server-managed key, never written to durable storage, and deleted no more than 1 hour after the thread’s last use. Using this feature does not affect your use of other ZDR eligible features. [Learn more](https://platform.claude.com/docs/en/build-with-claude/message-threads#data-retention) | — |

Applicable endpoints:

* `/v1/messages` with `thread`