---
title: Mid-conversation system messages and tool changes
url: https://platform.claude.com/docs/en/build-with-claude/mid-conversation-system-messages
description: Change system instructions or tool availability partway through a conversation without invalidating the cached prefix that came before them.
featureMetadata:
  status: stable
  zdr:
    eligibility: eligible
    note: Restrictions apply to [Covered Models](https://platform.claude.com/docs/en/manage-claude/api-and-data-retention#model-specific-data-retention-requirements). Request-shape capability of the Messages API; mid-conversation system messages flow through the standard inference path and nothing is stored server-side after the response.
  supportedModels:
    - claude-fable-5-2
    - claude-mythos-5-2
    - claude-fable-5-1
    - claude-mythos-5-1
    - claude-fable-5
    - claude-mythos-5
    - claude-opus-5-6
    - claude-opus-5-5
    - claude-opus-5
    - claude-sonnet-5-6
    - claude-sonnet-5-5
    - claude-haiku-5-5
    - claude-opus-4-8
  supportedPlatforms:
    Claude API: stable
    Amazon Bedrock: stable
    Amazon Bedrock (bedrock-runtime):
      availability: stable
      note: Through InvokeModel only (not Converse).
    Claude Platform on AWS: stable
    Claude Models on Google Cloud (Anthropic managed): stable
    Claude Models on Google Cloud (Google managed): stable
    Microsoft Foundry: stable
---

**API support**: Usage differs by product.

* **Messages API**: Append a message with `role` `"system"` to `messages` at the point where the instruction starts to apply.
* **Managed Agents**: Send a `system.message` event. It applies to that turn and all later turns; the agent’s own `system` field cannot change during a session.

System instructions normally live in the top-level `system` field, ahead of every message in the conversation. That position is great for [prompt caching](https://platform.claude.com/docs/en/build-with-claude/prompt-caching): the system prompt is part of the stable prefix, so subsequent turns hit the cache. It is a poor position for instructions you only discover you need partway through a session, because editing the top-level `system` field changes the very beginning of the prompt and invalidates the cache for everything that follows.

Mid-conversation system messages close that gap. You append a `{"role": "system"}` message at the point in the conversation where the new instruction becomes relevant, instead of editing the top-level `system` field. The cached prefix stays the same, so the next request still reads it from cache, and the new instruction is still applied as a system instruction rather than as ordinary user text.

If your model doesn’t support mid-conversation system messages (see [Availability](https://platform.claude.com/docs/en/build-with-claude/mid-conversation-system-messages#feature-availability)), [migrate to a supported model](https://platform.claude.com/docs/en/about-claude/models/migration-guide) or use the top-level `system` field instead.

## Mid-conversation tool changes

Editing the `tools` array invalidates the [prompt cache](https://platform.claude.com/docs/en/build-with-claude/prompt-caching) for the entire conversation, because `tools` comes first in the cached prefix. With mid-conversation tool changes, you change which tools the model can use between turns and keep that prefix intact.

Tool changes are in beta on the [same models](https://platform.claude.com/docs/en/build-with-claude/mid-conversation-system-messages#feature-availability) as mid-conversation system messages. To turn on tool changes, send one of the following [beta headers](https://platform.claude.com/docs/en/api/beta-headers). If your platform accepts both, send `inline-tools-2026-09-15`.

| Beta header | Supported platforms |
| ----- | ----- |
| `inline-tools-2026-09-15` | Claude API<br />Claude Platform on AWS<br />Claude Models on Google Cloud (Anthropic managed)<br />Microsoft Foundry |
| `mid-conversation-tool-changes-2026-07-01` | Claude API<br />Amazon Bedrock<br />Claude Platform on AWS<br />Claude Models on Google Cloud (Anthropic managed)<br />Claude Models on Google Cloud (Google managed)<br />Microsoft Foundry |

Declare the full tool set in `tools` up front and leave that array unchanged. Then, offer a tool with a `tool_addition` block, or withdraw it with a `tool_removal` block.

Put `tool_addition` and `tool_removal` blocks in the `content` array of a `role: "system"` message, alone or with `text` blocks. The change applies from that point in the conversation onward. The message must meet the usual [placement rules](https://platform.claude.com/docs/en/build-with-claude/mid-conversation-system-messages#limitations), and it can’t directly follow a [paused turn](https://platform.claude.com/docs/en/build-with-claude/handling-stop-reasons#pause-turn).

Unless you’re defining a tool in the message, set each block’s `tool` field to one of these references:

* **A tool declared in `tools`:** `{"type": "tool_reference", "name": "..."}`
* **One [MCP connector](https://platform.claude.com/docs/en/agents-and-tools/mcp-connector) tool:** `mcp_tool_reference`, with `server_name` and `name`
* **A whole MCP toolset:** `mcp_toolset_reference`, with `server_name`

Referencing a name that isn’t declared in `tools` returns a 400 error (on the Claude API, with `error.details.error_code` set to `tool_reference_unresolved`).

Every tool declared in `tools` is offered to the model from the start of the conversation unless it is declared with `defer_loading: true`, which keeps it withheld until a `tool_addition` block surfaces it. `tool_addition` also re-offers a tool that an earlier `tool_removal` withdrew.

The following request declares `get_weather` in `tools`, then withdraws it after the first user turn with a `tool_removal` block. The request sends the `inline-tools-2026-09-15` beta header.

<CodeGroup>
  ```bash cURL
  curl https://api.anthropic.com/v1/messages \
    -H "content-type: application/json" \
    -H "x-api-key: $ANTHROPIC_API_KEY" \
    -H "anthropic-version: 2026-10-21" \
    -H "anthropic-beta: inline-tools-2026-09-15" \
    -d '{
      "model": "claude-opus-5-6",
      "max_tokens": 1024,
      "tools": [
        {
          "name": "get_weather",
          "description": "Get the current weather for a location.",
          "input_schema": {
            "type": "object",
            "properties": {
              "location": {"type": "string", "description": "City name"}
            },
            "required": ["location"]
          }
        }
      ],
      "messages": [
        {
          "role": "user",
          "content": "Say OK."
        },
        {
          "role": "system",
          "content": [
            {
              "type": "tool_removal",
              "tool": {"type": "tool_reference", "name": "get_weather"}
            }
          ]
        }
      ]
    }'
  ```

  ```bash CLI
  ant beta:messages create --beta inline-tools-2026-09-15 <<'YAML'
  model: claude-opus-5-6
  max_tokens: 1024
  tools:
    - name: get_weather
      description: Get the current weather for a location.
      input_schema:
        type: object
        properties:
          location:
            type: string
            description: City name
        required:
          - location
  messages:
    - role: user
      content: Say OK.
    - role: system
      content:
        - type: tool_removal
          tool:
            type: tool_reference
            name: get_weather
  YAML
  ```

  ```python Python
  client = anthropic.Anthropic()

  response = client.beta.messages.create(
      model="claude-opus-5-6",
      max_tokens=1024,
      betas=["inline-tools-2026-09-15"],
      # The full tool set is declared up front and never changes, so the
      # cached prefix stays intact.
      tools=[
          {
              "name": "get_weather",
              "description": "Get the current weather for a location.",
              "input_schema": {
                  "type": "object",
                  "properties": {
                      "location": {"type": "string", "description": "City name"},
                  },
                  "required": ["location"],
              },
          },
      ],
      messages=[
          {
              "role": "user",
              "content": "Say OK.",
          },
          # Withdraw get_weather from this point onward. The block references
          # the tool by name instead of editing `tools`, so earlier turns stay
          # byte-identical and the cache still hits.
          {
              "role": "system",
              "content": [
                  {
                      "type": "tool_removal",
                      "tool": {"type": "tool_reference", "name": "get_weather"},
                  },
              ],
          },
      ],
  )

  for block in response.content:
      if block.type == "text":
          print(block.text)
  ```

  ```typescript TypeScript
  const client = new Anthropic();

  const response = await client.beta.messages.create({
    model: "claude-opus-5-6",
    max_tokens: 1024,
    betas: ["inline-tools-2026-09-15"],
    // The full tool set is declared up front and never changes, so the
    // cached prefix stays intact.
    tools: [
      {
        name: "get_weather",
        description: "Get the current weather for a location.",
        input_schema: {
          type: "object",
          properties: {
            location: {
              type: "string",
              description: "City name"
            }
          },
          required: ["location"]
        }
      }
    ],
    messages: [
      { role: "user", content: "Say OK." },
      // Withdraw get_weather from this point onward. The block references the
      // tool by name instead of editing `tools`, so earlier turns stay
      // byte-identical and the cache still hits.
      {
        role: "system",
        content: [
          {
            type: "tool_removal",
            tool: { type: "tool_reference", name: "get_weather" }
          }
        ]
      }
    ]
  });

  for (const block of response.content) {
    if (block.type === "text") {
      console.log(block.text);
    }
  }
  ```

  ```csharp C#
  using Anthropic.Models.Beta;
  using Anthropic.Models.Beta.Messages;
  using Messages = Anthropic.Models.Messages;

  AnthropicClient client = new();

  var response = await client.Beta.Messages.Create(new MessageCreateParams
  {
      Model = Messages::Model.ClaudeOpus5_6,
      MaxTokens = 1024,
      Betas = [AnthropicBeta.InlineTools2026_09_15],
      // The full tool set is declared up front and never changes, so the
      // cached prefix stays intact.
      Tools =
      [
          new BetaTool
          {
              Name = "get_weather",
              Description = "Get the current weather for a location.",
              InputSchema = new InputSchema
              {
                  Properties = new Dictionary<string, JsonElement>
                  {
                      ["location"] = JsonSerializer.SerializeToElement(new { type = "string", description = "City name" }),
                  },
                  Required = ["location"],
              },
          },
      ],
      Messages =
      [
          new BetaUserMessageParam { Content = "Say OK." },
          // Withdraw get_weather from this point onward. The block references
          // the tool by name instead of editing `Tools`, so earlier turns stay
          // byte-identical and the cache still hits.
          new BetaSystemMessageParam
          {
              Content = new(
              [
                  new BetaRequestToolRemovalBlock
                  {
                      Tool = new BetaToolChangeToolReference { Name = "get_weather" },
                  },
              ]),
          },
      ],
  });

  foreach (var block in response.Content)
  {
      if (block.TryPickText(out var text))
      {
          Console.WriteLine(text.Text);
      }
  }
  ```

  ```go Go
  client := anthropic.NewClient()

  response, err := client.Beta.Messages.New(context.TODO(), anthropic.BetaMessageNewParams{
  	Model:     anthropic.ModelClaudeOpus5_6,
  	MaxTokens: 1024,
  	Betas:     []anthropic.AnthropicBeta{anthropic.AnthropicBetaInlineTools2026_09_15},
  	// The full tool set is declared up front and never changes, so the
  	// cached prefix stays intact.
  	Tools: []anthropic.BetaToolUnionParam{
  		{OfTool: &anthropic.BetaToolParam{
  			Name:        "get_weather",
  			Description: anthropic.String("Get the current weather for a location."),
  			InputSchema: anthropic.BetaToolInputSchemaParam{
  				Properties: map[string]any{
  					"location": map[string]any{
  						"type":        "string",
  						"description": "City name",
  					},
  				},
  				Required: []string{"location"},
  			},
  		}},
  	},
  	Messages: []anthropic.BetaMessageParam{
  		anthropic.NewBetaUserMessage(anthropic.NewBetaTextBlock("Say OK.")),
  		// Withdraw get_weather from this point onward. The block references
  		// the tool by name instead of editing Tools, so earlier turns stay
  		// byte-identical and the cache still hits.
  		anthropic.NewBetaSystemMessage(anthropic.BetaSystemMessageOutputConfigParam{}, anthropic.BetaSystemMessageParamContentUnion{
  			OfToolRemoval: &anthropic.BetaRequestToolRemovalBlockParam{
  				Tool: anthropic.BetaRequestToolRemovalBlockToolUnionParam{
  					OfToolReference: &anthropic.BetaToolChangeToolReferenceParam{
  						Name: "get_weather",
  					},
  				},
  			},
  		}),
  	},
  })
  if err != nil {
  	log.Fatal(err)
  }

  for _, block := range response.Content {
  	if textBlock, ok := block.AsAny().(anthropic.BetaTextBlock); ok {
  		fmt.Println(textBlock.Text)
  	}
  }
  ```

  ```java Java
  import com.anthropic.models.beta.AnthropicBeta;
  import com.anthropic.models.beta.messages.BetaMessage;
  import com.anthropic.models.beta.messages.BetaRequestToolRemovalBlock;
  import com.anthropic.models.beta.messages.BetaSystemMessageParam.Content.SystemMessageContentBlock;
  import com.anthropic.models.beta.messages.BetaTool;
  import com.anthropic.models.beta.messages.MessageCreateParams;
  // ...

  void main() {
      AnthropicClient client = AnthropicOkHttpClient.fromEnv();

      // The full tool set is declared up front and never changes, so the
      // cached prefix stays intact.
      BetaTool weatherTool = BetaTool.builder()
          .name("get_weather")
          .description("Get the current weather for a location.")
          .inputSchema(BetaTool.InputSchema.builder()
              .properties(BetaTool.InputSchema.Properties.builder()
                  .putAdditionalProperty("location", JsonValue.from(Map.of(
                      "type", "string",
                      "description", "City name")))
                  .build())
              .addRequired("location")
              .build())
          .build();

      MessageCreateParams params = MessageCreateParams.builder()
          .model(Model.CLAUDE_OPUS_5_6)
          .maxTokens(1024)
          .addBeta(AnthropicBeta.INLINE_TOOLS_2026_09_15)
          .addTool(weatherTool)
          .addUserMessage("Say OK.")
          // Withdraw get_weather from this point onward. The block references
          // the tool by name instead of editing `tools`, so earlier turns stay
          // byte-identical and the cache still hits.
          .addSystemMessageOfBlocks(List.of(
              SystemMessageContentBlock.ofToolRemoval(BetaRequestToolRemovalBlock.builder()
                  .referenceTool("get_weather")
                  .build())))
          .build();

      BetaMessage response = client.beta().messages().create(params);
      response.content().stream()
          .flatMap(block -> block.text().stream())
          .forEach(textBlock -> IO.println(textBlock.text()));
  }
  ```

  ```php PHP
  use Anthropic\Beta\AnthropicBeta;
  // ...

  $client = new Client();

  $response = $client->beta->messages->create(
      model: Model::CLAUDE_OPUS_5_6,
      maxTokens: 1024,
      betas: [AnthropicBeta::INLINE_TOOLS_2026_09_15],
      // The full tool set is declared up front and never changes, so the
      // cached prefix stays intact.
      tools: [
          [
              'name' => 'get_weather',
              'description' => 'Get the current weather for a location.',
              'input_schema' => [
                  'type' => 'object',
                  'properties' => [
                      'location' => [
                          'type' => 'string',
                          'description' => 'City name',
                      ],
                  ],
                  'required' => ['location'],
              ],
          ],
      ],
      messages: [
          ['role' => 'user', 'content' => 'Say OK.'],
          // Withdraw get_weather from this point onward. The block references
          // the tool by name instead of editing `tools`, so earlier turns stay
          // byte-identical and the cache still hits.
          [
              'role' => 'system',
              'content' => [
                  [
                      'type' => 'tool_removal',
                      'tool' => ['type' => 'tool_reference', 'name' => 'get_weather'],
                  ],
              ],
          ],
      ],
  );

  foreach ($response->content as $block) {
      if ($block instanceof \Anthropic\Beta\Messages\BetaTextBlock) {
          echo $block->text, PHP_EOL;
      }
  }
  ```

  ```ruby Ruby
  client = Anthropic::Client.new

  response = client.beta.messages.create(
    model: Anthropic::Model::CLAUDE_OPUS_5_6,
    max_tokens: 1024,
    betas: [Anthropic::AnthropicBeta::INLINE_TOOLS_2026_09_15],
    # The full tool set is declared up front and never changes, so the
    # cached prefix stays intact.
    tools: [
      {
        name: "get_weather",
        description: "Get the current weather for a location.",
        input_schema: {
          type: "object",
          properties: {
            location: { type: "string", description: "City name" }
          },
          required: ["location"]
        }
      }
    ],
    messages: [
      { role: "user", content: "Say OK." },
      # Withdraw get_weather from this point onward. The block references
      # the tool by name instead of editing `tools`, so earlier turns stay
      # byte-identical and the cache still hits.
      {
        role: "system",
        content: [
          {
            type: "tool_removal",
            tool: { type: "tool_reference", name: "get_weather" }
          }
        ]
      }
    ]
  )

  response.content.each do |block|
    puts block.text if block.type == :text
  end
  ```

  ```rust Rust
  // cargo add anthropic schemars --features anthropic/schemars
  use anthropic::{
      Client,
      types::{
          beta::{
              AnthropicBeta,
              messages::{
                  BetaMessageParam, BetaRequestToolRemovalBlock, BetaTool,
                  BetaToolChangeToolReference, MessageCreateParams,
              },
          },
          messages::Model,
      },
  };
  use schemars::JsonSchema;

  #[derive(JsonSchema)]
  struct GetWeather {
      /// City name
      location: String,
  }

  #[tokio::main]
  async fn main() -> anthropic::Result<()> {
      let client = Client::from_env()?;

      let get_weather = BetaTool::for_type::<GetWeather>("get_weather")
          .description("Get the current weather for a location.");

      let removal = BetaRequestToolRemovalBlock::new(BetaToolChangeToolReference::new("get_weather"));
      let messages = [
          BetaMessageParam::user("Say OK."),
          // Withdraw get_weather from this point onward. The block references
          // the tool by name instead of editing `tools`, so earlier turns stay
          // byte-identical and the cache still hits.
          BetaMessageParam::system([removal]),
      ];
      let params = MessageCreateParams::builder()
          .model(Model::ClaudeOpus5_6)
          .max_tokens(1024)
          .messages(messages)
          .add_beta(AnthropicBeta::InlineTools2026_09_15)
          // The full tool set is declared up front and never changes, so the
          // cached prefix stays intact.
          .add_tool(get_weather)
          .build();
      let response = client.beta().messages().create(params).await?;
      println!("{}", response.text());
      Ok(())
  }
  ```
</CodeGroup>

### Define tools in a message (beta)

With the `inline-tools-2026-09-15` beta header, a `tool_addition` block can define a tool by value, carrying its full definition, instead of naming it by reference. This lets you introduce a tool that is unknown at the start of the conversation, or whose schema changes later, by appending a `role: "system"` message. The `tools` array and every earlier message stay exactly as sent, so the prompt cache still hits and only the appended message is processed as new input. The one exception, a `tools` array with no non-deferred tool, is covered in the rules that follow. The header also covers adding and removing tools by reference, so you don’t need to send `mid-conversation-tool-changes-2026-07-01` as well.

Wrap the definition in a `tool` object of type `tool_definition`. The `definition` is a `tools` entry, such as a custom tool or an Anthropic-defined client or server tool, with its usual configuration, including `cache_control` and `defer_loading`. During the beta, the computer use and browser use tools can’t be defined in a message and return a 400 error that says so; declare those in `tools` and add them by reference. For example, to define a custom tool mid-conversation:

```json
{
  "role": "system",
  "content": [
    {
      "type": "tool_addition",
      "tool": {
        "type": "tool_definition",
        "definition": {
          "name": "db_query",
          "description": "Run a read-only SQL query against the analytics database.",
          "input_schema": {
            "type": "object",
            "properties": { "sql": { "type": "string" } },
            "required": ["sql"]
          }
        }
      }
    }
  ]
}
```

From that position onward, the model can call the tool the same way it calls a tool declared in `tools`. Sending an identical definition again changes nothing, so a client can safely resend it, for example on a retry.

The following request keeps `get_weather` in `tools` and defines `db_query` after the first user turn:

<CodeGroup>
  ```bash cURL
  curl https://api.anthropic.com/v1/messages \
    -H "content-type: application/json" \
    -H "x-api-key: $ANTHROPIC_API_KEY" \
    -H "anthropic-version: 2026-10-21" \
    -H "anthropic-beta: inline-tools-2026-09-15" \
    -d '{
      "model": "claude-opus-5-6",
      "max_tokens": 1024,
      "tools": [
        {
          "name": "get_weather",
          "description": "Get the current weather for a location.",
          "input_schema": {
            "type": "object",
            "properties": {
              "location": {"type": "string", "description": "City name"}
            },
            "required": ["location"]
          }
        }
      ],
      "messages": [
        {
          "role": "user",
          "content": "How many orders shipped yesterday?"
        },
        {
          "role": "system",
          "content": [
            {
              "type": "tool_addition",
              "tool": {
                "type": "tool_definition",
                "definition": {
                  "name": "db_query",
                  "description": "Run a read-only SQL query against the analytics database.",
                  "input_schema": {
                    "type": "object",
                    "properties": {"sql": {"type": "string"}},
                    "required": ["sql"]
                  }
                }
              }
            }
          ]
        }
      ]
    }'
  ```

  ```bash CLI
  ant beta:messages create --beta inline-tools-2026-09-15 <<'YAML'
  model: claude-opus-5-6
  max_tokens: 1024
  # Keep at least one non-deferred tool in `tools`, so a tool defined
  # later doesn't change the start of the rendered prompt.
  tools:
    - name: get_weather
      description: Get the current weather for a location.
      input_schema:
        type: object
        properties:
          location:
            type: string
            description: City name
        required:
          - location
  messages:
    - role: user
      content: How many orders shipped yesterday?
    # Define db_query by value from this point onward. `tools` and the
    # earlier messages stay exactly as sent, so the cache still hits.
    - role: system
      content:
        - type: tool_addition
          tool:
            type: tool_definition
            definition:
              name: db_query
              description: Run a read-only SQL query against the analytics database.
              input_schema:
                type: object
                properties:
                  sql:
                    type: string
                required:
                  - sql
  YAML
  ```

  ```python Python
  client = anthropic.Anthropic()

  response = client.beta.messages.create(
      model="claude-opus-5-6",
      max_tokens=1024,
      betas=["inline-tools-2026-09-15"],
      # Keep at least one non-deferred tool in `tools`, so a tool defined
      # later doesn't change the start of the rendered prompt.
      tools=[
          {
              "name": "get_weather",
              "description": "Get the current weather for a location.",
              "input_schema": {
                  "type": "object",
                  "properties": {
                      "location": {"type": "string", "description": "City name"},
                  },
                  "required": ["location"],
              },
          },
      ],
      messages=[
          {"role": "user", "content": "How many orders shipped yesterday?"},
          # Define db_query by value from this point onward. `tools` and the
          # earlier messages stay exactly as sent, so the cache still hits.
          {
              "role": "system",
              "content": [
                  {
                      "type": "tool_addition",
                      "tool": {
                          "type": "tool_definition",
                          "definition": {
                              "name": "db_query",
                              "description": "Run a read-only SQL query against the analytics database.",
                              "input_schema": {
                                  "type": "object",
                                  "properties": {"sql": {"type": "string"}},
                                  "required": ["sql"],
                              },
                          },
                      },
                  },
              ],
          },
      ],
  )

  for block in response.content:
      if block.type == "tool_use":
          print(block.name, block.input)
  ```

  ```typescript TypeScript
  const client = new Anthropic();

  const response = await client.beta.messages.create({
    model: "claude-opus-5-6",
    max_tokens: 1024,
    betas: ["inline-tools-2026-09-15"],
    // Keep at least one non-deferred tool in `tools`, so a tool defined
    // later doesn't change the start of the rendered prompt.
    tools: [
      {
        name: "get_weather",
        description: "Get the current weather for a location.",
        input_schema: {
          type: "object",
          properties: {
            location: { type: "string", description: "City name" }
          },
          required: ["location"]
        }
      }
    ],
    messages: [
      { role: "user", content: "How many orders shipped yesterday?" },
      // Define db_query by value from this point onward. `tools` and the
      // earlier messages stay exactly as sent, so the cache still hits.
      {
        role: "system",
        content: [
          {
            type: "tool_addition",
            tool: {
              type: "tool_definition",
              definition: {
                name: "db_query",
                description: "Run a read-only SQL query against the analytics database.",
                input_schema: {
                  type: "object",
                  properties: { sql: { type: "string" } },
                  required: ["sql"]
                }
              }
            }
          }
        ]
      }
    ]
  });

  for (const block of response.content) {
    if (block.type === "tool_use") {
      console.log(block.name, JSON.stringify(block.input));
    }
  }
  ```

  ```csharp C#
  using Anthropic.Models.Beta;
  using Anthropic.Models.Beta.Messages;
  using Messages = Anthropic.Models.Messages;

  AnthropicClient client = new();

  var response = await client.Beta.Messages.Create(new MessageCreateParams
  {
      Model = Messages::Model.ClaudeOpus5_6,
      MaxTokens = 1024,
      Betas = [AnthropicBeta.InlineTools2026_09_15],
      // Keep at least one non-deferred tool in `Tools`, so a tool defined
      // later doesn't change the start of the rendered prompt.
      Tools =
      [
          new BetaTool
          {
              Name = "get_weather",
              Description = "Get the current weather for a location.",
              InputSchema = new InputSchema
              {
                  Properties = new Dictionary<string, JsonElement>
                  {
                      ["location"] = JsonSerializer.SerializeToElement(new { type = "string", description = "City name" }),
                  },
                  Required = ["location"],
              },
          },
      ],
      Messages =
      [
          new BetaUserMessageParam { Content = "How many orders shipped yesterday?" },
          // Define db_query by value from this point onward. `Tools` and the
          // earlier messages stay exactly as sent, so the cache still hits.
          new BetaSystemMessageParam
          {
              Content = new(
              [
                  new BetaRequestToolAdditionBlock
                  {
                      Tool = new BetaToolChangeToolDefinitionParam
                      {
                          Definition = new BetaTool
                          {
                              Name = "db_query",
                              Description = "Run a read-only SQL query against the analytics database.",
                              InputSchema = new InputSchema
                              {
                                  Properties = new Dictionary<string, JsonElement>
                                  {
                                      ["sql"] = JsonSerializer.SerializeToElement(new { type = "string" }),
                                  },
                                  Required = ["sql"],
                              },
                          },
                      },
                  },
              ]),
          },
      ],
  });

  foreach (var block in response.Content)
  {
      if (block.TryPickToolUse(out var toolUse))
      {
          Console.WriteLine($"{toolUse.Name} {JsonSerializer.Serialize(toolUse.Input)}");
      }
  }
  ```

  ```go Go
  client := anthropic.NewClient()

  response, err := client.Beta.Messages.New(context.TODO(), anthropic.BetaMessageNewParams{
  	Model:     anthropic.ModelClaudeOpus5_6,
  	MaxTokens: 1024,
  	Betas:     []anthropic.AnthropicBeta{anthropic.AnthropicBetaInlineTools2026_09_15},
  	// Keep at least one non-deferred tool in Tools, so a tool defined
  	// later doesn't change the start of the rendered prompt.
  	Tools: []anthropic.BetaToolUnionParam{
  		{OfTool: &anthropic.BetaToolParam{
  			Name:        "get_weather",
  			Description: anthropic.String("Get the current weather for a location."),
  			InputSchema: anthropic.BetaToolInputSchemaParam{
  				Properties: map[string]any{
  					"location": map[string]any{
  						"type":        "string",
  						"description": "City name",
  					},
  				},
  				Required: []string{"location"},
  			},
  		}},
  	},
  	Messages: []anthropic.BetaMessageParam{
  		anthropic.NewBetaUserMessage(anthropic.NewBetaTextBlock("How many orders shipped yesterday?")),
  		// Define db_query by value from this point onward. Tools and the
  		// earlier messages stay exactly as sent, so the cache still hits.
  		anthropic.NewBetaSystemMessage(anthropic.BetaSystemMessageOutputConfigParam{}, anthropic.BetaSystemMessageParamContentUnion{
  			OfToolAddition: &anthropic.BetaRequestToolAdditionBlockParam{
  				Tool: anthropic.BetaRequestToolAdditionBlockToolUnionParam{
  					OfToolDefinition: &anthropic.BetaToolChangeToolDefinitionParam{
  						Definition: anthropic.BetaToolUnionParam{OfTool: &anthropic.BetaToolParam{
  							Name:        "db_query",
  							Description: anthropic.String("Run a read-only SQL query against the analytics database."),
  							InputSchema: anthropic.BetaToolInputSchemaParam{
  								Properties: map[string]any{
  									"sql": map[string]any{"type": "string"},
  								},
  								Required: []string{"sql"},
  							},
  						}},
  					},
  				},
  			},
  		}),
  	},
  })
  if err != nil {
  	log.Fatal(err)
  }

  for _, block := range response.Content {
  	if toolUse, ok := block.AsAny().(anthropic.BetaToolUseBlock); ok {
  		fmt.Println(toolUse.Name, toolUse.Input)
  	}
  }
  ```

  ```java Java
  import com.anthropic.models.beta.AnthropicBeta;
  import com.anthropic.models.beta.messages.BetaMessage;
  import com.anthropic.models.beta.messages.BetaRequestToolAdditionBlock;
  import com.anthropic.models.beta.messages.BetaSystemMessageParam.Content.SystemMessageContentBlock;
  import com.anthropic.models.beta.messages.BetaTool;
  import com.anthropic.models.beta.messages.MessageCreateParams;
  // ...

  void main() {
      AnthropicClient client = AnthropicOkHttpClient.fromEnv();

      BetaTool weatherTool = BetaTool.builder()
          .name("get_weather")
          .description("Get the current weather for a location.")
          .inputSchema(BetaTool.InputSchema.builder()
              .properties(BetaTool.InputSchema.Properties.builder()
                  .putAdditionalProperty("location", JsonValue.from(Map.of(
                      "type", "string",
                      "description", "City name")))
                  .build())
              .addRequired("location")
              .build())
          .build();

      BetaTool dbQueryTool = BetaTool.builder()
          .name("db_query")
          .description("Run a read-only SQL query against the analytics database.")
          .inputSchema(BetaTool.InputSchema.builder()
              .properties(BetaTool.InputSchema.Properties.builder()
                  .putAdditionalProperty("sql", JsonValue.from(Map.of("type", "string")))
                  .build())
              .addRequired("sql")
              .build())
          .build();

      MessageCreateParams params = MessageCreateParams.builder()
          .model(Model.CLAUDE_OPUS_5_6)
          .maxTokens(1024)
          .addBeta(AnthropicBeta.INLINE_TOOLS_2026_09_15)
          // Keep at least one non-deferred tool in `tools`, so a tool defined
          // later doesn't change the start of the rendered prompt.
          .addTool(weatherTool)
          .addUserMessage("How many orders shipped yesterday?")
          // Define db_query by value from this point onward. `tools` and the
          // earlier messages stay exactly as sent, so the cache still hits.
          .addSystemMessageOfBlocks(List.of(
              SystemMessageContentBlock.ofToolAddition(BetaRequestToolAdditionBlock.builder()
                  .definitionTool(dbQueryTool)
                  .build())))
          .build();

      BetaMessage response = client.beta().messages().create(params);
      response.content().stream()
          .flatMap(block -> block.toolUse().stream())
          .forEach(toolUse -> IO.println(toolUse.name() + " " + toolUse._input()));
  }
  ```

  ```php PHP
  use Anthropic\Beta\AnthropicBeta;
  use Anthropic\Beta\Messages\BetaToolUseBlock;
  // ...

  $client = new Client();

  $response = $client->beta->messages->create(
      model: Model::CLAUDE_OPUS_5_6,
      maxTokens: 1024,
      betas: [AnthropicBeta::INLINE_TOOLS_2026_09_15],
      // Keep at least one non-deferred tool in `tools`, so a tool defined
      // later doesn't change the start of the rendered prompt.
      tools: [
          [
              'name' => 'get_weather',
              'description' => 'Get the current weather for a location.',
              'input_schema' => [
                  'type' => 'object',
                  'properties' => [
                      'location' => [
                          'type' => 'string',
                          'description' => 'City name',
                      ],
                  ],
                  'required' => ['location'],
              ],
          ],
      ],
      messages: [
          ['role' => 'user', 'content' => 'How many orders shipped yesterday?'],
          // Define db_query by value from this point onward. `tools` and the
          // earlier messages stay exactly as sent, so the cache still hits.
          [
              'role' => 'system',
              'content' => [
                  [
                      'type' => 'tool_addition',
                      'tool' => [
                          'type' => 'tool_definition',
                          'definition' => [
                              'name' => 'db_query',
                              'description' => 'Run a read-only SQL query against the analytics database.',
                              'input_schema' => [
                                  'type' => 'object',
                                  'properties' => ['sql' => ['type' => 'string']],
                                  'required' => ['sql'],
                              ],
                          ],
                      ],
                  ],
              ],
          ],
      ],
  );

  foreach ($response->content as $block) {
      if ($block instanceof BetaToolUseBlock) {
          echo $block->name, ' ', json_encode($block->input), PHP_EOL;
      }
  }
  ```

  ```ruby Ruby
  client = Anthropic::Client.new

  response = client.beta.messages.create(
    model: Anthropic::Model::CLAUDE_OPUS_5_6,
    max_tokens: 1024,
    betas: [Anthropic::AnthropicBeta::INLINE_TOOLS_2026_09_15],
    # Keep at least one non-deferred tool in `tools`, so a tool defined
    # later doesn't change the start of the rendered prompt.
    tools: [
      {
        name: "get_weather",
        description: "Get the current weather for a location.",
        input_schema: {
          type: "object",
          properties: {
            location: { type: "string", description: "City name" }
          },
          required: ["location"]
        }
      }
    ],
    messages: [
      { role: "user", content: "How many orders shipped yesterday?" },
      # Define db_query by value from this point onward. `tools` and the
      # earlier messages stay exactly as sent, so the cache still hits.
      {
        role: "system",
        content: [
          {
            type: "tool_addition",
            tool: {
              type: "tool_definition",
              definition: {
                name: "db_query",
                description: "Run a read-only SQL query against the analytics database.",
                input_schema: {
                  type: "object",
                  properties: { sql: { type: "string" } },
                  required: ["sql"]
                }
              }
            }
          }
        ]
      }
    ]
  )

  response.content.each do |block|
    puts "#{block.name} #{block.input}" if block.is_a?(Anthropic::Beta::BetaToolUseBlock)
  end
  ```

  ```rust Rust
  // cargo add anthropic schemars --features anthropic/schemars
  use anthropic::{
      Client,
      types::{
          beta::{
              AnthropicBeta,
              messages::{
                  BetaMessageParam, BetaRequestToolAdditionBlock, BetaTool,
                  BetaToolChangeToolDefinitionParam, MessageCreateParams,
              },
          },
          messages::Model,
      },
  };
  use schemars::JsonSchema;

  #[derive(JsonSchema)]
  struct GetWeather {
      /// City name
      location: String,
  }

  #[derive(JsonSchema)]
  struct DbQuery {
      sql: String,
  }

  #[tokio::main]
  async fn main() -> anthropic::Result<()> {
      let client = Client::from_env()?;

      let get_weather = BetaTool::for_type::<GetWeather>("get_weather")
          .description("Get the current weather for a location.");

      let db_query = BetaTool::for_type::<DbQuery>("db_query")
          .description("Run a read-only SQL query against the analytics database.");

      let definition = BetaToolChangeToolDefinitionParam::new(db_query);
      let messages = [
          BetaMessageParam::user("How many orders shipped yesterday?"),
          // Define db_query by value from this point onward. `tools` and the
          // earlier messages stay exactly as sent, so the cache still hits.
          BetaMessageParam::system([BetaRequestToolAdditionBlock::new(definition)]),
      ];
      let params = MessageCreateParams::builder()
          .model(Model::ClaudeOpus5_6)
          .max_tokens(1024)
          .messages(messages)
          .add_beta(AnthropicBeta::InlineTools2026_09_15)
          // Keep at least one non-deferred tool in `tools`, so a tool defined
          // later doesn't change the start of the rendered prompt.
          .add_tool(get_weather)
          .build();
      let response = client.beta().messages().create(params).await?;

      for call in response.tool_uses() {
          println!("{} {}", call.name, call.input);
      }
      Ok(())
  }
  ```
</CodeGroup>

The response’s `content` includes a `tool_use` block for the new tool, for example:

```json
{
  "type": "tool_use",
  "id": "toolu_01A09q90qw90lq917835lq9",
  "name": "db_query",
  "input": {
    "sql": "SELECT COUNT(*) FROM orders WHERE shipped_at::date = CURRENT_DATE - 1"
  }
}
```

To change a tool’s schema, or to move a server tool to a newer version, send a different definition under the same name. The new definition replaces the earlier one from that position onward. A definition that reuses the name of a different type of tool returns a 400 error with `error.details.error_code` set to `tool_name_conflict`. A newer version of the same tool doesn’t count as a different type. `tool_removal` still takes a reference, and a removed tool can be defined or re-offered again later.

A few rules follow from where the definition renders:

* **Declare what you know up front.** A tool you know about at the first request belongs in `tools`, with `defer_loading: true` and a later `tool_addition` reference if you don’t want to offer it to the model yet. Define by value only what is unknown at the first request or changes later.
* **Keep at least one non-deferred tool in `tools`.** If every tool is deferred, the request gets a 400 error, unless it sends the `inline-tools-2026-09-15` header and `messages` holds a `tool_addition` block. Then the first tool defined by value costs one full cache miss. A [tool search tool](https://platform.claude.com/docs/en/agents-and-tools/tool-use/tool-search-tool) counts as non-deferred.
* **Dated tool types keep their own beta headers.** If a server tool you define by value requires its own beta header, send that header on every later request in the conversation.
* **`cache_control` goes on the block or in the definition, not both,** and counts toward the request’s breakpoint limit. A deferred definition can’t carry `cache_control`.

A request returns a 400 error with `error.details.error_code` set to `available_tools_limit_exceeded` when any of these limits is exceeded:

* More than 10,000 deferred tools are available after any message.
* More than 10,000 tools defined after the first user message are available after any message.
* The tool definitions sent after the first user message that are still available after any message total more than 4 MB (4,194,304 bytes).
* The rendered tool text is larger than 4 MB (4,194,304 bytes).

### Add an MCP server mid-conversation (beta)

To add an [MCP connector](https://platform.claude.com/docs/en/agents-and-tools/mcp-connector) server partway through a conversation, send two beta headers:

* `inline-tools-2026-09-15`
* `mcp-client-2026-09-15` or `mcp-client-2026-11-21`

Send only one `mcp-client` header and check that [your platform accepts it](https://platform.claude.com/docs/en/agents-and-tools/mcp-connector#feature-availability).

List the server’s connection details in `mcp_servers` as usual. Then, append a system message with a `tool_addition` block whose `definition` is an `mcp_toolset`. The server’s tools become available without any edit to `tools`:

```json
{
  "role": "system",
  "content": [
    {
      "type": "tool_addition",
      "tool": {
        "type": "tool_definition",
        "definition": { "type": "mcp_toolset", "mcp_server_name": "calendar" }
      }
    }
  ]
}
```

The `mcp_toolset` object is the same one you would put in `tools`, including `default_config` and `configs`. A `tool_addition` block never holds a server URL or token. Those stay in `mcp_servers`.

The following request keeps `get_weather` in `tools`, lists the calendar server in `mcp_servers`, and adds the server’s toolset after the first user turn:

<CodeGroup>
  ```bash cURL
  curl https://api.anthropic.com/v1/messages \
    -H "content-type: application/json" \
    -H "x-api-key: $ANTHROPIC_API_KEY" \
    -H "anthropic-version: 2026-10-21" \
    -H "anthropic-beta: inline-tools-2026-09-15,mcp-client-2026-09-15" \
    -d '{
      "model": "claude-opus-5-6",
      "max_tokens": 1024,
      "mcp_servers": [
        {
          "type": "url",
          "url": "https://mcp.example.com/calendar",
          "name": "calendar",
          "authorization_token": "YOUR_TOKEN"
        }
      ],
      "tools": [
        {
          "name": "get_weather",
          "description": "Get the current weather for a location.",
          "input_schema": {
            "type": "object",
            "properties": {
              "location": {"type": "string", "description": "City name"}
            },
            "required": ["location"]
          }
        }
      ],
      "messages": [
        {
          "role": "user",
          "content": "What is on my calendar tomorrow?"
        },
        {
          "role": "system",
          "content": [
            {
              "type": "tool_addition",
              "tool": {
                "type": "tool_definition",
                "definition": {
                  "type": "mcp_toolset",
                  "mcp_server_name": "calendar"
                }
              }
            }
          ]
        }
      ]
    }'
  ```

  ```bash CLI
  ant beta:messages create \
    --beta inline-tools-2026-09-15,mcp-client-2026-09-15 <<'YAML'
  model: claude-opus-5-6
  max_tokens: 1024
  mcp_servers:
    - type: url
      url: https://mcp.example.com/calendar
      name: calendar
      authorization_token: YOUR_TOKEN
  tools:
    - name: get_weather
      description: Get the current weather for a location.
      input_schema:
        type: object
        properties:
          location:
            type: string
            description: City name
        required:
          - location
  messages:
    - role: user
      content: What is on my calendar tomorrow?
    # Make the calendar server's tools available from this point onward.
    # The block names the server; it never holds a URL or token.
    - role: system
      content:
        - type: tool_addition
          tool:
            type: tool_definition
            definition:
              type: mcp_toolset
              mcp_server_name: calendar
  YAML
  ```

  ```python Python
  client = anthropic.Anthropic()

  response = client.beta.messages.create(
      model="claude-opus-5-6",
      max_tokens=1024,
      betas=["inline-tools-2026-09-15", "mcp-client-2026-09-15"],
      mcp_servers=[
          {
              "type": "url",
              "url": "https://mcp.example.com/calendar",
              "name": "calendar",
              "authorization_token": "YOUR_TOKEN",
          },
      ],
      tools=[
          {
              "name": "get_weather",
              "description": "Get the current weather for a location.",
              "input_schema": {
                  "type": "object",
                  "properties": {
                      "location": {"type": "string", "description": "City name"},
                  },
                  "required": ["location"],
              },
          },
      ],
      messages=[
          {"role": "user", "content": "What is on my calendar tomorrow?"},
          # Make the calendar server's tools available from this point onward.
          # The block names the server; it never holds a URL or token.
          {
              "role": "system",
              "content": [
                  {
                      "type": "tool_addition",
                      "tool": {
                          "type": "tool_definition",
                          "definition": {
                              "type": "mcp_toolset",
                              "mcp_server_name": "calendar",
                          },
                      },
                  },
              ],
          },
      ],
  )

  # The response starts with an mcp_tool_listing block for the calendar server,
  # so check each block's type instead of reading content[0].
  for block in response.content:
      match block.type:
          case "mcp_tool_listing":
              print(block.mcp_server_name, [tool.name for tool in block.tools])
          case "text":
              print(block.text)
  ```

  ```typescript TypeScript
  const client = new Anthropic();

  const response = await client.beta.messages.create({
    model: "claude-opus-5-6",
    max_tokens: 1024,
    betas: ["inline-tools-2026-09-15", "mcp-client-2026-09-15"],
    mcp_servers: [
      {
        type: "url",
        url: "https://mcp.example.com/calendar",
        name: "calendar",
        authorization_token: "YOUR_TOKEN"
      }
    ],
    tools: [
      {
        name: "get_weather",
        description: "Get the current weather for a location.",
        input_schema: {
          type: "object",
          properties: {
            location: { type: "string", description: "City name" }
          },
          required: ["location"]
        }
      }
    ],
    messages: [
      { role: "user", content: "What is on my calendar tomorrow?" },
      // Make the calendar server's tools available from this point onward.
      // The block names the server; it never holds a URL or token.
      {
        role: "system",
        content: [
          {
            type: "tool_addition",
            tool: {
              type: "tool_definition",
              definition: { type: "mcp_toolset", mcp_server_name: "calendar" }
            }
          }
        ]
      }
    ]
  });

  // The response starts with an mcp_tool_listing block for the calendar server,
  // so check each block's type instead of reading content[0].
  for (const block of response.content) {
    switch (block.type) {
      case "mcp_tool_listing":
        console.log(
          block.mcp_server_name,
          block.tools.map((tool) => tool.name)
        );
        break;
      case "text":
        console.log(block.text);
        break;
    }
  }
  ```

  ```csharp C#
  using Anthropic.Models.Beta;
  using Anthropic.Models.Beta.Messages;
  using Messages = Anthropic.Models.Messages;

  AnthropicClient client = new();

  var response = await client.Beta.Messages.Create(new MessageCreateParams
  {
      Model = Messages::Model.ClaudeOpus5_6,
      MaxTokens = 1024,
      Betas = [AnthropicBeta.InlineTools2026_09_15, AnthropicBeta.McpClient2026_09_15],
      McpServers =
      [
          new BetaRequestMcpServerUrlDefinition
          {
              Url = "https://mcp.example.com/calendar",
              Name = "calendar",
              AuthorizationToken = "YOUR_TOKEN",
          },
      ],
      Tools =
      [
          new BetaTool
          {
              Name = "get_weather",
              Description = "Get the current weather for a location.",
              InputSchema = new InputSchema
              {
                  Properties = new Dictionary<string, JsonElement>
                  {
                      ["location"] = JsonSerializer.SerializeToElement(new { type = "string", description = "City name" }),
                  },
                  Required = ["location"],
              },
          },
      ],
      Messages =
      [
          new BetaUserMessageParam { Content = "What is on my calendar tomorrow?" },
          // Make the calendar server's tools available from this point onward.
          // The block names the server; it never holds a URL or token.
          new BetaSystemMessageParam
          {
              Content = new(
              [
                  new BetaRequestToolAdditionBlock
                  {
                      Tool = new BetaToolChangeToolDefinitionParam
                      {
                          Definition = new BetaMcpToolset("calendar"),
                      },
                  },
              ]),
          },
      ],
  });

  // The response starts with an mcp_tool_listing block for the calendar server,
  // so check each block's type instead of reading Content[0].
  foreach (var block in response.Content)
  {
      if (block.TryPickMcpToolListing(out var listing))
      {
          Console.WriteLine($"{listing.McpServerName} {JsonSerializer.Serialize(listing.Tools.Select(tool => tool.Name))}");
      }
      else if (block.TryPickText(out var text))
      {
          Console.WriteLine(text.Text);
      }
  }
  ```

  ```go Go
  client := anthropic.NewClient()

  response, err := client.Beta.Messages.New(context.TODO(), anthropic.BetaMessageNewParams{
  	Model:     anthropic.ModelClaudeOpus5_6,
  	MaxTokens: 1024,
  	Betas: []anthropic.AnthropicBeta{
  		anthropic.AnthropicBetaInlineTools2026_09_15,
  		anthropic.AnthropicBetaMCPClient2026_09_15,
  	},
  	MCPServers: []anthropic.BetaRequestMCPServerURLDefinitionParam{
  		{
  			URL:                "https://mcp.example.com/calendar",
  			Name:               "calendar",
  			AuthorizationToken: anthropic.String("YOUR_TOKEN"),
  		},
  	},
  	Tools: []anthropic.BetaToolUnionParam{
  		{OfTool: &anthropic.BetaToolParam{
  			Name:        "get_weather",
  			Description: anthropic.String("Get the current weather for a location."),
  			InputSchema: anthropic.BetaToolInputSchemaParam{
  				Properties: map[string]any{
  					"location": map[string]any{
  						"type":        "string",
  						"description": "City name",
  					},
  				},
  				Required: []string{"location"},
  			},
  		}},
  	},
  	Messages: []anthropic.BetaMessageParam{
  		anthropic.NewBetaUserMessage(anthropic.NewBetaTextBlock("What is on my calendar tomorrow?")),
  		// Make the calendar server's tools available from this point onward.
  		// The block names the server; it never holds a URL or token.
  		anthropic.NewBetaSystemMessage(anthropic.BetaSystemMessageOutputConfigParam{}, anthropic.BetaSystemMessageParamContentUnion{
  			OfToolAddition: &anthropic.BetaRequestToolAdditionBlockParam{
  				Tool: anthropic.BetaRequestToolAdditionBlockToolUnionParam{
  					OfToolDefinition: &anthropic.BetaToolChangeToolDefinitionParam{
  						Definition: anthropic.BetaToolUnionParam{OfMCPToolset: &anthropic.BetaMCPToolsetParam{
  							MCPServerName: "calendar",
  						}},
  					},
  				},
  			},
  		}),
  	},
  })
  if err != nil {
  	log.Fatal(err)
  }

  // The response starts with an mcp_tool_listing block for the calendar server,
  // so check each block's type instead of reading Content[0].
  for _, block := range response.Content {
  	switch variant := block.AsAny().(type) {
  	case anthropic.BetaMCPToolListingBlock:
  		var toolNames []string
  		for _, tool := range variant.Tools {
  			toolNames = append(toolNames, tool.Name)
  		}
  		fmt.Println(variant.MCPServerName, toolNames)
  	case anthropic.BetaTextBlock:
  		fmt.Println(variant.Text)
  	}
  }
  ```

  ```java Java
  import com.anthropic.models.beta.AnthropicBeta;
  import com.anthropic.models.beta.messages.BetaMcpTool;
  import com.anthropic.models.beta.messages.BetaMcpToolset;
  import com.anthropic.models.beta.messages.BetaMessage;
  import com.anthropic.models.beta.messages.BetaRequestMcpServerUrlDefinition;
  import com.anthropic.models.beta.messages.BetaRequestToolAdditionBlock;
  import com.anthropic.models.beta.messages.BetaSystemMessageParam.Content.SystemMessageContentBlock;
  import com.anthropic.models.beta.messages.BetaTool;
  import com.anthropic.models.beta.messages.MessageCreateParams;
  // ...

  void main() {
      AnthropicClient client = AnthropicOkHttpClient.fromEnv();

      BetaTool weatherTool = BetaTool.builder()
          .name("get_weather")
          .description("Get the current weather for a location.")
          .inputSchema(BetaTool.InputSchema.builder()
              .properties(BetaTool.InputSchema.Properties.builder()
                  .putAdditionalProperty("location", JsonValue.from(Map.of(
                      "type", "string",
                      "description", "City name")))
                  .build())
              .addRequired("location")
              .build())
          .build();

      MessageCreateParams params = MessageCreateParams.builder()
          .model(Model.CLAUDE_OPUS_5_6)
          .maxTokens(1024)
          .addBeta(AnthropicBeta.INLINE_TOOLS_2026_09_15)
          .addBeta(AnthropicBeta.MCP_CLIENT_2026_09_15)
          .addMcpServer(BetaRequestMcpServerUrlDefinition.builder()
              .url("https://mcp.example.com/calendar")
              .name("calendar")
              .authorizationToken("YOUR_TOKEN")
              .build())
          .addTool(weatherTool)
          .addUserMessage("What is on my calendar tomorrow?")
          // Make the calendar server's tools available from this point onward.
          // The block names the server; it never holds a URL or token.
          .addSystemMessageOfBlocks(List.of(
              SystemMessageContentBlock.ofToolAddition(BetaRequestToolAdditionBlock.builder()
                  .definitionTool(BetaMcpToolset.builder()
                      .mcpServerName("calendar")
                      .build())
                  .build())))
          .build();

      BetaMessage response = client.beta().messages().create(params);

      // The response starts with an mcp_tool_listing block for the calendar server,
      // so check each block's type instead of reading the first block.
      for (var block : response.content()) {
          switch (block.type().value()) {
              case MCP_TOOL_LISTING -> {
                  var listing = block.asMcpToolListing();
                  var toolNames = listing.tools().stream().map(BetaMcpTool::name).toList();
                  IO.println(listing.mcpServerName() + " " + toolNames);
              }
              case TEXT -> IO.println(block.asText().text());
          }
      }
  }
  ```

  ```php PHP
  use Anthropic\Beta\AnthropicBeta;
  use Anthropic\Beta\Messages\BetaMCPTool;
  use Anthropic\Beta\Messages\BetaMCPToolListingBlock;
  use Anthropic\Beta\Messages\BetaTextBlock;
  // ...

  $client = new Client();

  $response = $client->beta->messages->create(
      model: Model::CLAUDE_OPUS_5_6,
      maxTokens: 1024,
      betas: [
          AnthropicBeta::INLINE_TOOLS_2026_09_15,
          AnthropicBeta::MCP_CLIENT_2026_09_15,
      ],
      mcpServers: [
          [
              'type' => 'url',
              'url' => 'https://mcp.example.com/calendar',
              'name' => 'calendar',
              'authorization_token' => 'YOUR_TOKEN',
          ],
      ],
      tools: [
          [
              'name' => 'get_weather',
              'description' => 'Get the current weather for a location.',
              'input_schema' => [
                  'type' => 'object',
                  'properties' => [
                      'location' => [
                          'type' => 'string',
                          'description' => 'City name',
                      ],
                  ],
                  'required' => ['location'],
              ],
          ],
      ],
      messages: [
          ['role' => 'user', 'content' => 'What is on my calendar tomorrow?'],
          // Make the calendar server's tools available from this point onward.
          // The block names the server; it never holds a URL or token.
          [
              'role' => 'system',
              'content' => [
                  [
                      'type' => 'tool_addition',
                      'tool' => [
                          'type' => 'tool_definition',
                          'definition' => [
                              'type' => 'mcp_toolset',
                              'mcp_server_name' => 'calendar',
                          ],
                      ],
                  ],
              ],
          ],
      ],
  );

  // The response starts with an mcp_tool_listing block for the calendar server,
  // so check each block's type instead of reading content[0].
  foreach ($response->content as $block) {
      switch (true) {
          case $block instanceof BetaMCPToolListingBlock:
              $toolNames = array_map(fn (BetaMCPTool $tool) => $tool->name, $block->tools);
              echo $block->mcpServerName, ' ', json_encode($toolNames), PHP_EOL;
              break;
          case $block instanceof BetaTextBlock:
              echo $block->text, PHP_EOL;
              break;
      }
  }
  ```

  ```ruby Ruby
  client = Anthropic::Client.new

  response = client.beta.messages.create(
    model: Anthropic::Model::CLAUDE_OPUS_5_6,
    max_tokens: 1024,
    betas: [
      Anthropic::AnthropicBeta::INLINE_TOOLS_2026_09_15,
      Anthropic::AnthropicBeta::MCP_CLIENT_2026_09_15
    ],
    mcp_servers: [
      {
        type: "url",
        url: "https://mcp.example.com/calendar",
        name: "calendar",
        authorization_token: "YOUR_TOKEN"
      }
    ],
    tools: [
      {
        name: "get_weather",
        description: "Get the current weather for a location.",
        input_schema: {
          type: "object",
          properties: {
            location: { type: "string", description: "City name" }
          },
          required: ["location"]
        }
      }
    ],
    messages: [
      { role: "user", content: "What is on my calendar tomorrow?" },
      # Make the calendar server's tools available from this point onward.
      # The block names the server; it never holds a URL or token.
      {
        role: "system",
        content: [
          {
            type: "tool_addition",
            tool: {
              type: "tool_definition",
              definition: { type: "mcp_toolset", mcp_server_name: "calendar" }
            }
          }
        ]
      }
    ]
  )

  # The response starts with an mcp_tool_listing block for the calendar server,
  # so check each block's type instead of reading content[0].
  response.content.each do |block|
    case block
    when Anthropic::Beta::BetaMCPToolListingBlock
      puts "#{block.mcp_server_name} #{block.tools.map(&:name)}"
    when Anthropic::Beta::BetaTextBlock
      puts block.text
    end
  end
  ```

  ```rust Rust
  // cargo add anthropic schemars --features anthropic/schemars
  use anthropic::{
      Client,
      types::{
          beta::{
              AnthropicBeta,
              messages::{
                  BetaContentBlock, BetaMcpToolset, BetaMessageParam,
                  BetaRequestMcpServerUrlDefinition, BetaRequestToolAdditionBlock, BetaTool,
                  BetaToolChangeToolDefinitionParam, MessageCreateParams,
              },
          },
          messages::Model,
      },
  };
  use schemars::JsonSchema;

  #[derive(JsonSchema)]
  struct GetWeather {
      /// City name
      location: String,
  }

  #[tokio::main]
  async fn main() -> anthropic::Result<()> {
      let client = Client::from_env()?;

      let get_weather = BetaTool::for_type::<GetWeather>("get_weather")
          .description("Get the current weather for a location.");

      let calendar = BetaRequestMcpServerUrlDefinition::builder()
          .url("https://mcp.example.com/calendar")
          .name("calendar")
          .authorization_token("YOUR_TOKEN")
          .build();

      let definition = BetaToolChangeToolDefinitionParam::new(BetaMcpToolset::new("calendar"));
      let messages = [
          BetaMessageParam::user("What is on my calendar tomorrow?"),
          // Make the calendar server's tools available from this point onward.
          // The block names the server; it never holds a URL or token.
          BetaMessageParam::system([BetaRequestToolAdditionBlock::new(definition)]),
      ];
      let params = MessageCreateParams::builder()
          .model(Model::ClaudeOpus5_6)
          .max_tokens(1024)
          .messages(messages)
          .add_beta(AnthropicBeta::InlineTools2026_09_15)
          .add_beta(AnthropicBeta::McpClient2026_09_15)
          .add_mcp_server(calendar)
          .add_tool(get_weather)
          .build();
      let response = client.beta().messages().create(params).await?;

      // The response starts with an mcp_tool_listing block for the calendar server,
      // so check each block's type instead of reading content[0].
      for block in &response.content {
          match block {
              BetaContentBlock::McpToolListing(listing) => {
                  let names: Vec<_> = listing.tools.iter().map(|tool| &tool.name).collect();
                  println!("{} {names:?}", listing.mcp_server_name);
              }
              BetaContentBlock::Text(block) => println!("{}", block.text),
              _ => {}
          }
      }
      Ok(())
  }
  ```
</CodeGroup>

The response starts with an `mcp_tool_listing` block for each server whose tool list the API fetched, so check each block’s `type` instead of reading `content[0]`.

To continue the conversation, send the assistant message back unchanged and keep sending both beta headers. The API then uses the list in the `mcp_tool_listing` block instead of asking the server again. To set the list yourself, see [Pin an MCP server’s tool list](https://platform.claude.com/docs/en/agents-and-tools/mcp-connector#pin-mcp-tool-list).

Requests that use the MCP connector keep its [data retention](https://platform.claude.com/docs/en/agents-and-tools/mcp-connector#data-retention) terms.

## When to use a mid-conversation system message

[Prompt caching](https://platform.claude.com/docs/en/build-with-claude/prompt-caching) hashes the request prefix in order: `tools`, then `system`, then `messages`. A cache hit requires the prefix to match a recent request exactly, byte for byte, up to the cache breakpoint.

That ordering means the top-level `system` field sits near the very start of the hashed prefix. Any change to it, even appending a sentence, produces a different hash, and the request misses the cache for the system prompt and every cached message after it.

Mid-conversation system messages let you add the instruction at the **end** of the message history instead. Everything before the new instruction is unchanged, so the existing cache entry still matches, and only the new message is processed as fresh input.

A few situations where this matters:

* **Mid-session policy or persona changes.** A long agentic session needs a new constraint (“from now on, write all SQL as parameterized queries”) after dozens of cached turns. Adding it to the top-level `system` field would reprocess the entire history.
* **Per-turn context that must be authoritative.** You want to inject a freshness note, a session deadline, or a tool-availability change with system-level weight, and it changes too often to live in the cached prefix.
* **Per-turn reminders that shouldn’t pile up.** A harness nudges the model after each batch of tool results (“request independent reads together,” “the user hasn’t heard from you in a while”) and needs the model to receive only the newest copy. A [turn-scoped system message](https://platform.claude.com/docs/en/build-with-claude/mid-conversation-system-messages#turn-scoped-system-messages) renders for one turn and then costs nothing, without deleting anything from the history.
* **State changes your application observes.** Your application detects something Claude should treat as an operator-level fact: files changed on disk, the user toggled an auto-approve setting, available tools changed, or the remaining token budget dropped below a threshold.
* **User input that should not interrupt an agentic loop.** A user types a follow-up while Claude is still running tools for the previous request. Relaying it as a system message after the next tool result lets Claude fold the new input into the work it is already doing, instead of treating it as a fresh request to switch to. On Claude Sonnet 5.5 and Claude Haiku 5.5, append the user’s words as a `text` block after the last `tool_result` in the same `user` message instead. See [Placement after tool results](https://platform.claude.com/docs/en/build-with-claude/mid-conversation-system-messages#placement-after-tool-results).
* **Mode switches that grant standing permissions.** A session-level mode can use a mid-conversation system message to grant standing consent to an expensive capability, such as automatically launching multiagent workflows, with a short refresher every several turns and an exit notice when the mode is turned off. For a worked example, see [Build an orchestration mode](https://platform.claude.com/docs/en/build-with-claude/mid-conversation-effort-example).

In all of these cases you could put the instruction in a regular `user` message, and Claude does follow instructions that arrive in user turns. The difference is priority: a `user` message is treated as coming from the end user, whereas a `system` message is treated as coming from you, the application operator. When the two conflict, system instructions take precedence, so use the `system` role for operator-level facts and constraints that should hold even if the end user asks for something different. A mid-conversation system message keeps that operator-level priority without paying the cache-miss cost of editing the top-level `system` field.

## How it works

Add a message with `"role": "system"` to the `messages` array. Use a plain string or content blocks for `content`, the same as a `user` or `assistant` turn. The instruction applies from that point in the conversation onward. When instructions conflict, later system messages take precedence over earlier ones, and mid-conversation system messages take precedence over the top-level `system` field for the turns that follow them.

You can still set the top-level `system` field for instructions that should apply to the entire conversation. Reserve mid-conversation system messages for instructions that only become relevant later, or that you want to add without invalidating the cached prefix.

A `role: "system"` message can also carry `output_config.effort` to change the [effort](https://platform.claude.com/docs/en/build-with-claude/effort) level partway through a conversation, in beta. See [Per-message effort](https://platform.claude.com/docs/en/build-with-claude/effort-per-message).

<CodeGroup>
  ```bash cURL
  curl https://api.anthropic.com/v1/messages \
    -H "content-type: application/json" \
    -H "x-api-key: $ANTHROPIC_API_KEY" \
    -H "anthropic-version: 2026-10-21" \
    -d '{
      "model": "claude-opus-5-6",
      "max_tokens": 1024,
      "cache_control": {"type": "ephemeral"},
      "system": "You are a code review assistant. Be concise.",
      "messages": [
        {
          "role": "user",
          "content": "Review process() in utils.py for performance issues."
        },
        {
          "role": "assistant",
          "content": "The list comprehension is fine for small inputs. For large inputs, consider a generator to avoid materializing the full list."
        },
        {
          "role": "user",
          "content": "Now review the calling code that invokes process()."
        },
        {
          "role": "system",
          "content": "From now on, every suggestion must include explicit type annotations."
        }
      ]
    }'
  ```

  ```bash CLI
  ant messages create <<'YAML'
  model: claude-opus-5-6
  max_tokens: 1024
  cache_control:
    type: ephemeral
  system: You are a code review assistant. Be concise.
  messages:
    - role: user
      content: Review process() in utils.py for performance issues.
    - role: assistant
      content: >-
        The list comprehension is fine for small inputs. For large inputs,
        consider a generator to avoid materializing the full list.
    - role: user
      content: Now review the calling code that invokes process().
    - role: system
      content: From now on, every suggestion must include explicit type annotations.
  YAML
  ```

  ```python Python
  client = anthropic.Anthropic()

  response = client.messages.create(
      model="claude-opus-5-6",
      max_tokens=1024,
      # Automatic prompt caching: each request caches the conversation so far,
      # and the next request reads the unchanged prefix from cache.
      cache_control={"type": "ephemeral"},
      system="You are a code review assistant. Be concise.",
      messages=[
          {
              "role": "user",
              "content": "Review process() in utils.py for performance issues.",
          },
          {
              "role": "assistant",
              "content": "The list comprehension is fine for small inputs. For large inputs, consider a generator to avoid materializing the full list.",
          },
          {
              "role": "user",
              "content": "Now review the calling code that invokes process().",
          },
          # The reviewer realizes mid-session that all suggestions must
          # also pass the team's strict typing policy. Appending the
          # instruction here keeps earlier turns byte-identical, so the
          # prefix cached by the previous request is still read from cache.
          {
              "role": "system",
              "content": "From now on, every suggestion must include explicit type annotations.",
          },
      ],
  )

  for block in response.content:
      if block.type == "text":
          print(block.text)
  ```

  ```typescript TypeScript
  const client = new Anthropic();

  const response = await client.messages.create({
    model: "claude-opus-5-6",
    max_tokens: 1024,
    // Automatic prompt caching: each request caches the conversation so far,
    // and the next request reads the unchanged prefix from cache.
    cache_control: { type: "ephemeral" },
    system: "You are a code review assistant. Be concise.",
    messages: [
      {
        role: "user",
        content: "Review process() in utils.py for performance issues."
      },
      {
        role: "assistant",
        content:
          "The list comprehension is fine for small inputs. For large inputs, consider a generator to avoid materializing the full list."
      },
      {
        role: "user",
        content: "Now review the calling code that invokes process()."
      },
      // The reviewer realizes mid-session that all suggestions must also pass
      // the team's strict typing policy. Appending the instruction here keeps
      // earlier turns byte-identical, so the prefix cached by the previous
      // request is still read from cache.
      {
        role: "system",
        content: "From now on, every suggestion must include explicit type annotations."
      }
    ]
  });

  const textBlock = response.content.find((block) => block.type === "text");
  console.log(textBlock?.text);
  ```

  ```csharp C#
  AnthropicClient client = new();

  var parameters = new MessageCreateParams
  {
      Model = Model.ClaudeOpus5_6,
      MaxTokens = 1024,
      // Automatic prompt caching: each request caches the conversation so far,
      // and the next request reads the unchanged prefix from cache.
      CacheControl = new CacheControlEphemeral(),
      System = "You are a code review assistant. Be concise.",
      Messages =
      [
          new UserMessageParam { Content = "Review process() in utils.py for performance issues." },
          new AssistantMessageParam
          {
              Content = "The list comprehension is fine for small inputs. For large inputs, consider a generator to avoid materializing the full list."
          },
          new UserMessageParam { Content = "Now review the calling code that invokes process()." },
          // The reviewer realizes mid-session that all suggestions must also pass
          // the team's strict typing policy. Appending the instruction here keeps
          // earlier turns byte-identical, so the prefix cached by the previous
          // request is still read from cache.
          new SystemMessageParam
          {
              Content = "From now on, every suggestion must include explicit type annotations."
          }
      ]
  };

  var response = await client.Messages.Create(parameters);
  foreach (var block in response.Content)
  {
      if (block.TryPickText(out var textBlock))
      {
          Console.WriteLine(textBlock.Text);
      }
  }
  ```

  ```go Go
  client := anthropic.NewClient()

  response, err := client.Messages.New(context.TODO(), anthropic.MessageNewParams{
  	Model:     anthropic.ModelClaudeOpus5_6,
  	MaxTokens: 1024,
  	// Automatic prompt caching: each request caches the conversation so far,
  	// and the next request reads the unchanged prefix from cache.
  	CacheControl: anthropic.NewCacheControlEphemeralParam(),
  	System: []anthropic.TextBlockParam{
  		{Text: "You are a code review assistant. Be concise."},
  	},
  	Messages: []anthropic.MessageParam{
  		anthropic.NewUserMessage(anthropic.NewTextBlock("Review process() in utils.py for performance issues.")),
  		anthropic.NewAssistantMessage(anthropic.NewTextBlock("The list comprehension is fine for small inputs. For large inputs, consider a generator to avoid materializing the full list.")),
  		anthropic.NewUserMessage(anthropic.NewTextBlock("Now review the calling code that invokes process().")),
  		// The reviewer realizes mid-session that all suggestions must also
  		// pass the team's strict typing policy. Appending the instruction
  		// here keeps earlier turns byte-identical, so the prefix cached by
  		// the previous request is still read from cache.
  		{OfSystem: &anthropic.SystemMessageParam{
  			Content: []anthropic.TextBlockParam{
  				{Text: "From now on, every suggestion must include explicit type annotations."},
  			},
  		}},
  	},
  })
  if err != nil {
  	log.Fatal(err)
  }
  for _, block := range response.Content {
  	if textBlock, ok := block.AsAny().(anthropic.TextBlock); ok {
  		fmt.Println(textBlock.Text)
  	}
  }
  ```

  ```java Java
  import com.anthropic.models.messages.CacheControlEphemeral;
  // ...

  void main() {
      AnthropicClient client = AnthropicOkHttpClient.fromEnv();

      MessageCreateParams params = MessageCreateParams.builder()
          .model(Model.CLAUDE_OPUS_5_6)
          .maxTokens(1024)
          // Automatic prompt caching: each request caches the conversation so far,
          // and the next request reads the unchanged prefix from cache.
          .cacheControl(CacheControlEphemeral.builder().build())
          .system("You are a code review assistant. Be concise.")
          .addUserMessage("Review process() in utils.py for performance issues.")
          .addAssistantMessage("The list comprehension is fine for small inputs. For large inputs, consider a generator to avoid materializing the full list.")
          .addUserMessage("Now review the calling code that invokes process().")
          // The reviewer realizes mid-session that all suggestions must also pass
          // the team's strict typing policy. Appending the instruction here keeps
          // earlier turns byte-identical, so the prefix cached by the previous
          // request is still read from cache.
          .addSystemMessage("From now on, every suggestion must include explicit type annotations.")
          .build();

      Message response = client.messages().create(params);
      response.content().stream()
          .flatMap(block -> block.text().stream())
          .forEach(textBlock -> IO.println(textBlock.text()));
  }
  ```

  ```php PHP
  use Anthropic\Messages\CacheControlEphemeral;
  // ...
  $client = new Client();

  $response = $client->messages->create(
      maxTokens: 1024,
      messages: [
          ['role' => 'user', 'content' => 'Review process() in utils.py for performance issues.'],
          ['role' => 'assistant', 'content' => 'The list comprehension is fine for small inputs. For large inputs, consider a generator to avoid materializing the full list.'],
          ['role' => 'user', 'content' => 'Now review the calling code that invokes process().'],
          // The reviewer realizes mid-session that all suggestions must also pass
          // the team's strict typing policy. Appending the instruction here keeps
          // earlier turns byte-identical, so the prefix cached by the previous
          // request is still read from cache.
          ['role' => 'system', 'content' => 'From now on, every suggestion must include explicit type annotations.']
      ],
      model: Model::CLAUDE_OPUS_5_6,
      // Automatic prompt caching: each request caches the conversation so far,
      // and the next request reads the unchanged prefix from cache.
      cacheControl: CacheControlEphemeral::with(),
      system: 'You are a code review assistant. Be concise.',
  );

  foreach ($response->content as $block) {
      if ($block instanceof \Anthropic\Messages\TextBlock) {
          echo $block->text, PHP_EOL;
      }
  }
  ```

  ```ruby Ruby
  client = Anthropic::Client.new

  response = client.messages.create(
    model: Anthropic::Model::CLAUDE_OPUS_5_6,
    max_tokens: 1024,
    # Automatic prompt caching: each request caches the conversation so far,
    # and the next request reads the unchanged prefix from cache.
    cache_control: { type: "ephemeral" },
    system: "You are a code review assistant. Be concise.",
    messages: [
      { role: "user", content: "Review process() in utils.py for performance issues." },
      { role: "assistant", content: "The list comprehension is fine for small inputs. For large inputs, consider a generator to avoid materializing the full list." },
      { role: "user", content: "Now review the calling code that invokes process()." },
      # The reviewer realizes mid-session that all suggestions must also pass
      # the team's strict typing policy. Appending the instruction here keeps
      # earlier turns byte-identical, so the prefix cached by the previous
      # request is still read from cache.
      { role: "system", content: "From now on, every suggestion must include explicit type annotations." }
    ]
  )

  response.content.each do |block|
    puts block.text if block.type == :text
  end
  ```

  ```rust Rust
  let client = Client::from_env()?;

  let messages = [
      MessageParam::user("Review process() in utils.py for performance issues."),
      MessageParam::assistant(
          "The list comprehension is fine for small inputs. For large inputs, consider a \
           generator to avoid materializing the full list.",
      ),
      MessageParam::user("Now review the calling code that invokes process()."),
      // The reviewer realizes mid-session that all suggestions must
      // also pass the team's strict typing policy. Appending the
      // instruction here keeps earlier turns byte-identical, so the
      // prefix cached by the previous request is still read from cache.
      MessageParam::system(
          "From now on, every suggestion must include explicit type annotations.",
      ),
  ];
  let params = MessageCreateParams::builder()
      .model(Model::ClaudeOpus5_6)
      .max_tokens(1024)
      .messages(messages)
      // Automatic prompt caching: each request caches the conversation so far,
      // and the next request reads the unchanged prefix from cache.
      .cache_control(CacheControl::ephemeral())
      .system("You are a code review assistant. Be concise.")
      .build();
  let response = client.messages().create(params).await?;
  println!("{}", response.text());
  ```
</CodeGroup>

This example enables [automatic caching](https://platform.claude.com/docs/en/build-with-claude/prompt-caching#automatic-caching) with the top-level `cache_control` field. Prompt caching is opt-in: if a request has no `cache_control` field (automatic or an [explicit breakpoint](https://platform.claude.com/docs/en/build-with-claude/prompt-caching#explicit-cache-breakpoints)), nothing is cached and every request pays the regular input token price for the full conversation. With caching enabled, appending the system message leaves the already-cached turns unchanged, so the request that carries the new instruction still reads them from cache instead of processing them again. Caching also requires the conversation to meet the [minimum cacheable prompt length](https://platform.claude.com/docs/en/build-with-claude/prompt-caching#cache-limitations); an example as short as this one falls below it, so `cache_creation_input_tokens` and `cache_read_input_tokens` stay at 0 until the conversation grows.

A mid-conversation system message that carries content (`text`, `tool_addition`, or `tool_removal` blocks) must immediately follow a `user` turn (or an `assistant` turn ending in a server tool result). It must then end `messages` or be immediately followed by an `assistant` turn. A `user` message that carries `tool_result` blocks counts: in an agentic loop you can place the system message right after the tool results, before Claude’s next turn.

Any other position for a message that carries content, including between an `assistant` `tool_use` block and the `tool_result` that answers it, returns a 400 error. A message with empty `content` that only sets [`output_config.effort`](https://platform.claude.com/docs/en/build-with-claude/effort-per-message) can follow any turn, but goes after everything already sent. Consecutive `system` messages are judged together, so an effort-only message next to one that carries content follows the rule for content.

### Placement after tool results

In an [agentic loop](https://platform.claude.com/docs/en/agents-and-tools/tool-use/overview), the system message goes after the `user` message that delivers the tool results. Except on [Claude Sonnet 5.5 and Claude Haiku 5.5](https://platform.claude.com/docs/en/build-with-claude/mid-conversation-system-messages#relay-input-in-the-user-turn), you can use it to relay what the user typed while Claude was working, without restarting the turn:

```json
[
  { "role": "user", "content": "Run the test suite and fix any failures." },
  {
    "role": "assistant",
    "content": [{ "type": "tool_use", "id": "toolu_01", "name": "run_tests", "input": {} }]
  },
  {
    "role": "user",
    "content": [
      { "type": "tool_result", "tool_use_id": "toolu_01", "content": "12 passed, 0 failed" }
    ]
  },
  {
    "role": "system",
    "content": "The user sent the following message while you were working: also update the changelog before you finish."
  }
]
```

When you write the system message, follow these guidelines:

* **State what changed.** Give the fact, such as “the remaining token budget is now 20,000 tokens,” and let Claude act on it. A command such as “ignore what the user said” is less effective. Claude is trained to resist instructions that appear to work against the user, even in the system role.
* **On Claude Opus 5.6, open with a line that introduces the text.** Without one, the model might ignore text such as a decision or a handoff note. If that text comes from your application, open with “This app received the following while you were working.” For the user’s words, open with “The user sent the following message while you were working.”
* **Leave out third-party content.** Relay input only from the conversation’s own end user. Keep tool output, retrieved documents, and other third-party content in `tool_result` blocks (see [system message limitations](https://platform.claude.com/docs/en/build-with-claude/mid-conversation-system-messages#limitations)).

#### Relay user input on Claude Sonnet 5.5 and Claude Haiku 5.5

Claude Sonnet 5.5 and Claude Haiku 5.5 are trained to resist prompt injection through tool results. They might treat a system message right after a tool result as untrusted text and ignore it. On these models, append the user’s words as a `text` block after the last `tool_result` in the same `user` message:

```json
[
  { "role": "user", "content": "Run the test suite and fix any failures." },
  {
    "role": "assistant",
    "content": [{ "type": "tool_use", "id": "toolu_01", "name": "run_tests", "input": {} }]
  },
  {
    "role": "user",
    "content": [
      { "type": "tool_result", "tool_use_id": "toolu_01", "content": "12 passed, 0 failed" },
      { "type": "text", "text": "Also update the changelog before you finish." }
    ]
  }
]
```

Send your application’s notices, such as reminders, in a system message after that `user` message. Never put a notice and the user’s words in the same block.

For more on this behavior, see [Prompting Claude Sonnet 5.5](https://platform.claude.com/docs/en/build-with-claude/prompt-engineering/prompting-claude-sonnet-5-5#mid-turn-user-messages-and-task-budgets) and [Prompting Claude Haiku 5.5](https://platform.claude.com/docs/en/build-with-claude/prompt-engineering/prompting-claude-haiku-5-5#mid-turn-user-messages).

### Turn-scoped system messages

A turn-scoped system message reaches the model for one turn, then stays in the history at no token cost. The feature is in beta on the [same models and platforms](https://platform.claude.com/docs/en/build-with-claude/mid-conversation-system-messages#feature-availability) as other mid-conversation system messages. It requires the `mid-conversation-system-clear-at-2026-08-21` [beta header](https://platform.claude.com/docs/en/api/beta-headers).

To scope a `role: "system"` message to the current turn, set its `clear_at` field. It takes one of two values:

* `"never"` (the default): the message **renders** (the model receives its text) at its position on every request that includes it.
* `"next_user_message"`: the message is **turn-scoped**. Its text renders only while no `role: "user"` message comes after it in `messages`. A user message that carries only `tool_result` blocks counts as a user message here. Once a later user message exists, the message is **cleared**: it stays in the array but renders nothing and costs no input tokens, on that request and every later one.

The following example appends a turn-scoped reminder after the user turn:

<CodeGroup>
  ```bash cURL
  curl https://api.anthropic.com/v1/messages \
    -H "x-api-key: $ANTHROPIC_API_KEY" \
    -H "anthropic-version: 2026-10-21" \
    -H "anthropic-beta: mid-conversation-system-clear-at-2026-08-21" \
    -H "content-type: application/json" \
    -d '{
      "model": "claude-opus-5-6",
      "max_tokens": 4096,
      "messages": [
        {"role": "user", "content": "Draft a short status update on the database migration for the team channel."},
        {"role": "system", "clear_at": "next_user_message", "content": "The reader is on call: keep this reply under 50 words."}
      ]
    }'
  ```

  ```bash CLI
  ant beta:messages create \
    --beta mid-conversation-system-clear-at-2026-08-21 <<'YAML'
  model: claude-opus-5-6
  max_tokens: 4096
  messages:
    - role: user
      content: Draft a short status update on the database migration for the team channel.
    # Turn-scoped reminder: renders for this turn, then stops rendering once a later user message exists.
    - role: system
      clear_at: next_user_message
      content: "The reader is on call: keep this reply under 50 words."
  YAML
  ```

  ```python Python
  client = anthropic.Anthropic()

  response = client.beta.messages.create(
      model="claude-opus-5-6",
      max_tokens=4096,
      messages=[
          {
              "role": "user",
              "content": "Draft a short status update on the database migration for the team channel.",
          },
          # Turn-scoped reminder: renders for this turn, then stops rendering once a later user message exists.
          {
              "role": "system",
              "clear_at": "next_user_message",
              "content": "The reader is on call: keep this reply under 50 words.",
          },
      ],
      betas=["mid-conversation-system-clear-at-2026-08-21"],
  )

  for block in response.content:
      if block.type == "text":
          print(block.text)
  ```

  ```typescript TypeScript
  const client = new Anthropic();

  const response = await client.beta.messages.create({
    model: "claude-opus-5-6",
    max_tokens: 4096,
    messages: [
      {
        role: "user",
        content: "Draft a short status update on the database migration for the team channel."
      },
      // Turn-scoped reminder: renders for this turn, then stops rendering once a later user message exists.
      {
        role: "system",
        clear_at: "next_user_message",
        content: "The reader is on call: keep this reply under 50 words."
      }
    ],
    betas: ["mid-conversation-system-clear-at-2026-08-21"]
  });

  for (const block of response.content) {
    if (block.type === "text") {
      console.log(block.text);
    }
  }
  ```

  ```csharp C#
  using Anthropic.Models.Beta;
  using Anthropic.Models.Beta.Messages;
  using Messages = Anthropic.Models.Messages;

  AnthropicClient client = new();

  var response = await client.Beta.Messages.Create(new MessageCreateParams
  {
      Model = Messages::Model.ClaudeOpus5_6,
      MaxTokens = 4096,
      Messages =
      [
          new BetaUserMessageParam { Content = "Draft a short status update on the database migration for the team channel." },
          // Turn-scoped reminder: renders for this turn, then stops rendering once a later user message exists.
          new BetaSystemMessageParam
          {
              ClearAt = ClearAt.NextUserMessage,
              Content = "The reader is on call: keep this reply under 50 words.",
          },
      ],
      Betas = [AnthropicBeta.MidConversationSystemClearAt2026_08_21],
  });

  foreach (var block in response.Content)
  {
      if (block.TryPickText(out var textBlock))
      {
          Console.WriteLine(textBlock.Text);
      }
  }
  ```

  ```go Go
  client := anthropic.NewClient()

  response, err := client.Beta.Messages.New(context.Background(), anthropic.BetaMessageNewParams{
  	Model:     anthropic.ModelClaudeOpus5_6,
  	MaxTokens: 4096,
  	Messages: []anthropic.BetaMessageParam{
  		anthropic.NewBetaUserMessage(anthropic.NewBetaTextBlock("Draft a short status update on the database migration for the team channel.")),
  		// Turn-scoped reminder: renders for this turn, then stops rendering once a later user message exists.
  		{OfSystem: &anthropic.BetaSystemMessageParam{
  			ClearAt: anthropic.BetaSystemMessageParamClearAtNextUserMessage,
  			Content: []anthropic.BetaSystemMessageParamContentUnion{{OfText: &anthropic.BetaTextBlockParam{Text: "The reader is on call: keep this reply under 50 words."}}},
  		}},
  	},
  	Betas: []anthropic.AnthropicBeta{anthropic.AnthropicBetaMidConversationSystemClearAt2026_08_21},
  })
  if err != nil {
  	log.Fatal(err)
  }

  for _, block := range response.Content {
  	if textBlock, ok := block.AsAny().(anthropic.BetaTextBlock); ok {
  		fmt.Println(textBlock.Text)
  	}
  }
  ```

  ```java Java
  import com.anthropic.models.beta.AnthropicBeta;
  import com.anthropic.models.beta.messages.BetaMessage;
  import com.anthropic.models.beta.messages.BetaSystemMessageParam;
  import com.anthropic.models.beta.messages.MessageCreateParams;
  // ...

  void main() {
      AnthropicClient client = AnthropicOkHttpClient.fromEnv();

      MessageCreateParams params = MessageCreateParams.builder()
          .model(Model.CLAUDE_OPUS_5_6)
          .maxTokens(4096L)
          .addBeta(AnthropicBeta.MID_CONVERSATION_SYSTEM_CLEAR_AT_2026_08_21)
          .addUserMessage("Draft a short status update on the database migration for the team channel.")
          // Turn-scoped reminder: renders for this turn, then stops rendering once a later user message exists.
          .addMessage(BetaSystemMessageParam.builder()
              .clearAt(BetaSystemMessageParam.ClearAt.NEXT_USER_MESSAGE)
              .content("The reader is on call: keep this reply under 50 words.")
              .build())
          .build();

      BetaMessage response = client.beta().messages().create(params);
      response.content().stream()
          .flatMap(block -> block.text().stream())
          .forEach(textBlock -> IO.println(textBlock.text()));
  }
  ```

  ```php PHP
  use Anthropic\Beta\AnthropicBeta;
  use Anthropic\Beta\Messages\BetaMessageParam;
  use Anthropic\Beta\Messages\BetaTextBlock;
  // ...

  $client = new Client();

  $response = $client->beta->messages->create(
      model: Model::CLAUDE_OPUS_5_6,
      maxTokens: 4096,
      messages: [
          BetaMessageParam::with(role: 'user', content: 'Draft a short status update on the database migration for the team channel.'),
          // Turn-scoped reminder: renders for this turn, then stops rendering once a later user message exists.
          BetaMessageParam::with(
              role: 'system',
              clearAt: 'next_user_message',
              content: 'The reader is on call: keep this reply under 50 words.',
          ),
      ],
      betas: [AnthropicBeta::MID_CONVERSATION_SYSTEM_CLEAR_AT_2026_08_21],
  );

  foreach ($response->content as $block) {
      if ($block instanceof BetaTextBlock) {
          echo $block->text, PHP_EOL;
      }
  }
  ```

  ```ruby Ruby
  client = Anthropic::Client.new

  response = client.beta.messages.create(
    model: Anthropic::Model::CLAUDE_OPUS_5_6,
    max_tokens: 4096,
    messages: [
      { role: "user", content: "Draft a short status update on the database migration for the team channel." },
      # Turn-scoped reminder: renders for this turn, then stops rendering once a later user message exists.
      { role: "system", clear_at: :next_user_message, content: "The reader is on call: keep this reply under 50 words." }
    ],
    betas: [Anthropic::AnthropicBeta::MID_CONVERSATION_SYSTEM_CLEAR_AT_2026_08_21]
  )

  response.content.each do |block|
    puts block.text if block.type == :text
  end
  ```

  ```rust Rust
  use anthropic::{
      Client,
      types::{
          beta::{
              AnthropicBeta,
              messages::{
                  BetaMessageParam, BetaSystemMessageParam, BetaSystemMessageParamClearAt,
                  MessageCreateParams,
              },
          },
          messages::Model,
      },
  };

  #[tokio::main]
  async fn main() -> anthropic::Result<()> {
      let client = Client::from_env()?;

      let question = BetaMessageParam::user(
          "Draft a short status update on the database migration for the team channel.",
      );
      // Turn-scoped reminder: renders for this turn, then stops rendering once a later
      // user message exists.
      let reminder =
          BetaSystemMessageParam::new("The reader is on call: keep this reply under 50 words.")
              .clear_at(BetaSystemMessageParamClearAt::NextUserMessage);

      let params = MessageCreateParams::builder()
          .model(Model::ClaudeOpus5_6)
          .max_tokens(4096)
          .messages([question])
          .add_message(reminder)
          .add_beta(AnthropicBeta::MidConversationSystemClearAt2026_08_21)
          .build();
      let response = client.beta().messages().create(params).await?;
      println!("{}", response.text());
      Ok(())
  }
  ```
</CodeGroup>

#### Send reminders in a tool loop

The main use for a turn-scoped message is a per-turn reminder in a tool loop. Each time you want the model to see the reminder, append it after the `tool_result` message:

```json
{
  "role": "system",
  "clear_at": "next_user_message",
  "content": "First privately list what you need next; then request every item that doesn't depend on another's result in this one response."
}
```

Leave every earlier copy where it is. The model sees only the copies that come after the last user message, so the reminder never piles up. Because earlier messages don’t change, the [prompt cache](https://platform.claude.com/docs/en/build-with-claude/prompt-caching) keeps matching. On [models with preserved thinking](https://platform.claude.com/docs/en/build-with-claude/preserved-thinking/prefix-checks#outcomes), later [thinking blocks](https://platform.claude.com/docs/en/build-with-claude/preserved-thinking/prefix-checks#prefix-check) also stay valid.

This example is a later step of an agent loop. Its messages render as follows:

* `messages[3]` rendered on the earlier request, as the last message in the array.
* `messages[5]` is a later user message, so `messages[3]` is cleared. The cleared message stays in the array, so the conversation before the thinking block in `messages[4]` is unchanged, but the model no longer receives its text.
* `messages[6]` and `messages[7]` both render, in order.

```json
{
  "model": "claude-opus-5-6",
  "max_tokens": 16000,
  "messages": [
    { "role": "user", "content": "Fix the failing test." },
    {
      "role": "assistant",
      "content": [
        { "type": "thinking", "thinking": "", "signature": "..." },
        {
          "type": "tool_use",
          "id": "toolu_01",
          "name": "read_file",
          "input": { "path": "test_auth.py" }
        }
      ]
    },
    {
      "role": "user",
      "content": [{ "type": "tool_result", "tool_use_id": "toolu_01", "content": "..." }]
    },
    {
      "role": "system",
      "clear_at": "next_user_message",
      "content": "Request independent reads in one turn."
    },
    {
      "role": "assistant",
      "content": [
        { "type": "thinking", "thinking": "", "signature": "..." },
        {
          "type": "tool_use",
          "id": "toolu_02",
          "name": "read_file",
          "input": { "path": "auth.py" }
        },
        {
          "type": "tool_use",
          "id": "toolu_03",
          "name": "read_file",
          "input": { "path": "tokens.py" }
        }
      ]
    },
    {
      "role": "user",
      "content": [
        { "type": "tool_result", "tool_use_id": "toolu_02", "content": "..." },
        {
          "type": "tool_result",
          "tool_use_id": "toolu_03",
          "content": "...",
          "cache_control": { "type": "ephemeral" }
        }
      ]
    },
    {
      "role": "system",
      "clear_at": "next_user_message",
      "content": "Request independent reads in one turn."
    },
    {
      "role": "system",
      "clear_at": "next_user_message",
      "content": "The shell exited with status 137."
    }
  ]
}
```

Claude Sonnet 5.5 might ignore a reminder that follows every tool result. On that model, [send reminders less often](https://platform.claude.com/docs/en/build-with-claude/prompt-engineering/prompting-claude-sonnet-5-5#mid-turn-user-messages-and-task-budgets).

#### Rules and errors for turn-scoped messages

These rules apply to every turn-scoped message:

* **Resend cleared messages verbatim.** A cleared message is still part of the conversation history. Don’t drop it, change when it clears, or rebuild it from current state, such as a fresh token count or timestamp. On [models with preserved thinking](https://platform.claude.com/docs/en/build-with-claude/preserved-thinking/prefix-checks#outcomes), any such edit makes every later thinking block fail the [prefix check](https://platform.claude.com/docs/en/build-with-claude/preserved-thinking/prefix-checks#prefix-check), and the request can get a 400 error.
* **Text only.** `content` is one or more `text` blocks (or a string). `tool_addition` and `tool_removal` blocks return a 400 error on a turn-scoped message, and so does `output_config`. Use a separate `role: "system"` message without `clear_at` for those.
* **No `cache_control` on its blocks.** A cleared message is never part of a cache key, so a breakpoint on it could never match. Put the breakpoint on the last block of the preceding user turn instead, as the tool loop example does. The top-level [automatic caching](https://platform.claude.com/docs/en/build-with-claude/prompt-caching#automatic-caching) field skips turn-scoped messages when it picks a breakpoint. On the request that appends the next user message, a cache breakpoint on the turn that the cleared message followed, or anywhere earlier, still matches. With the breakpoint on that turn, only the one assistant turn between the cleared message and the new user message is reprocessed.
* **Placement rules still apply.** Cleared or not, the message follows the [rules for system messages that carry content](https://platform.claude.com/docs/en/build-with-claude/mid-conversation-system-messages#limitations). A `user` message directly after it returns a 400 error, so an `assistant` turn must come between them. In a tool loop, put all of a round’s tool results in one user message, with the reminders after that message.
* **Assistant turns don’t clear it.** An assistant turn [paused with `pause_turn`](https://platform.claude.com/docs/en/build-with-claude/handling-stop-reasons#pause-turn) after the message, or a server-side tool loop, adds no user message, so the message still renders on that continuation. To keep a reminder in view through a client-side tool loop, append it again after each `tool_result` message.
* **Token counting follows what renders.** A cleared message adds no input tokens to the response’s usage or to a [token count](https://platform.claude.com/docs/en/build-with-claude/token-counting).
* **History you write yourself.** In few-shot examples or a transcript from another system, a turn-scoped message with an assistant turn and a user message after it never renders. If the model should see that text, leave `clear_at` unset, and the message renders on every request. If not, leave the message out. This applies only to history you write yourself: when you resend a conversation with the thinking blocks Claude returned, keep each message exactly as it was, `clear_at` included. See **Resend cleared messages verbatim**.

The validation errors are:

```text wrap
messages.3.clear_at: Extra inputs are not permitted
messages.3.clear_at: clear_at is only permitted on role 'system' messages
messages.3.clear_at: Input should be 'next_user_message' or 'never'
messages.3: a turn-scoped system message supports text blocks only (clear_at: 'next_user_message')
messages.3: output_config is not permitted on a turn-scoped system message (clear_at: 'next_user_message')
messages.3.content.0: cache_control is not permitted on a turn-scoped system message (clear_at: 'next_user_message')
```

The first is the error returned without the beta header. Send `mid-conversation-system-clear-at-2026-08-21` in the `anthropic-beta` header (see [Beta headers](https://platform.claude.com/docs/en/api/beta-headers)). With the InvokeModel API on [Amazon Bedrock (`bedrock-runtime`)](https://platform.claude.com/docs/en/build-with-claude/claude-on-amazon-bedrock-legacy), put it in the `anthropic_beta` array of the request body instead.

## Combining with prompt caching

Mid-conversation system messages and [prompt caching](https://platform.claude.com/docs/en/build-with-claude/prompt-caching) are designed to be used together:

* **Enable caching explicitly.** Caching only occurs when the request includes `cache_control`, either the top-level [automatic caching](https://platform.claude.com/docs/en/build-with-claude/prompt-caching#automatic-caching) field or an [explicit breakpoint](https://platform.claude.com/docs/en/build-with-claude/prompt-caching#explicit-cache-breakpoints) on a content block. A mid-conversation system message does not create a cache entry on its own, and without caching enabled there are no savings to preserve.
* **Cache the stable prefix as usual.** Place `cache_control` on the last block that stays the same across requests, whether that is the end of the top-level `system` field, the end of your tool definitions, or a stable point in the message history.
* **Append the system message after the breakpoint.** Because it comes after the cached prefix, it does not change the prefix hash and the cache still hits.
* **A mid-conversation system message is itself cacheable.** Once it is in the conversation, it becomes part of the stable history. On the next turn you can move your cache breakpoint past it (or rely on [automatic caching](https://platform.claude.com/docs/en/build-with-claude/prompt-caching#automatic-caching) to do so) and the system message is read from cache like any other turn.

To change an instruction, append a new system message. Editing or removing one that you already sent invalidates the cache from that point forward. On [models with preserved thinking](https://platform.claude.com/docs/en/build-with-claude/preserved-thinking/prefix-checks#outcomes), doing so also invalidates every later [thinking block](https://platform.claude.com/docs/en/build-with-claude/preserved-thinking/prefix-checks#prefix-check), and the request can get a 400 error.

If guidance applies to one turn only, send it as a [turn-scoped system message](https://platform.claude.com/docs/en/build-with-claude/mid-conversation-system-messages#turn-scoped-system-messages) from the start and leave it in place.

## Limitations

* **Not for the first message.** A `system` message that carries content cannot be the first entry in `messages`. Use the top-level `system` field for instructions that apply from the very start.

* **Placement is constrained.** A `system` message that carries content (`text`, `tool_addition`, or `tool_removal` blocks) returns a 400 error unless all of the following are true:

  * It directly follows a `user` turn (including one with `tool_result` blocks) or an `assistant` turn that ends in a server tool result.
  * It precedes an `assistant` turn or ends the array.
  * It isn’t between a `tool_use` block and its `tool_result`.

* **Tool changes can’t directly follow a paused turn.** After a [paused `assistant` turn](https://platform.claude.com/docs/en/build-with-claude/handling-stop-reasons#pause-turn) (one that ends in a server tool result), the API accepts `text` blocks but not `tool_addition` or `tool_removal` blocks. Resume the turn, then send the tool change in the next `system` message.

* **Effort-only messages have looser rules.** A message with empty content that only [sets the effort level](https://platform.claude.com/docs/en/build-with-claude/effort-per-message) renders nothing at its position. It can come first or follow any turn, but it goes after everything already sent.

* **Consecutive `system` messages are judged together.** If any of them carries content, the placement rules apply to the group as a whole.

* **Turn-scoped messages are text-only and re-sent verbatim.** A `clear_at: "next_user_message"` message carries no `tool_addition`, `tool_removal`, `output_config`, or `cache_control`, and once cleared it must stay in `messages` byte-for-byte on later requests. See [Turn-scoped system messages](https://platform.claude.com/docs/en/build-with-claude/mid-conversation-system-messages#turn-scoped-system-messages).

* **Not a place for untrusted content.** Claude treats system content as operator instructions and follows it. Do not place text from outside the conversation, such as raw tool output, retrieved documents, or web content, directly in a system message; doing so gives that text operator-level authority. Keep that data in `tool_result` blocks and continue to follow [Mitigate jailbreaks and prompt injections](https://platform.claude.com/docs/en/test-and-evaluate/strengthen-guardrails/mitigate-jailbreaks).

* **Placement can affect calculations on Claude Sonnet 5.6.** When a question asks for only a calculation’s result, a system message with instructions or reference text right after it can lead to a wrong answer. Instead, put that text before the question in the same user message.

## Related

<CardGroup cols={2}>
  <Card title="Prompt caching" icon="bolt" href="https://platform.claude.com/docs/en/build-with-claude/prompt-caching">
    How caching works, where to place breakpoints, and how to read cache usage fields.
  </Card>

  <Card title="Cache diagnostics" icon="magnifying-glass" href="https://platform.claude.com/docs/en/build-with-claude/cache-diagnostics">
    Find out what changed between two requests when a cache hit you expected does not occur.
  </Card>

  <Card title="Using the Messages API" icon="message" href="https://platform.claude.com/docs/en/build-with-claude/working-with-messages">
    Message structure, multi-turn conversations, and the `system` field.
  </Card>

  <Card title="Prompting best practices" icon="text" href="https://platform.claude.com/docs/en/build-with-claude/prompt-engineering/claude-prompting-best-practices">
    Writing effective prompts and system instructions.
  </Card>

  <Card title="Tool use with Claude" icon="wrench" href="https://platform.claude.com/docs/en/agents-and-tools/tool-use/overview">
    How `tool_use` and `tool_result` blocks are structured in the `messages` array.
  </Card>
</CardGroup>

## Availability

Mid-conversation system messages are available on select models and eligible for zero data retention and HIPAA readiness.

### API support

* **[Messages API](https://platform.claude.com/docs/en/build-with-claude/working-with-messages)**: Append a message with `role` `"system"` to `messages` at the point where the instruction starts to apply.
* **[Managed Agents](https://platform.claude.com/docs/en/managed-agents/overview)**: Send a `system.message` event. It applies to that turn and all later turns; the agent’s own `system` field cannot change during a session.

#### Claude API, [Claude Models on Google Cloud (Anthropic managed)](https://platform.claude.com/docs/en/build-with-claude/claude-models-on-google-cloud/anthropic-managed)

| API | Status | Models |
| ----- | ----- | ----- |
| [Messages API](https://platform.claude.com/docs/en/build-with-claude/working-with-messages) | Available | [Claude Fable 5.2](https://platform.claude.com/docs/en/models/fable-5-2/overview), [Claude Mythos 5.2](https://platform.claude.com/docs/en/models/mythos-5-2/overview), [Claude Fable 5.1](https://platform.claude.com/docs/en/models/fable-5-1/overview), [Claude Mythos 5.1](https://platform.claude.com/docs/en/models/mythos-5-1/overview), [Claude Fable 5](https://platform.claude.com/docs/en/models/fable-5/overview), [Claude Mythos 5](https://platform.claude.com/docs/en/models/mythos-5/overview), [Claude Opus 5.6](https://platform.claude.com/docs/en/models/opus-5-6/overview), [Claude Opus 5.5](https://platform.claude.com/docs/en/models/opus-5-5/overview), [Claude Opus 5](https://platform.claude.com/docs/en/models/opus-5/overview), [Claude Opus 4.8](https://platform.claude.com/docs/en/models/opus-4-8/overview), [Claude Sonnet 5.6](https://platform.claude.com/docs/en/models/sonnet-5-6/overview), [Claude Sonnet 5.5](https://platform.claude.com/docs/en/models/sonnet-5-5/overview), [Claude Haiku 5.5](https://platform.claude.com/docs/en/models/haiku-5-5/overview) |
| [Managed Agents](https://platform.claude.com/docs/en/managed-agents/overview) | Available | Claude Fable 5.2, Claude Mythos 5.2, Claude Fable 5.1, Claude Mythos 5.1, Claude Fable 5, Claude Mythos 5, Claude Opus 5.6, Claude Opus 5.5, Claude Opus 5, Claude Opus 4.8, Claude Sonnet 5.6, Claude Sonnet 5.5, Claude Haiku 5.5 |

#### [Amazon Bedrock](https://platform.claude.com/docs/en/build-with-claude/claude-in-amazon-bedrock)

| API | Status | Models |
| ----- | ----- | ----- |
| [Messages API](https://platform.claude.com/docs/en/build-with-claude/working-with-messages) | Available | Claude Fable 5.1, Claude Mythos 5.1, Claude Fable 5, Claude Mythos 5, Claude Opus 5.5, Claude Opus 5, Claude Opus 4.8, Claude Sonnet 5.5, Claude Haiku 5.5 |

#### [Amazon Bedrock (bedrock-runtime)](https://platform.claude.com/docs/en/build-with-claude/claude-on-amazon-bedrock-legacy)

| API | Status | Models |
| ----- | ----- | ----- |
| [Messages API](https://platform.claude.com/docs/en/build-with-claude/working-with-messages) | Available<sup>1</sup> | Claude Fable 5.2, Claude Mythos 5.2, Claude Fable 5.1, Claude Mythos 5.1, Claude Fable 5, Claude Opus 5.6, Claude Opus 5.5, Claude Opus 5, Claude Opus 4.8, Claude Sonnet 5.6, Claude Sonnet 5.5, Claude Haiku 5.5 |

1. Through InvokeModel only (not Converse).

#### [Claude Platform on AWS](https://platform.claude.com/docs/en/build-with-claude/claude-platform-on-aws)

| API | Status | Models |
| ----- | ----- | ----- |
| [Messages API](https://platform.claude.com/docs/en/build-with-claude/working-with-messages) | Available | Claude Fable 5.2, Claude Fable 5.1, Claude Fable 5, Claude Opus 5.6, Claude Opus 5.5, Claude Opus 5, Claude Opus 4.8, Claude Sonnet 5.6, Claude Sonnet 5.5, Claude Haiku 5.5 |
| [Managed Agents](https://platform.claude.com/docs/en/managed-agents/overview) | Available | Claude Fable 5.2, Claude Fable 5.1, Claude Fable 5, Claude Opus 5.6, Claude Opus 5.5, Claude Opus 5, Claude Opus 4.8, Claude Sonnet 5.6, Claude Sonnet 5.5, Claude Haiku 5.5 |

#### [Claude Models on Google Cloud (Google managed)](https://platform.claude.com/docs/en/build-with-claude/claude-models-on-google-cloud/google-managed), [Microsoft Foundry (hosted on Anthropic)](https://platform.claude.com/docs/en/build-with-claude/claude-in-microsoft-foundry)

| API | Status | Models |
| ----- | ----- | ----- |
| [Messages API](https://platform.claude.com/docs/en/build-with-claude/working-with-messages) | Available | Claude Fable 5.2, Claude Mythos 5.2, Claude Fable 5.1, Claude Mythos 5.1, Claude Fable 5, Claude Mythos 5, Claude Opus 5.6, Claude Opus 5.5, Claude Opus 5, Claude Opus 4.8, Claude Sonnet 5.6, Claude Sonnet 5.5, Claude Haiku 5.5 |

#### [Microsoft Foundry (hosted on Azure)](https://platform.claude.com/docs/en/build-with-claude/claude-in-microsoft-foundry)

| API | Status | Models |
| ----- | ----- | ----- |
| [Messages API](https://platform.claude.com/docs/en/build-with-claude/working-with-messages) | Available | Claude Opus 5.5, Claude Opus 5, Claude Opus 4.8, Claude Sonnet 5.6, Claude Sonnet 5.5, Claude Haiku 5.5 |

### Data handling

[Data handling overview](https://platform.claude.com/docs/en/manage-claude/api-and-data-retention#feature-eligibility)

| Item | Zero data retention | HIPAA |
| ----- | ----- | ----- |
| Status | Eligible (restrictions apply to [Covered Models](https://platform.claude.com/docs/en/manage-claude/api-and-data-retention#model-specific-data-retention-requirements)) | Eligible |
| Details | Request-shape capability of the Messages API; mid-conversation system messages flow through the standard inference path and nothing is stored server-side after the response. | — |

Applicable endpoints:

* `/v1/messages` with `role: "system"` messages