---
title: Prompt caching
url: https://platform.claude.com/docs/en/build-with-claude/prompt-caching
description: Cache prompt prefixes with `cache_control` to cut costs and latency, using automatic caching or explicit breakpoints with 5-minute or 1-hour TTLs.
featureMetadata:
  zdr:
    eligibility: eligible
    note: Restrictions apply to [Covered Models](https://platform.claude.com/docs/en/manage-claude/api-and-data-retention#model-specific-data-retention-requirements). Your prompts and Claude's outputs are not stored. KV cache representations and cryptographic hashes are held in memory for the cache TTL and promptly deleted after expiry.
  supportedModels:
    - claude-fable-5-2
    - claude-mythos-5-2
    - claude-fable-5-1
    - claude-mythos-5-1
    - claude-fable-5
    - claude-mythos-5
    - claude-mythos-preview
    - claude-opus-5-6
    - claude-opus-5-5
    - claude-opus-5
    - claude-sonnet-5-6
    - claude-sonnet-5-5
    - claude-sonnet-5
    - claude-haiku-5-5
    - claude-haiku-4-5-20251001
    - claude-opus-4-8
    - claude-opus-4-7
    - claude-opus-4-6
    - claude-sonnet-4-6
    - claude-opus-4-5-20251101
  supportedPlatforms:
    Claude API: stable
    Amazon Bedrock: stable
    Amazon Bedrock (bedrock-runtime): stable
    Claude Platform on AWS: stable
    Claude Models on Google Cloud (Anthropic managed): stable
    Claude Models on Google Cloud (Google managed): stable
    Microsoft Foundry: stable
---

**API support**: Usage differs by product.

* **Messages API**: Opt in with `cache_control`, at the top level or on blocks.
* **Managed Agents**: Always on. Cache entries use a 5-minute lifetime by default, and cache reads and writes show up in the session’s usage.

Prompt caching optimizes your API usage by letting the API resume from specific prefixes in your prompts. This significantly reduces processing time and costs for repetitive tasks or prompts with consistent elements.

There are two ways to enable prompt caching:

* **[Automatic caching](https://platform.claude.com/docs/en/build-with-claude/prompt-caching#automatic-caching):** Add a single `cache_control` field at the top level of your request. The system automatically applies the cache breakpoint to the last cacheable block and moves it forward as conversations grow. Best for multi-turn conversations where the growing message history should be cached automatically.
* **[Explicit cache breakpoints](https://platform.claude.com/docs/en/build-with-claude/prompt-caching#explicit-cache-breakpoints):** Place `cache_control` directly on individual content blocks for fine-grained control over exactly what gets cached.

One way to start is with automatic caching:

<CodeGroup>
  ```bash cURL
  curl https://api.anthropic.com/v1/messages \
    -H "content-type: application/json" \
    -H "x-api-key: $ANTHROPIC_API_KEY" \
    -H "anthropic-version: 2026-10-21" \
    -d '{
      "model": "claude-opus-5-6",
      "max_tokens": 1024,
      "cache_control": {"type": "ephemeral"},
      "system": "You are an AI assistant tasked with analyzing literary works. Your goal is to provide insightful commentary on themes, characters, and writing style.",
      "messages": [
        {
          "role": "user",
          "content": "Analyze the major themes in Pride and Prejudice."
        }
      ]
    }'
  ```

  ```bash CLI
  ant messages create <<'YAML'
  model: claude-opus-5-6
  max_tokens: 1024
  cache_control:
    type: ephemeral
  system: >-
    You are an AI assistant tasked with analyzing literary works. Your goal is
    to provide insightful commentary on themes, characters, and writing style.
  messages:
    - role: user
      content: Analyze the major themes in Pride and Prejudice.
  YAML
  ```

  ```python Python
  client = anthropic.Anthropic()

  response = client.messages.create(
      model="claude-opus-5-6",
      max_tokens=1024,
      cache_control={"type": "ephemeral"},
      system="You are an AI assistant tasked with analyzing literary works. Your goal is to provide insightful commentary on themes, characters, and writing style.",
      messages=[
          {
              "role": "user",
              "content": "Analyze the major themes in 'Pride and Prejudice'.",
          }
      ],
  )
  print(response.usage.model_dump_json())
  ```

  ```typescript TypeScript
  const client = new Anthropic();

  const response = await client.messages.create({
    model: "claude-opus-5-6",
    max_tokens: 1024,
    cache_control: { type: "ephemeral" },
    system:
      "You are an AI assistant tasked with analyzing literary works. Your goal is to provide insightful commentary on themes, characters, and writing style.",
    messages: [
      {
        role: "user",
        content: "Analyze the major themes in 'Pride and Prejudice'."
      }
    ]
  });
  console.log(response.usage);
  ```

  ```csharp C#
  AnthropicClient client = new();

  var parameters = new MessageCreateParams
  {
      Model = Model.ClaudeOpus5_6,
      MaxTokens = 1024,
      CacheControl = new CacheControlEphemeral(),
      System = "You are an AI assistant tasked with analyzing literary works. Your goal is to provide insightful commentary on themes, characters, and writing style.",
      Messages =
      [
          new UserMessageParam { Content = "Analyze the major themes in 'Pride and Prejudice'." }
      ]
  };

  var message = await client.Messages.Create(parameters);
  Console.WriteLine(message.Usage);
  ```

  ```go Go
  client := anthropic.NewClient()

  response, err := client.Messages.New(context.TODO(), anthropic.MessageNewParams{
  	Model:        anthropic.ModelClaudeOpus5_6,
  	MaxTokens:    1024,
  	CacheControl: anthropic.NewCacheControlEphemeralParam(),
  	System: []anthropic.TextBlockParam{
  		{Text: "You are an AI assistant tasked with analyzing literary works. Your goal is to provide insightful commentary on themes, characters, and writing style."},
  	},
  	Messages: []anthropic.MessageParam{
  		anthropic.NewUserMessage(anthropic.NewTextBlock("Analyze the major themes in 'Pride and Prejudice'.")),
  	},
  })
  if err != nil {
  	log.Fatal(err)
  }
  fmt.Println(response.Usage.RawJSON())
  ```

  ```java Java
  import com.anthropic.models.messages.CacheControlEphemeral;
  // ...
  void main() {
      AnthropicClient client = AnthropicOkHttpClient.fromEnv();

      MessageCreateParams params = MessageCreateParams.builder()
          .model(Model.CLAUDE_OPUS_5_6)
          .maxTokens(1024)
          .cacheControl(CacheControlEphemeral.builder().build())
          .system("You are an AI assistant tasked with analyzing literary works. Your goal is to provide insightful commentary on themes, characters, and writing style.")
          .addUserMessage("Analyze the major themes in 'Pride and Prejudice'.")
          .build();

      Message message = client.messages().create(params);
      IO.println(message.usage());
  }
  ```

  ```php PHP
  use Anthropic\Messages\CacheControlEphemeral;
  use Anthropic\Messages\Model;
  // ...
  $client = new Client();

  $response = $client->messages->create(
      maxTokens: 1024,
      messages: [
          ['role' => 'user', 'content' => "Analyze the major themes in 'Pride and Prejudice'."]
      ],
      model: Model::CLAUDE_OPUS_5_6,
      cacheControl: CacheControlEphemeral::with(),
      system: 'You are an AI assistant tasked with analyzing literary works. Your goal is to provide insightful commentary on themes, characters, and writing style.',
  );
  echo json_encode($response->usage);
  ```

  ```ruby Ruby
  client = Anthropic::Client.new

  response = client.messages.create(
    model: Anthropic::Model::CLAUDE_OPUS_5_6,
    max_tokens: 1024,
    cache_control: {type: "ephemeral"},
    system_: "You are an AI assistant tasked with analyzing literary works. Your goal is to provide insightful commentary on themes, characters, and writing style.",
    messages: [
      {
        role: "user",
        content: "Analyze the major themes in 'Pride and Prejudice'."
      }
    ]
  )
  puts response.usage
  ```

  ```rust Rust
  let client = Client::from_env()?;

  let system = "You are an AI assistant tasked with analyzing literary works. Your goal is to \
      provide insightful commentary on themes, characters, and writing style.";
  let question = MessageParam::user("Analyze the major themes in 'Pride and Prejudice'.");
  let params = MessageCreateParams::builder()
      .model(Model::ClaudeOpus5_6)
      .max_tokens(1024)
      .messages([question])
      .cache_control(CacheControl::ephemeral())
      .system(system)
      .build();
  let response = client.messages().create(params).await?;
  println!("{}", serde_json::to_string(&response.usage)?);
  ```
</CodeGroup>

With automatic caching, the system caches all content up to and including the last cacheable block. On subsequent requests with the same prefix, cached content is reused automatically.

***

## How prompt caching works

When you send a request with prompt caching enabled:

1. The system checks if a prompt prefix, up to a specified cache breakpoint, is already cached from a recent query.
2. If found, it uses the cached version, reducing processing time and costs.
3. Otherwise, it processes the full prompt and caches the prefix once the response starts.

This is especially useful for:

* Prompts with many examples
* Large amounts of context or background information
* Repetitive tasks with consistent instructions
* Long multi-turn conversations

By default, the cache has a 5-minute lifetime. The cache is refreshed for no additional cost each time the cached content is used.

The lifetime is measured from the start of the request that writes or reads the cache entry, not from the end of its response. Time spent generating a response counts against the lifetime: if a response takes 4 minutes to stream, a follow-up request that reuses the same cached prefix must start within about 1 minute of that response completing.

If 5 minutes is too short, you can use a [1-hour cache duration](https://platform.claude.com/docs/en/build-with-claude/prompt-caching#1-hour-cache-duration) at additional cost (see [Pricing](https://platform.claude.com/docs/en/build-with-claude/prompt-caching#pricing)).

Prompt caching covers the full prefix: `tools`, `system`, and `messages` (in that order), up to and including the block designated with `cache_control`.

***

## Pricing

Prompt caching has its own pricing. The following table shows the price per million tokens for each supported model:

| Model | Base input tokens | 5m cache writes | 1h cache writes | Cache hits and refreshes | Output tokens |
| :---- | :---- | :---- | :---- | :---- | :---- |
| Claude Fable 5.2 | $8 / MTok | $10 / MTok | $16 / MTok | $0.20 / MTok<sup>1</sup> | $40 / MTok |
| Claude Mythos 5.2 ([limited availability](https://support.claude.com/articles/14604842)) | $8 / MTok | $10 / MTok | $16 / MTok | $0.20 / MTok<sup>1</sup> | $40 / MTok |
| Claude Fable 5.1 | $10 / MTok | $12.50 / MTok | $20 / MTok | $0.25 / MTok<sup>1</sup> | $50 / MTok |
| Claude Mythos 5.1 ([limited availability](https://support.claude.com/articles/14604842)) | $10 / MTok | $12.50 / MTok | $20 / MTok | $0.25 / MTok<sup>1</sup> | $50 / MTok |
| Claude Fable 5 | $10 / MTok | $12.50 / MTok | $20 / MTok | $1 / MTok | $50 / MTok |
| Claude Mythos 5 ([limited availability](https://support.claude.com/articles/14604842)) | $10 / MTok | $12.50 / MTok | $20 / MTok | $1 / MTok | $50 / MTok |
| Claude Opus 5.6 | $4 / MTok | $5 / MTok | $8 / MTok | $0.20 / MTok<sup>2</sup> | $20 / MTok |
| Claude Opus 5.5 | $4 / MTok | $5 / MTok | $8 / MTok | $0.20 / MTok<sup>2</sup> | $20 / MTok |
| Claude Opus 5 | $5 / MTok | $6.25 / MTok | $10 / MTok | $0.50 / MTok | $25 / MTok |
| Claude Opus 4.8 | $5 / MTok | $6.25 / MTok | $10 / MTok | $0.50 / MTok | $25 / MTok |
| Claude Opus 4.7 | $5 / MTok | $6.25 / MTok | $10 / MTok | $0.50 / MTok | $25 / MTok |
| Claude Opus 4.6 | $5 / MTok | $6.25 / MTok | $10 / MTok | $0.50 / MTok | $25 / MTok |
| Claude Opus 4.5 | $5 / MTok | $6.25 / MTok | $10 / MTok | $0.50 / MTok | $25 / MTok |
| Claude Opus 4.1 ([retired, except on Claude Models on Google Cloud (Google managed) and Bedrock](https://platform.claude.com/docs/en/about-claude/model-deprecations)) | $15 / MTok | $18.75 / MTok | $30 / MTok | $1.50 / MTok | $75 / MTok |
| Claude Opus 4 ([retired, except on Claude Models on Google Cloud (Google managed)](https://platform.claude.com/docs/en/about-claude/model-deprecations)) | $15 / MTok | $18.75 / MTok | $30 / MTok | $1.50 / MTok | $75 / MTok |
| Claude Sonnet 5.6 | $2 / MTok | $2.50 / MTok | $4 / MTok | $0.10 / MTok<sup>2</sup> | $10 / MTok |
| Claude Sonnet 5.5 | $2 / MTok | $2.50 / MTok | $4 / MTok | $0.10 / MTok<sup>2</sup> | $10 / MTok |
| Claude Sonnet 5 | $2 / MTok | $2.50 / MTok | $4 / MTok | $0.20 / MTok | $10 / MTok |
| Claude Sonnet 4.6 | $3 / MTok | $3.75 / MTok | $6 / MTok | $0.30 / MTok | $15 / MTok |
| Claude Sonnet 4.5 ([retired, except on Amazon Bedrock (bedrock-runtime)](https://platform.claude.com/docs/en/about-claude/model-deprecations)) | $3 / MTok | $3.75 / MTok | $6 / MTok | $0.30 / MTok | $15 / MTok |
| Claude Sonnet 4 ([retired, except on Claude Models on Google Cloud (Google managed)](https://platform.claude.com/docs/en/about-claude/model-deprecations)) | $3 / MTok | $3.75 / MTok | $6 / MTok | $0.30 / MTok | $15 / MTok |
| Claude Haiku 5.5 (for prompts up to 100,000 tokens) | $0.10 / MTok | $0.125 / MTok | $0.20 / MTok | $0.01 / MTok | $0.50 / MTok |
| Claude Haiku 5.5 (for prompts over 100,000 tokens) | $0.50 / MTok | $0.625 / MTok | $1 / MTok | $0.05 / MTok | $2.50 / MTok |
| Claude Haiku 4.5 | $1 / MTok | $1.25 / MTok | $2 / MTok | $0.10 / MTok | $5 / MTok |

*<sup>1 Cache hits and refreshes on Claude Fable 5.2, Claude Mythos 5.2, Claude Fable 5.1, and Claude Mythos 5.1 are priced at 0.025x the base input price.</sup>*

*<sup>2 Cache hits and refreshes on Claude Opus 5.6, Claude Opus 5.5, Claude Sonnet 5.6, and Claude Sonnet 5.5 are priced at 0.05x the base input price.</sup>*

*<sup>All other models use the standard 0.1x multiplier.</sup>*

<Note>
  The previous table reflects the following pricing multipliers for prompt caching:

  * Cache write tokens with a 5-minute TTL are 1.25 times the base input tokens price.
  * Cache write tokens with a 1-hour TTL are 2 times the base input tokens price.
  * Cache read tokens are 0.1 times the base input tokens price (see the table footnote for per-model exceptions).

  These multipliers stack with other pricing modifiers such as the Batch API discount, [long context pricing](https://platform.claude.com/docs/en/about-claude/pricing#long-context-pricing), and data residency. On a model priced by prompt length, cache reads and cache writes count toward a request’s prompt length. See [Pricing](https://platform.claude.com/docs/en/about-claude/pricing) for full details.
</Note>

***

## Supported models

Prompt caching (both automatic and explicit) is supported on all [active Claude models](https://platform.claude.com/docs/en/models/overview).

***

## Automatic caching

Automatic caching enables prompt caching with one field. Instead of placing `cache_control` on individual content blocks, add a single `cache_control` field at the top level of your request body. The system automatically applies the cache breakpoint to the last cacheable block.

<CodeGroup>
  ```bash cURL
  curl https://api.anthropic.com/v1/messages \
    -H "content-type: application/json" \
    -H "x-api-key: $ANTHROPIC_API_KEY" \
    -H "anthropic-version: 2026-10-21" \
    -d '{
      "model": "claude-opus-5-6",
      "max_tokens": 1024,
      "cache_control": {"type": "ephemeral"},
      "system": "You are a helpful assistant that remembers our conversation.",
      "messages": [
        {"role": "user", "content": "My name is Alex. I work on machine learning."},
        {"role": "assistant", "content": "Nice to meet you, Alex! How can I help with your ML work today?"},
        {"role": "user", "content": "What did I say I work on?"}
      ]
    }'
  ```

  ```bash CLI
  ant messages create <<'YAML'
  model: claude-opus-5-6
  max_tokens: 1024
  cache_control:
    type: ephemeral
  system: You are a helpful assistant that remembers our conversation.
  messages:
    - role: user
      content: My name is Alex. I work on machine learning.
    - role: assistant
      content: Nice to meet you, Alex! How can I help with your ML work today?
    - role: user
      content: What did I say I work on?
  YAML
  ```

  ```python Python
  client = anthropic.Anthropic()

  response = client.messages.create(
      model="claude-opus-5-6",
      max_tokens=1024,
      cache_control={"type": "ephemeral"},
      system="You are a helpful assistant that remembers our conversation.",
      messages=[
          {"role": "user", "content": "My name is Alex. I work on machine learning."},
          {
              "role": "assistant",
              "content": "Nice to meet you, Alex! How can I help with your ML work today?",
          },
          {"role": "user", "content": "What did I say I work on?"},
      ],
  )
  print(response.usage.model_dump_json())
  ```

  ```typescript TypeScript
  const client = new Anthropic();

  const response = await client.messages.create({
    model: "claude-opus-5-6",
    max_tokens: 1024,
    cache_control: { type: "ephemeral" },
    system: "You are a helpful assistant that remembers our conversation.",
    messages: [
      { role: "user", content: "My name is Alex. I work on machine learning." },
      {
        role: "assistant",
        content: "Nice to meet you, Alex! How can I help with your ML work today?"
      },
      { role: "user", content: "What did I say I work on?" }
    ]
  });
  console.log(response.usage);
  ```

  ```csharp C#
  AnthropicClient client = new();

  var parameters = new MessageCreateParams
  {
      Model = Model.ClaudeOpus5_6,
      MaxTokens = 1024,
      CacheControl = new CacheControlEphemeral(),
      System = "You are a helpful assistant that remembers our conversation.",
      Messages =
      [
          new UserMessageParam { Content = "My name is Alex. I work on machine learning." },
          new AssistantMessageParam
          {
              Content = "Nice to meet you, Alex! How can I help with your ML work today?"
          },
          new UserMessageParam { Content = "What did I say I work on?" }
      ]
  };

  var message = await client.Messages.Create(parameters);
  Console.WriteLine(message.Usage);
  ```

  ```go Go
  client := anthropic.NewClient()

  response, err := client.Messages.New(context.TODO(), anthropic.MessageNewParams{
  	Model:        anthropic.ModelClaudeOpus5_6,
  	MaxTokens:    1024,
  	CacheControl: anthropic.NewCacheControlEphemeralParam(),
  	System: []anthropic.TextBlockParam{
  		{Text: "You are a helpful assistant that remembers our conversation."},
  	},
  	Messages: []anthropic.MessageParam{
  		anthropic.NewUserMessage(anthropic.NewTextBlock("My name is Alex. I work on machine learning.")),
  		anthropic.NewAssistantMessage(anthropic.NewTextBlock("Nice to meet you, Alex! How can I help with your ML work today?")),
  		anthropic.NewUserMessage(anthropic.NewTextBlock("What did I say I work on?")),
  	},
  })
  if err != nil {
  	log.Fatal(err)
  }
  fmt.Println(response.Usage.RawJSON())
  ```

  ```java Java
  import com.anthropic.models.messages.CacheControlEphemeral;
  // ...
  void main() {
      AnthropicClient client = AnthropicOkHttpClient.fromEnv();

      MessageCreateParams params = MessageCreateParams.builder()
          .model(Model.CLAUDE_OPUS_5_6)
          .maxTokens(1024)
          .cacheControl(CacheControlEphemeral.builder().build())
          .system("You are a helpful assistant that remembers our conversation.")
          .addUserMessage("My name is Alex. I work on machine learning.")
          .addAssistantMessage("Nice to meet you, Alex! How can I help with your ML work today?")
          .addUserMessage("What did I say I work on?")
          .build();

      Message message = client.messages().create(params);
      IO.println(message.usage());
  }
  ```

  ```php PHP
  use Anthropic\Messages\CacheControlEphemeral;
  use Anthropic\Messages\Model;
  // ...
  $client = new Client();

  $response = $client->messages->create(
      maxTokens: 1024,
      messages: [
          ['role' => 'user', 'content' => 'My name is Alex. I work on machine learning.'],
          ['role' => 'assistant', 'content' => 'Nice to meet you, Alex! How can I help with your ML work today?'],
          ['role' => 'user', 'content' => 'What did I say I work on?'],
      ],
      model: Model::CLAUDE_OPUS_5_6,
      cacheControl: CacheControlEphemeral::with(),
      system: 'You are a helpful assistant that remembers our conversation.',
  );
  echo json_encode($response->usage);
  ```

  ```ruby Ruby
  client = Anthropic::Client.new

  response = client.messages.create(
    model: Anthropic::Model::CLAUDE_OPUS_5_6,
    max_tokens: 1024,
    cache_control: {type: "ephemeral"},
    system_: "You are a helpful assistant that remembers our conversation.",
    messages: [
      {role: "user", content: "My name is Alex. I work on machine learning."},
      {role: "assistant", content: "Nice to meet you, Alex! How can I help with your ML work today?"},
      {role: "user", content: "What did I say I work on?"}
    ]
  )
  puts response.usage
  ```

  ```rust Rust
  let client = Client::from_env()?;

  let messages = [
      MessageParam::user("My name is Alex. I work on machine learning."),
      MessageParam::assistant("Nice to meet you, Alex! How can I help with your ML work today?"),
      MessageParam::user("What did I say I work on?"),
  ];
  let params = MessageCreateParams::builder()
      .model(Model::ClaudeOpus5_6)
      .max_tokens(1024)
      .messages(messages)
      .cache_control(CacheControl::ephemeral())
      .system("You are a helpful assistant that remembers our conversation.")
      .build();
  let response = client.messages().create(params).await?;
  println!("{}", serde_json::to_string(&response.usage)?);
  ```
</CodeGroup>

### How automatic caching works in multi-turn conversations

With automatic caching, the cache point moves forward automatically as conversations grow. Each new request caches everything up to the last cacheable block, and previous content is read from cache.

| Request | Content | Cache behavior |
| ----- | ----- | ----- |
| Request 1 | System<br />+ User(1) + Asst(1)<br />+ **User(2)** ◀ cache | Everything written to cache |
| Request 2 | System<br />+ User(1) + Asst(1)<br />+ User(2) + Asst(2)<br />+ **User(3)** ◀ cache | System through User(2) read from cache;<br />Asst(2) + User(3) written to cache |
| Request 3 | System<br />+ User(1) + Asst(1)<br />+ User(2) + Asst(2)<br />+ User(3) + Asst(3)<br />+ **User(4)** ◀ cache | System through User(3) read from cache;<br />Asst(3) + User(4) written to cache |

The cache breakpoint automatically moves to the last cacheable block in each request, so you don’t need to update any `cache_control` markers as the conversation grows.

### TTL support

By default, automatic caching uses a 5-minute TTL. You can specify a 1-hour TTL at 2x the base input token price:

```json
{ "cache_control": { "type": "ephemeral", "ttl": "1h" } }
```

### Combining with block-level caching

Automatic caching is compatible with [explicit cache breakpoints](https://platform.claude.com/docs/en/build-with-claude/prompt-caching#explicit-cache-breakpoints). When used together, the automatic cache breakpoint uses one of the 4 available breakpoint slots.

This lets you combine both approaches. For example, use an explicit breakpoint to cache your system prompt, while automatic caching handles the conversation:

```json
{
  "model": "claude-opus-5-6",
  "max_tokens": 1024,
  "cache_control": { "type": "ephemeral" },
  "system": [
    {
      "type": "text",
      "text": "You are a helpful assistant.",
      "cache_control": { "type": "ephemeral" }
    }
  ],
  "messages": [{ "role": "user", "content": "What are the key terms?" }]
}
```

### What stays the same

Automatic caching uses the same underlying caching infrastructure. Pricing, minimum token thresholds, context ordering requirements, and the 20-block lookback window all apply the same as with explicit breakpoints.

### Edge cases

* If the last block already has an explicit `cache_control` with the same TTL, automatic caching is a no-op.
* If the last block has an explicit `cache_control` with a different TTL, the API returns a 400 error.
* If 4 explicit block-level breakpoints already exist, the API returns a 400 error (no slots left for automatic caching).
* If the last block is not eligible as an automatic cache breakpoint target, the system silently walks backward to find the nearest eligible block. If none is found, caching is skipped.

<Note>
  Automatic caching is available on every platform except [Amazon Bedrock (`bedrock-runtime`)](https://platform.claude.com/docs/en/build-with-claude/claude-on-amazon-bedrock-legacy). There, the API returns a 400 error for a top-level `cache_control` field, so use [explicit cache breakpoints](https://platform.claude.com/docs/en/build-with-claude/prompt-caching#explicit-cache-breakpoints) instead.
</Note>

***

## Explicit cache breakpoints

For more control over caching, you can place `cache_control` directly on individual content blocks. This is useful when you need to cache different sections that change at different frequencies, or need fine-grained control over exactly what gets cached.

### Structuring your prompt

Place static content (tool definitions, system instructions, context, examples) at the beginning of your prompt. Mark the end of the reusable content for caching using the `cache_control` parameter.

Cache prefixes are created in the following order: `tools`, `system`, then `messages`. This order forms a hierarchy where each level builds upon the previous ones.

#### How automatic prefix checking works

You can use just one cache breakpoint at the end of your static content, and the system automatically finds the longest prefix that a prior request already wrote to the cache. Understanding how this works helps you optimize your caching strategy.

**Three core principles:**

1. **Cache writes occur only at your breakpoint.** Marking a block with `cache_control` writes exactly one cache entry: a hash of the prefix ending at that block. The system does not write entries for any earlier position. Because the hash is cumulative, covering everything up to and including the breakpoint, changing any block at or before the breakpoint produces a different hash on the next request.

2. **Cache reads look backward for entries that prior requests wrote.** On each request the system computes the prefix hash at your breakpoint and checks for a matching cache entry. If none exists, it walks backward one block at a time, checking whether the prefix hash at each earlier position matches something already in the cache. It is looking for prior writes, not for stable content.

3. **The lookback window is 20 blocks.** The system checks at most 20 positions for each breakpoint, counting the breakpoint itself as the first. If the system finds no matching entry in that window, checking stops (or resumes from the next explicit breakpoint, if any). On the Claude API, a run of consecutive `tool_use` blocks counts as one position, and so does a run of consecutive `tool_result` blocks, so a turn with many parallel tool calls doesn’t push the previous request’s entry out of the window on its own.

**Example: Lookback in a growing conversation**

You append new blocks each turn and set `cache_control` on the final block of each request:

* **Turn 1:** 10 blocks, breakpoint on block 10. No prior cache entries exist. The system writes an entry at block 10.
* **Turn 2:** 15 blocks, breakpoint on block 15. Block 15 has no entry, so the system walks back to block 10 and finds the turn-1 entry. Cache hit at block 10. The system processes only blocks 11 through 15 fresh and writes a new entry at block 15.
* **Turn 3:** 35 blocks, breakpoint on block 35. The system checks 20 positions (blocks 35 through 16) and finds nothing. The turn-2 entry at block 15 is one position outside the window, so there is no cache hit. Adding a second breakpoint at block 15 starts a second lookback window there, which finds the turn-2 entry.

**Common mistake: Breakpoint on content that changes every request**

Your prompt has a large static system context (blocks 1 through 5) followed by a per-request block containing a timestamp and the user message (block 6). You set `cache_control` on block 6:

* **Request 1:** Cache write at block 6. The hash includes the timestamp.
* **Request 2:** The timestamp differs, so the prefix hash at block 6 differs. The lookback walks through blocks 5, 4, 3, 2, and 1, but the system never wrote an entry at any of those positions. No cache hit. You pay for a fresh cache write on every request and never get a read.

The lookback does not find stable content behind your breakpoint and cache it. It finds entries that prior requests already wrote, and writes occur only at breakpoints. Move `cache_control` to block 5, the last block that stays the same across requests, and every subsequent request reads the cached prefix. [Automatic caching](https://platform.claude.com/docs/en/build-with-claude/prompt-caching#automatic-caching) has the same problem: it places the breakpoint on the last cacheable block, which in this structure is the one that changes every request, so use an explicit breakpoint on block 5 instead.

**Key takeaway:** Place `cache_control` on the last block whose prefix is identical across the requests you want to share a cache. In a growing conversation the final block works as long as each turn adds fewer than 20 blocks: earlier content never changes, so the next request’s lookback finds the prior write. For a prompt with a varying suffix (timestamps, per-request context, the incoming message), place the breakpoint at the end of the static prefix, not on the varying block.

#### When to use multiple breakpoints

You can define up to 4 cache breakpoints if you want to:

* Cache different sections that change at different frequencies (for example, tools rarely change, but context updates daily)
* Have more control over exactly what gets cached
* Ensure a cache hit when a growing conversation pushes your breakpoint 20 or more blocks past the last cache write

<Note>
  **Important limitation:** The lookback can only find entries that earlier requests already wrote. If a growing conversation pushes your breakpoint 20 or more blocks past the last write, the lookback window misses it. Add a second breakpoint closer to that position from the start so a write accumulates there before you need it.
</Note>

### Understanding cache breakpoint costs

**Cache breakpoints themselves don’t add any cost.** You are only charged for:

* **Cache writes:** When new content is written to the cache (25 percent more than base input tokens for 5-minute TTL)
* **Cache reads:** When cached content is used (10 percent of base input token price, with [per-model exceptions](https://platform.claude.com/docs/en/build-with-claude/prompt-caching#pricing))
* **Regular input tokens:** For any uncached content

Adding more `cache_control` breakpoints doesn’t increase your costs; you still pay the same amount based on what content is actually cached and read. The breakpoints give you control over what sections can be cached independently.

***

## Caching strategies and considerations

### Cache limitations

Each model has a minimum cacheable prompt length. These minimums apply wherever the model is available on the Claude API, [Claude Platform on AWS](https://platform.claude.com/docs/en/build-with-claude/claude-platform-on-aws), [Claude Models on Google Cloud (Google managed)](https://platform.claude.com/docs/en/build-with-claude/claude-models-on-google-cloud/google-managed), and [Claude in Microsoft Foundry](https://platform.claude.com/docs/en/build-with-claude/claude-in-microsoft-foundry):

| Minimum prompt length | Models |
| ----- | ----- |
| 512 tokens | Claude Fable 5.2, Claude Fable 5.1, Claude Fable 5<br />[Claude Mythos 5.2](https://platform.claude.com/docs/en/models/mythos-5-2/overview), [Claude Mythos 5.1](https://platform.claude.com/docs/en/models/mythos-5-1/overview), [Claude Mythos 5](https://platform.claude.com/docs/en/models/mythos-5/overview)<br />Claude Opus 5.6, Claude Opus 5.5, Claude Opus 5<br />Claude Sonnet 5.6, Claude Sonnet 5.5<br />Claude Haiku 5.5 |
| 1,024 tokens | Claude Opus 4.8, Claude Opus 4.1<br />Claude Sonnet 5, Claude Sonnet 4.6 |
| 2,048 tokens | [Claude Mythos Preview](https://anthropic.com/glasswing)<br />Claude Opus 4.7 |
| 4,096 tokens | Claude Opus 4.6, Claude Opus 4.5<br />Claude Haiku 4.5 |

Claude Opus 4.5 is deprecated on the Claude API and the other [Anthropic-operated platforms](https://platform.claude.com/docs/en/about-claude/model-deprecations#overview). Claude Opus 4.1 is retired on those platforms. Claude Models on Google Cloud (Google managed) and Amazon Bedrock set their own retirement schedules.

AWS operates [Amazon Bedrock (`bedrock-mantle`)](https://platform.claude.com/docs/en/build-with-claude/claude-in-amazon-bedrock). For the minimums, failure behavior, and usage field names on Amazon Bedrock, see the [Bedrock prompt caching documentation](https://docs.aws.amazon.com/bedrock/latest/userguide/prompt-caching.html).

#### Prompts below the minimum

The API processes a prompt below the minimum without caching it, even if you mark it for caching, and returns no error. To check, read the [response usage fields](https://platform.claude.com/docs/en/build-with-claude/prompt-caching#tracking-cache-performance). If `cache_creation_input_tokens` (java, php: `cacheCreationInputTokens`; csharp, go: `CacheCreationInputTokens`) and `cache_read_input_tokens` (java, php: `cacheReadInputTokens`; csharp, go: `CacheReadInputTokens`) are both 0, the prompt wasn’t cached, likely because it’s too short.

If a prompt that you reuse often is slightly too short, consider expanding it to reach the minimum. Cache reads cost much less than uncached input tokens, so the longer prompt can cost less overall.

#### When a cache entry is available

A cache entry becomes available only after the first response starts. To get cache hits on parallel requests, wait for the first response before you send the rest.

An entry has a 5-minute lifetime unless you set the [1-hour duration](https://platform.claude.com/docs/en/build-with-claude/prompt-caching#1-hour-cache-duration). The only supported cache type is `ephemeral`.

### What can be cached

Most blocks in the request can be cached. This includes:

* Tools: Tool definitions in the `tools` array
* System messages: Content blocks in the `system` array
* Text messages: Content blocks in the `messages.content` array, for both user and assistant turns
* Images and documents: Content blocks in the `messages.content` array, in user turns
* Tool use and tool results: Content blocks in the `messages.content` array, in both user and assistant turns

Each of these elements can be cached, either automatically or by marking them with `cache_control`.

### What cannot be cached

Although most request blocks can be cached, there are some exceptions:

* Thinking blocks cannot be cached directly with `cache_control`. However, thinking blocks CAN be cached alongside other content when they appear in previous assistant turns. When cached this way, they DO count as input tokens when read from cache.

* Sub-content blocks (such as [citations](https://platform.claude.com/docs/en/build-with-claude/citations)) themselves cannot be cached directly. Instead, cache the top-level block.

  In the case of citations, the top-level document content blocks that serve as the source material for citations can be cached. This allows you to use prompt caching with citations effectively by caching the documents that citations reference.

* Empty text blocks cannot be cached.

### What invalidates the cache

Modifications to cached content can invalidate some or all of the cache.

As described in [Structuring your prompt](https://platform.claude.com/docs/en/build-with-claude/prompt-caching#structuring-your-prompt), the cache follows the hierarchy: `tools` → `system` → `messages`. Changes at each level invalidate that level and all subsequent levels.

The following table shows which parts of the cache are invalidated by different types of changes. ✘ indicates that the cache is invalidated, whereas ✓ indicates that the cache remains valid.

| What changes | Tools cache | System cache | Messages cache | Impact |
| ----- | ----- | ----- | ----- | ----- |
| **Tool definitions** | ✘ | ✘ | ✘ | Modifying tool definitions (names, descriptions, parameters) invalidates the entire cache |
| **Web search toggle** | ✓ | ✘ | ✘ | Enabling/disabling web search modifies the system prompt |
| **Citations toggle** | ✓ | ✘ | ✘ | Enabling/disabling citations modifies the system prompt |
| **Speed setting** | ✓ | ✘ | ✘ | Switching between [`speed: "fast"` and standard speed](https://platform.claude.com/docs/en/build-with-claude/fast-mode) invalidates system and message caches |
| **Tool choice** | ✓ | ✓ | ✘ | Changes to the `tool_choice` parameter only affect message blocks |
| **Images** | ✓ | ✓ | ✘ | Adding/removing images anywhere in the prompt affects message blocks |
| **Thinking parameters** | Model-specific | Model-specific | ✘ | The thinking configuration (mode, and `budget_tokens` in extended mode) is rendered into the prompt, so changing it always invalidates message blocks; tool and system caches are also invalidated on models that render the configuration ahead of them. See [Thinking context and caching](https://platform.claude.com/docs/en/build-with-claude/thinking/reference/context-and-caching#prompt-caching). |
| **Effort setting** | Model-specific | Model-specific | ✘ | Changing the [`output_config.effort`](https://platform.claude.com/docs/en/build-with-claude/effort) value can invalidate message blocks, and on some models tool and system caches too (see [Thinking context and caching](https://platform.claude.com/docs/en/build-with-claude/thinking/reference/context-and-caching#prompt-caching)). Setting effort explicitly to the model’s default is equivalent to omitting it and does not invalidate. On models that support [per-message effort](https://platform.claude.com/docs/en/build-with-claude/effort-per-message), an effort change carried in a `role: "system"` message inside `messages` leaves the cached prefix intact. |
| **Non-tool results passed to requests with thinking** | ✓ | ✓ | Model-specific | On Claude Opus 4.5 and later Opus models, Claude Sonnet 4.6 and later Sonnet models, Claude Haiku 5.5, and every Claude Fable and Claude Mythos model, thinking blocks are preserved by default, so the cache remains valid (✓). On other models, all previously cached thinking blocks are stripped from context, and any messages that follow those thinking blocks are removed from the cache (✘). For more details, see [Caching with thinking blocks](https://platform.claude.com/docs/en/build-with-claude/prompt-caching#caching-with-thinking-blocks). |
| **Dropped thinking blocks** | ✓ | ✓ | ✘ | When the API drops a thinking block that isn’t [preserved](https://platform.claude.com/docs/en/build-with-claude/preserved-thinking) on that request, the cached prefix changes from that block’s position onward on that request. Blocks the receiving model can read, passed back unchanged, keep the cache intact. |

#### Change instructions or tools and keep the cache

During a conversation, leave the tools and top-level system prompt as you first sent them, so the cached prefix still matches. To make a change on a [supported model](https://platform.claude.com/docs/en/build-with-claude/mid-conversation-system-messages#feature-availability), append a [mid-conversation system message](https://platform.claude.com/docs/en/build-with-claude/mid-conversation-system-messages) (`{"role": "system"}`):

* **To add an instruction:** Send it as the message’s text.
* **To add a tool or change its definition:** Send the definition in a `tool_addition` block. This needs the `inline-tools-2026-09-15` beta header and a [platform that accepts it](https://platform.claude.com/docs/en/build-with-claude/mid-conversation-system-messages#mid-conversation-tool-changes). [Define tools in a message](https://platform.claude.com/docs/en/build-with-claude/mid-conversation-system-messages#define-tools-in-a-message-beta) has the rules, including when this causes a cache miss.

On [models with preserved thinking](https://platform.claude.com/docs/en/build-with-claude/preserved-thinking/prefix-checks#outcomes), editing risks more than a cache miss. If you edit the tools, the system prompt, or an earlier message, a request that sends thinking blocks back can get a 400 error.

Mid-conversation system messages are not available on Claude Sonnet 5. If your model isn’t among the [models that support them](https://platform.claude.com/docs/en/build-with-claude/mid-conversation-system-messages#feature-availability), you can [migrate to one of those models](https://platform.claude.com/docs/en/about-claude/models/migration-guide). Otherwise, edit the system prompt or tools, which invalidates the cache from that level on.

### Tracking cache performance

Monitor cache performance using these API response fields, within `usage` in the response (or `message_start` event if [streaming](https://platform.claude.com/docs/en/build-with-claude/streaming)):

* `cache_creation_input_tokens`: Number of tokens written to the cache when creating a new entry
* `cache_read_input_tokens`: Number of tokens retrieved from the cache for this request
* `input_tokens`: Number of input tokens that were not read from or used to create a cache (that is, tokens after the last cache breakpoint)

<Note>
  **Understanding the token breakdown**

  The `input_tokens` field represents only the tokens that come **after the last cache breakpoint** in your request, not all the input tokens you sent.

  To calculate total input tokens:

  ```text wrap
  total_input_tokens = cache_read_input_tokens + cache_creation_input_tokens + input_tokens
  ```

  **Spatial explanation:**

  * `cache_read_input_tokens` = tokens before breakpoint already cached (reads)
  * `cache_creation_input_tokens` = tokens before breakpoint being cached now (writes)
  * `input_tokens` = tokens after your last breakpoint (not eligible for cache)

  **Example:** If you have a request with 100,000 tokens of cached content (read from cache), 0 tokens of new content being cached, and 50 tokens in your user message (after the cache breakpoint):

  * `cache_read_input_tokens`: 100,000
  * `cache_creation_input_tokens`: 0
  * `input_tokens`: 50
  * **Total input tokens processed:** 100,050 tokens

  This is important for understanding both costs and rate limits, as `input_tokens` is typically much smaller than your total input when using caching effectively.
</Note>

### Caching with thinking blocks

When using [thinking](https://platform.claude.com/docs/en/build-with-claude/thinking) with prompt caching, thinking blocks have special behavior:

**Automatic caching alongside other content:** Although thinking blocks cannot be explicitly marked with `cache_control`, they get cached as part of the request content when you make subsequent API calls with tool results. This commonly occurs during tool use when you pass thinking blocks back to continue the conversation.

**Input token counting:** When thinking blocks are read from cache, they count as input tokens in your usage metrics. This is important for cost calculation and token budgeting.

**Cache invalidation patterns:**

* Cache remains valid when only tool results are provided as user messages.
* On Claude Opus 4.5 and later Opus models, Claude Sonnet 4.6 and later Sonnet models, Claude Haiku 5.5, and every Claude Fable and Claude Mythos model, thinking blocks are preserved by default even when non-tool-result user content is added, so the cache remains valid.
* On other models, adding non-tool-result user content invalidates the cache and strips all previous thinking blocks from context.
* This caching behavior occurs even without explicit `cache_control` markers.

For more details on cache invalidation, see [What invalidates the cache](https://platform.claude.com/docs/en/build-with-claude/prompt-caching#what-invalidates-the-cache).

**Example with tool use:**

```text wrap
Request 1: User: "What's the weather in Paris?"
Response: [thinking_block_1] + [tool_use block 1]

Request 2:
User: ["What's the weather in Paris?"],
Assistant: [thinking_block_1] + [tool_use block 1],
User: [tool_result_1, cache=True]
Response: [thinking_block_2] + [text block 2]
# Request 2 caches its request content (not the response)
# The cache includes: user message, thinking_block_1, tool_use block 1, and tool_result_1

Request 3:
User: ["What's the weather in Paris?"],
Assistant: [thinking_block_1] + [tool_use block 1],
User: [tool_result_1, cache=True],
Assistant: [thinking_block_2] + [text block 2],
User: [Text response, cache=True]
# Depending on the model, this non-tool-result user block either keeps prior thinking blocks or strips them (see the next paragraph)
```

On the [models that keep earlier thinking](https://platform.claude.com/docs/en/build-with-claude/prompt-caching#caching-with-thinking-blocks), prior thinking blocks stay in context by default and remain part of the cached prefix. On other models, all previous thinking blocks are removed from context at this point.

For more detailed information, see [Thinking context and caching](https://platform.claude.com/docs/en/build-with-claude/thinking/reference/context-and-caching#prompt-caching).

### Cache storage and sharing

Prompt caching follows these rules:

* **Organization isolation:** Different organizations never share caches, even if they use identical prompts.

* **Workspace isolation:** On the Claude API, Claude Platform on AWS, and Microsoft Foundry, caches are also isolated between [workspaces](https://platform.claude.com/docs/en/manage-claude/workspaces). On those platforms, each workspace builds its own cache. On Claude Models on Google Cloud (Google managed) and Amazon Bedrock, caches are isolated by organization only.

* **Exact matching:** Cache hits require 100 percent identical prompt segments, including all text and images up to and including the block marked with cache control.

* **Output token generation:** Prompt caching has no effect on output token generation. The response you receive is identical to what you would get if prompt caching were not used.

### Best practices for effective caching

To optimize prompt caching performance:

* Start with [automatic caching](https://platform.claude.com/docs/en/build-with-claude/prompt-caching#automatic-caching) for multi-turn conversations. It handles breakpoint management automatically.
* Use [explicit block-level breakpoints](https://platform.claude.com/docs/en/build-with-claude/prompt-caching#explicit-cache-breakpoints) when you need to cache different sections with different change frequencies.
* Cache stable, reusable content such as system instructions, background information, large contexts, or frequent tool definitions.
* Place cached content at the prompt’s beginning for best performance.
* Use cache breakpoints strategically to separate different cacheable prefix sections.
* Place the breakpoint on the last block that stays identical across requests. For a prompt with a static prefix and a varying suffix (timestamps, per-request context, the incoming message), that is the end of the prefix, not the varying block.
* Regularly analyze cache hit rates and adjust your strategy as needed.

### Optimizing for different use cases

Tailor your prompt caching strategy to your scenario:

* Conversational agents: Reduce cost and latency for extended conversations, especially those with long instructions or uploaded documents.
* Coding assistants: Improve auto-complete and code base Q\&A by keeping relevant sections or a summarized version of the code base in the prompt.
* Large document processing: Incorporate complete long-form material including images in your prompt without increasing response latency.
* Detailed instruction sets: Share extensive lists of instructions, procedures, and examples to fine-tune Claude’s responses. Developers often include an example or two in the prompt, but with prompt caching you can get even better performance by including 20+ diverse examples of high-quality answers.
* Agentic tool use: Enhance performance for scenarios involving multiple tool calls and iterative code changes, where each step typically requires a new API call.
* Books, papers, documentation, podcast transcripts, and other long-form content: Make any knowledge base interactive by embedding the entire document(s) into the prompt, and letting users ask it questions.

### Troubleshooting common issues

If you experience unexpected behavior:

<Tip>
  [Cache diagnostics](https://platform.claude.com/docs/en/build-with-claude/cache-diagnostics) has the API compare consecutive requests and report where the prompt prefix diverged, which automatically handles many of the steps in this list.
</Tip>

* Ensure cached sections are identical across calls. For explicit breakpoints, verify that `cache_control` markers are in the same locations.
* Check that calls are made within the cache lifetime (5 minutes by default).
* Verify that `tool_choice`, image usage, the thinking configuration, and `output_config.effort` remain consistent between calls.
* Validate that you are caching at least the minimum number of tokens for your model and platform (see [Cache limitations](https://platform.claude.com/docs/en/build-with-claude/prompt-caching#cache-limitations)).
* Confirm your breakpoint is on a block that stays identical across requests. Cache writes occur only at the breakpoint, and if that block changes (timestamps, per-request context, the incoming message), the prefix hash never matches. The lookback does not find stable content behind the breakpoint; it only finds entries that earlier requests wrote at their own breakpoints.
* Verify that the keys in your `tool_use` content blocks have stable ordering as some languages (for example, Swift, Go) randomize key order during JSON conversion, breaking caches.
* Use [cache diagnostics](https://platform.claude.com/docs/en/build-with-claude/cache-diagnostics) to have the API compare consecutive requests and report which part of the prompt diverged.

<Note>
  Changes to `tool_choice` or the presence/absence of images anywhere in the prompt invalidate the cache, requiring a new cache entry to be created. For more details on cache invalidation, see [What invalidates the cache](https://platform.claude.com/docs/en/build-with-claude/prompt-caching#what-invalidates-the-cache).
</Note>

***

## 1-hour cache duration

If you find that 5 minutes is too short, Anthropic also offers a 1-hour cache duration at additional cost (see [Pricing](https://platform.claude.com/docs/en/build-with-claude/prompt-caching#pricing)). The 1-hour duration is available on [every platform that supports prompt caching](https://platform.claude.com/docs/en/build-with-claude/prompt-caching#feature-availability).

To use the extended cache, include `ttl` in the `cache_control` definition like this:

```json
"cache_control": {
  "type": "ephemeral",
  "ttl": "1h"
}
```

The response includes detailed cache information like the following:

```json Output
{
  "usage": {
    "input_tokens": 2048,
    "cache_read_input_tokens": 1800,
    "cache_creation_input_tokens": 248,
    "output_tokens": 503,

    "cache_creation": {
      "ephemeral_5m_input_tokens": 148,
      "ephemeral_1h_input_tokens": 100
    }
  }
}
```

The `cache_creation_input_tokens` field equals the sum of the values in the `cache_creation` object.

If you see `ephemeral_5m_input_tokens` writes you didn’t request while using server tools such as web search, see [Server tool results are cached automatically](https://platform.claude.com/docs/en/agents-and-tools/tool-use/tool-use-with-prompt-caching#server-tool-results-are-cached-automatically).

### When to use the 1-hour cache

If you use a prompt at a regular cadence (for example, a system prompt that you send more often than every 5 minutes), continue to use the 5-minute cache, because it keeps refreshing at no additional charge.

The 1-hour cache is best used in the following scenarios:

* When you have prompts that are likely used less frequently than every 5 minutes, but more frequently than every hour. For example, when an agentic side-agent takes longer than 5 minutes, or when storing a long chat conversation with a user and you generally expect that user might not respond in the next 5 minutes.
* When latency is important and your follow-up prompts might be sent beyond 5 minutes.
* When you want to improve your rate limit utilization, because cache hits are not deducted against your rate limit.

<Note>
  The 5-minute and 1-hour caches behave the same with respect to latency. You generally see improved time-to-first-token for long documents.
</Note>

### Mixing different TTLs

You can use both 1-hour and 5-minute cache controls in the same request, but with an important constraint: Cache entries with longer TTL must appear before shorter TTLs (that is, a 1-hour cache entry must appear before any 5-minute cache entries).

When mixing TTLs, the Claude API determines three billing locations in your prompt:

1. Position `A`: The token count at the last cache hit in your prompt (or 0 if no hits).

   * A hit on an entry cached with a 5-minute TTL doesn’t count if a 1-hour `cache_control` block after it is a cache miss.
   * A request that reads an entry cached with a 5-minute TTL restarts its 5-minute lifetime, even if the request now sets `"ttl": "1h"`.

2. Position `B`: The token count at the last 1-hour `cache_control` block after `A` (or equals `A` if none exist).

3. Position `C`: The token count at the last `cache_control` block.

<Note>
  If `B` or `C` is larger than `A`, it is necessarily a cache miss.
</Note>

You are charged for:

1. Cache read tokens for `A`.
2. 1-hour cache write tokens for `(B - A)`.
3. 5-minute cache write tokens for `(C - B)`.

Here are three example requests, each with different cache hits and cache misses. Each has a different calculated price, shown in the boxes.

<Frame>
  ![Three requests with different cache hits and misses: A, B, and C mark where reads, 1-hour writes, and 5-minute writes end](https://platform.claude.com/docs/images/prompt-cache-mixed-ttl.svg)

  * Three example requests
    * Input tokens of the first request, in order
      * Cache Read
      * 1h Cache Write
      * 5m Cache Write
      * Rest of the prompt
    * Cache breakpoints of the first request, in order
      * 1h hit
        * (A)
        * Breakpoint where Cache Read ends
      * 1h miss
        * Breakpoint inside 1h Cache Write
      * 1h miss
        * Breakpoint inside 1h Cache Write
      * 1h miss
        * (B)
        * Breakpoint where 1h Cache Write ends
      * 5m miss
        * (C)
        * Breakpoint where 5m Cache Write ends
    * Input tokens of the second request, in order
      * 1h Cache Write
      * 5m Cache Write
      * Rest of the prompt
    * (A is zero)
    * Cache breakpoints of the second request, in order
      * 1h miss
        * Breakpoint inside 1h Cache Write
      * 1h miss
        * Breakpoint inside 1h Cache Write
      * 1h miss
        * Breakpoint inside 1h Cache Write
      * 1h miss
        * (B)
        * Breakpoint where 1h Cache Write ends
      * 5m miss
        * (C)
        * Breakpoint where 5m Cache Write ends
    * Input tokens of the third request, in order
      * Cache Read
      * Rest of the prompt
    * Cache breakpoints of the third request, in order
      * 1h miss
        * Breakpoint inside Cache Read
      * 5m hit
        * (A, B, C)
        * Breakpoint where Cache Read ends
</Frame>

***

## Pre-warming the cache

Cache pre-warming lets you load your system prompt or tool definitions into the prompt cache before a user triggers a real request. This can reduce the cache-miss latency penalty on the first user interaction, lowering time-to-first-token (TTFT) for latency-sensitive applications.

### How it works

Set `max_tokens: 0` in your request. The API reads your prompt into the model and writes the cache at any `cache_control` breakpoint, then returns immediately without generating any output. The response has an empty `content` array, `stop_reason: "max_tokens"`, and a fully populated `usage` block.

Place the `cache_control` breakpoint on the last block that is shared with the follow-up request (typically your system prompt or tool definitions), not on the placeholder user message. Otherwise the cache entry is keyed to the placeholder and the follow-up request won’t hit it. Use the same thinking configuration and `output_config.effort` as your follow-up requests too: those values are rendered into the prompt (see [What invalidates the cache](https://platform.claude.com/docs/en/build-with-claude/prompt-caching#what-invalidates-the-cache)), so a pre-warm with a different configuration can write an entry your real traffic never hits. This means using an [explicit cache breakpoint](https://platform.claude.com/docs/en/build-with-claude/prompt-caching#explicit-cache-breakpoints) rather than [automatic caching](https://platform.claude.com/docs/en/build-with-claude/prompt-caching#automatic-caching), because automatic caching places the breakpoint on the last block, which here is the placeholder. The placeholder user message can be any string with non-whitespace content (the examples here use `"warmup"`); its content is read into the model but never answered.

<Note>
  A pre-warm request incurs a **cache write** charge if the prefix is not already cached, the same as any other request. Check `usage.cache_creation_input_tokens` in the response to confirm a write occurred. Zero output tokens are billed.
</Note>

<CodeGroup>
  ```bash cURL
  curl https://api.anthropic.com/v1/messages \
    -H "content-type: application/json" \
    -H "x-api-key: $ANTHROPIC_API_KEY" \
    -H "anthropic-version: 2026-10-21" \
    -d '{
      "model": "claude-opus-5-6",
      "max_tokens": 0,
      "system": [
        {
          "type": "text",
          "text": "You are an expert software engineer with deep knowledge of distributed systems...",
          "cache_control": {"type": "ephemeral"}
        }
      ],
      "messages": [{"role": "user", "content": "warmup"}]
    }'
  ```

  ```bash CLI
  ant messages create <<'YAML'
  model: claude-opus-5-6
  max_tokens: 0
  system:
    - type: text
      text: >-
        You are an expert software engineer with deep knowledge of
        distributed systems...
      cache_control:
        type: ephemeral
  messages:
    - role: user
      content: warmup
  YAML
  ```

  ```python Python
  client = anthropic.Anthropic()

  # Fire this before users arrive to warm the shared system-prompt cache.
  prewarm = client.messages.create(
      model="claude-opus-5-6",
      max_tokens=0,
      system=[
          {
              "type": "text",
              "text": "You are an expert software engineer with deep knowledge of distributed systems...",
              "cache_control": {"type": "ephemeral"},
          }
      ],
      messages=[{"role": "user", "content": "warmup"}],
  )
  print(prewarm.stop_reason)  # "max_tokens"
  print(prewarm.content)  # []
  print(prewarm.usage)
  ```

  ```typescript TypeScript
  const client = new Anthropic();

  // Fire this before users arrive to warm the shared system-prompt cache.
  const prewarm = await client.messages.create({
    model: "claude-opus-5-6",
    max_tokens: 0,
    system: [
      {
        type: "text",
        text: "You are an expert software engineer with deep knowledge of distributed systems...",
        cache_control: { type: "ephemeral" }
      }
    ],
    messages: [{ role: "user", content: "warmup" }]
  });
  console.log(prewarm.stop_reason); // "max_tokens"
  console.log(prewarm.content); // []
  console.log(prewarm.usage);
  ```

  ```csharp C#
  AnthropicClient client = new();

  var prewarm = await client.Messages.Create(
      new()
      {
          Model = Model.ClaudeOpus5_6,
          MaxTokens = 0,
          System = new(
              [
                  new TextBlockParam
                  {
                      Text = "You are an expert software engineer with deep knowledge of distributed systems...",
                      CacheControl = new(),
                  },
              ]
          ),
          Messages = [new UserMessageParam { Content = "warmup" }],
      }
  );

  Console.WriteLine(prewarm.StopReason?.Raw()); // "max_tokens"
  Console.WriteLine(prewarm.Content.Count); // 0
  Console.WriteLine(prewarm.Usage);
  ```

  ```go Go
  client := anthropic.NewClient()

  prewarm, err := client.Messages.New(context.TODO(), anthropic.MessageNewParams{
  	Model:     anthropic.ModelClaudeOpus5_6,
  	MaxTokens: 0,
  	System: []anthropic.TextBlockParam{
  		{
  			Text:         "You are an expert software engineer with deep knowledge of distributed systems...",
  			CacheControl: anthropic.NewCacheControlEphemeralParam(),
  		},
  	},
  	Messages: []anthropic.MessageParam{
  		anthropic.NewUserMessage(anthropic.NewTextBlock("warmup")),
  	},
  })
  if err != nil {
  	panic(err)
  }

  fmt.Println(prewarm.StopReason) // "max_tokens"
  fmt.Println(prewarm.Content)    // []
  fmt.Println(prewarm.Usage.RawJSON())
  ```

  ```java Java
  AnthropicClient client = AnthropicOkHttpClient.fromEnv();

  Message prewarm = client.messages().create(MessageCreateParams.builder()
      .model(Model.CLAUDE_OPUS_5_6)
      .maxTokens(0)
      .systemOfTextBlockParams(List.of(TextBlockParam.builder()
          .text("You are an expert software engineer with deep knowledge of distributed systems...")
          .cacheControl(CacheControlEphemeral.builder().build())
          .build()))
      .addUserMessage("warmup")
      .build());

  IO.println(prewarm.stopReason()); // Optional[max_tokens]
  IO.println(prewarm.content());    // []
  IO.println(prewarm.usage());
  ```

  ```php PHP
  $client = new Client();

  $prewarm = $client->messages->create(
      model: Model::CLAUDE_OPUS_5_6,
      maxTokens: 0,
      system: [
          [
              'type' => 'text',
              'text' => 'You are an expert software engineer with deep knowledge of distributed systems...',
              'cache_control' => ['type' => 'ephemeral'],
          ],
      ],
      messages: [['role' => 'user', 'content' => 'warmup']],
  );

  echo $prewarm->stopReason, PHP_EOL; // "max_tokens"
  echo json_encode($prewarm->content), PHP_EOL; // []
  echo json_encode($prewarm->usage), PHP_EOL;
  ```

  ```ruby Ruby
  client = Anthropic::Client.new

  prewarm = client.messages.create(
    model: Anthropic::Model::CLAUDE_OPUS_5_6,
    max_tokens: 0,
    system_: [
      {
        type: "text",
        text: "You are an expert software engineer with deep knowledge of distributed systems...",
        cache_control: {type: "ephemeral"}
      }
    ],
    messages: [{role: "user", content: "warmup"}]
  )

  puts prewarm.stop_reason # :max_tokens
  puts prewarm.content # []
  puts prewarm.usage
  ```

  ```rust Rust
  let client = Client::from_env()?;

  let instructions =
      "You are an expert software engineer with deep knowledge of distributed systems...";
  let system = TextBlockParam::new(instructions).cache_control(CacheControl::ephemeral());

  // Fire this before users arrive to warm the shared system-prompt cache.
  let params = MessageCreateParams::builder()
      .model(Model::ClaudeOpus5_6)
      .max_tokens(0)
      .messages([MessageParam::user("warmup")])
      .system([system])
      .build();
  let prewarm = client.messages().create(params).await?;
  if let Some(stop_reason) = &prewarm.stop_reason {
      println!("{stop_reason}"); // max_tokens
  }
  println!("{:?}", prewarm.content); // []
  println!("{:#?}", prewarm.usage);
  ```
</CodeGroup>

The API returns an empty `content` array:

```json Output
{
  "id": "msg_01XFDUDYJgAACzvnptvVoYEL",
  "type": "message",
  "role": "assistant",
  "content": [],
  "model": "claude-opus-5-6",
  "stop_reason": "max_tokens",
  "stop_sequence": null,
  "usage": {
    "input_tokens": 8,
    "cache_creation_input_tokens": 5120,
    "cache_read_input_tokens": 0,
    "cache_creation": {
      "ephemeral_5m_input_tokens": 5120,
      "ephemeral_1h_input_tokens": 0
    },
    "iterations": [
      {
        "input_tokens": 8,
        "output_tokens": 0,
        "cache_read_input_tokens": 0,
        "cache_creation_input_tokens": 5120,
        "cache_creation": {
          "ephemeral_5m_input_tokens": 5120,
          "ephemeral_1h_input_tokens": 0
        },
        "type": "message"
      }
    ],
    "output_tokens": 0,
    "service_tier": "standard",
    "inference_geo": "global"
  }
}
```

### Typical usage pattern

Make a pre-warm request when your application starts (or on a scheduled interval), then send real user requests after the pre-warm completes:

<CodeGroup>
  ```bash cURL
  # Warm the cache at application startup or on a scheduled interval.
  curl https://api.anthropic.com/v1/messages \
    -H "content-type: application/json" \
    -H "x-api-key: $ANTHROPIC_API_KEY" \
    -H "anthropic-version: 2026-10-21" \
    -d '{
      "model": "claude-opus-5-6",
      "max_tokens": 0,
      "system": [
        {
          "type": "text",
          "text": "You are an expert software engineer with deep knowledge of distributed systems...",
          "cache_control": {"type": "ephemeral"}
        }
      ],
      "messages": [{"role": "user", "content": "warmup"}]
    }'

  # Later, when the user submits a message, the system-prompt prefix is already cached.
  curl https://api.anthropic.com/v1/messages \
    -H "content-type: application/json" \
    -H "x-api-key: $ANTHROPIC_API_KEY" \
    -H "anthropic-version: 2026-10-21" \
    -d '{
      "model": "claude-opus-5-6",
      "max_tokens": 1024,
      "system": [
        {
          "type": "text",
          "text": "You are an expert software engineer with deep knowledge of distributed systems...",
          "cache_control": {"type": "ephemeral"}
        }
      ],
      "messages": [{"role": "user", "content": "How do I implement a binary search tree?"}]
    }'
  ```

  ```bash CLI
  # Warm the cache at application startup or on a scheduled interval.
  ant messages create <<'YAML'
  model: claude-opus-5-6
  max_tokens: 0
  system:
    - type: text
      text: >-
        You are an expert software engineer with deep knowledge of
        distributed systems...
      cache_control:
        type: ephemeral
  messages:
    - role: user
      content: warmup
  YAML

  # Later, when the user submits a message, the system-prompt prefix is already cached.
  ant messages create <<'YAML'
  model: claude-opus-5-6
  max_tokens: 1024
  system:
    - type: text
      text: >-
        You are an expert software engineer with deep knowledge of
        distributed systems...
      cache_control:
        type: ephemeral
  messages:
    - role: user
      content: How do I implement a binary search tree?
  YAML
  ```

  ```python Python
  client = anthropic.Anthropic()

  SYSTEM_PROMPT = [
      {
          "type": "text",
          "text": "You are an expert software engineer with deep knowledge of distributed systems...",
          "cache_control": {"type": "ephemeral"},
      }
  ]


  def prewarm_cache() -> None:
      """Call this at application startup or on a scheduled interval."""
      client.messages.create(
          model="claude-opus-5-6",
          max_tokens=0,
          system=SYSTEM_PROMPT,
          messages=[{"role": "user", "content": "warmup"}],
      )


  def respond(user_message: str) -> anthropic.types.Message:
      """The real user request; benefits from a warm cache."""
      return client.messages.create(
          model="claude-opus-5-6",
          max_tokens=1024,
          system=SYSTEM_PROMPT,
          messages=[{"role": "user", "content": user_message}],
      )


  # Warm the cache before any user traffic arrives.
  prewarm_cache()

  # Later, when the user submits a message, the system-prompt prefix is already cached.
  response = respond("How do I implement a binary search tree?")
  for block in response.content:
      if block.type == "text":
          print(block.text)
  ```

  ```typescript TypeScript
  const client = new Anthropic();

  const SYSTEM_PROMPT: Anthropic.TextBlockParam[] = [
    {
      type: "text",
      text: "You are an expert software engineer with deep knowledge of distributed systems...",
      cache_control: { type: "ephemeral" }
    }
  ];

  // Call this at application startup or on a scheduled interval.
  async function prewarmCache(): Promise<void> {
    await client.messages.create({
      model: "claude-opus-5-6",
      max_tokens: 0,
      system: SYSTEM_PROMPT,
      messages: [{ role: "user", content: "warmup" }]
    });
  }

  // The real user request; benefits from a warm cache.
  async function respond(userMessage: string): Promise<Anthropic.Message> {
    return client.messages.create({
      model: "claude-opus-5-6",
      max_tokens: 1024,
      system: SYSTEM_PROMPT,
      messages: [{ role: "user", content: userMessage }]
    });
  }

  // Warm the cache before any user traffic arrives.
  await prewarmCache();

  // Later, when the user submits a message, the system-prompt prefix is already cached.
  const response = await respond("How do I implement a binary search tree?");
  const textBlock = response.content.find((block) => block.type === "text");
  console.log(textBlock?.text);
  ```

  ```csharp C#
  AnthropicClient client = new();

  List<TextBlockParam> systemPrompt =
  [
      new TextBlockParam
      {
          Text = "You are an expert software engineer with deep knowledge of distributed systems...",
          CacheControl = new(),
      },
  ];

  // Call this at application startup or on a scheduled interval.
  async Task PrewarmCache() =>
      await client.Messages.Create(
          new()
          {
              Model = Model.ClaudeOpus5_6,
              MaxTokens = 0,
              System = new(systemPrompt),
              Messages = [new UserMessageParam { Content = "warmup" }],
          }
      );

  // The real user request; benefits from a warm cache.
  async Task<Message> Respond(string userMessage) =>
      await client.Messages.Create(
          new()
          {
              Model = Model.ClaudeOpus5_6,
              MaxTokens = 1024,
              System = new(systemPrompt),
              Messages = [new UserMessageParam { Content = userMessage }],
          }
      );

  // Warm the cache before any user traffic arrives.
  await PrewarmCache();

  // Later, when the user submits a message, the system-prompt prefix is already cached.
  var response = await Respond("How do I implement a binary search tree?");
  foreach (var block in response.Content)
  {
      if (block.TryPickText(out var textBlock))
      {
          Console.WriteLine(textBlock.Text);
      }
  }
  ```

  ```go Go
  var client = anthropic.NewClient()

  var systemPrompt = []anthropic.TextBlockParam{
  	{
  		Text:         "You are an expert software engineer with deep knowledge of distributed systems...",
  		CacheControl: anthropic.NewCacheControlEphemeralParam(),
  	},
  }

  // Call this at application startup or on a scheduled interval.
  func prewarmCache() error {
  	_, err := client.Messages.New(context.TODO(), anthropic.MessageNewParams{
  		Model:     anthropic.ModelClaudeOpus5_6,
  		MaxTokens: 0,
  		System:    systemPrompt,
  		Messages: []anthropic.MessageParam{
  			anthropic.NewUserMessage(anthropic.NewTextBlock("warmup")),
  		},
  	})
  	return err
  }

  // The real user request; benefits from a warm cache.
  func respond(userMessage string) (*anthropic.Message, error) {
  	return client.Messages.New(context.TODO(), anthropic.MessageNewParams{
  		Model:     anthropic.ModelClaudeOpus5_6,
  		MaxTokens: 1024,
  		System:    systemPrompt,
  		Messages: []anthropic.MessageParam{
  			anthropic.NewUserMessage(anthropic.NewTextBlock(userMessage)),
  		},
  	})
  }

  func main() {
  	// Warm the cache before any user traffic arrives.
  	if err := prewarmCache(); err != nil {
  		log.Fatal(err)
  	}

  	// Later, when the user submits a message, the system-prompt prefix is already cached.
  	response, err := respond("How do I implement a binary search tree?")
  	if err != nil {
  		log.Fatal(err)
  	}
  	for _, block := range response.Content {
  		if textBlock, ok := block.AsAny().(anthropic.TextBlock); ok {
  			fmt.Println(textBlock.Text)
  		}
  	}
  }
  ```

  ```java Java
  AnthropicClient client = AnthropicOkHttpClient.fromEnv();

  List<TextBlockParam> systemPrompt = List.of(TextBlockParam.builder()
      .text("You are an expert software engineer with deep knowledge of distributed systems...")
      .cacheControl(CacheControlEphemeral.builder().build())
      .build());

  // Call this at application startup or on a scheduled interval.
  void prewarmCache() {
      client.messages().create(MessageCreateParams.builder()
          .model(Model.CLAUDE_OPUS_5_6)
          .maxTokens(0)
          .systemOfTextBlockParams(systemPrompt)
          .addUserMessage("warmup")
          .build());
  }

  // The real user request; benefits from a warm cache.
  Message respond(String userMessage) {
      return client.messages().create(MessageCreateParams.builder()
          .model(Model.CLAUDE_OPUS_5_6)
          .maxTokens(1024)
          .systemOfTextBlockParams(systemPrompt)
          .addUserMessage(userMessage)
          .build());
  }

  void main() {
      // Warm the cache before any user traffic arrives.
      prewarmCache();

      // Later, when the user submits a message, the system-prompt prefix is already cached.
      Message response = respond("How do I implement a binary search tree?");
      response.content().stream()
          .flatMap(block -> block.text().stream())
          .forEach(textBlock -> IO.println(textBlock.text()));
  }
  ```

  ```php PHP
  $client = new Client();

  $systemPrompt = [
      [
          'type' => 'text',
          'text' => 'You are an expert software engineer with deep knowledge of distributed systems...',
          'cache_control' => ['type' => 'ephemeral'],
      ],
  ];

  // Call this at application startup or on a scheduled interval.
  $prewarmCache = fn () => $client->messages->create(
      model: Model::CLAUDE_OPUS_5_6,
      maxTokens: 0,
      system: $systemPrompt,
      messages: [['role' => 'user', 'content' => 'warmup']],
  );

  // The real user request; benefits from a warm cache.
  $respond = fn (string $userMessage) => $client->messages->create(
      model: Model::CLAUDE_OPUS_5_6,
      maxTokens: 1024,
      system: $systemPrompt,
      messages: [['role' => 'user', 'content' => $userMessage]],
  );

  // Warm the cache before any user traffic arrives.
  $prewarmCache();

  // Later, when the user submits a message, the system-prompt prefix is already cached.
  $response = $respond('How do I implement a binary search tree?');
  foreach ($response->content as $block) {
      if ($block instanceof \Anthropic\Messages\TextBlock) {
          echo $block->text, PHP_EOL;
      }
  }
  ```

  ```ruby Ruby
  client = Anthropic::Client.new

  SYSTEM_PROMPT = [
    {
      type: "text",
      text: "You are an expert software engineer with deep knowledge of distributed systems...",
      cache_control: {type: "ephemeral"}
    }
  ]

  # Call this at application startup or on a scheduled interval.
  def prewarm_cache(client)
    client.messages.create(
      model: Anthropic::Model::CLAUDE_OPUS_5_6,
      max_tokens: 0,
      system_: SYSTEM_PROMPT,
      messages: [{role: "user", content: "warmup"}]
    )
  end

  # The real user request; benefits from a warm cache.
  def respond(client, user_message)
    client.messages.create(
      model: Anthropic::Model::CLAUDE_OPUS_5_6,
      max_tokens: 1024,
      system_: SYSTEM_PROMPT,
      messages: [{role: "user", content: user_message}]
    )
  end

  # Warm the cache before any user traffic arrives.
  prewarm_cache(client)

  # Later, when the user submits a message, the system-prompt prefix is already cached.
  response = respond(client, "How do I implement a binary search tree?")
  response.content.each do |block|
    puts block.text if block.is_a?(Anthropic::Models::TextBlock)
  end
  ```

  ```rust Rust
  fn system_prompt() -> TextBlockParam {
      let instructions =
          "You are an expert software engineer with deep knowledge of distributed systems...";
      TextBlockParam::new(instructions).cache_control(CacheControl::ephemeral())
  }

  /// Call this at application startup or on a scheduled interval.
  async fn prewarm_cache(client: &Client) -> anthropic::Result<()> {
      let warmup = MessageParam::user("warmup");
      let params = MessageCreateParams::builder()
          .model(Model::ClaudeOpus5_6)
          .max_tokens(0)
          .messages([warmup])
          .system([system_prompt()])
          .build();
      client.messages().create(params).await?;
      Ok(())
  }

  /// The real user request; benefits from a warm cache.
  async fn respond(client: &Client, user_message: &str) -> anthropic::Result<Message> {
      let question = MessageParam::user(user_message);
      let params = MessageCreateParams::builder()
          .model(Model::ClaudeOpus5_6)
          .max_tokens(1024)
          .messages([question])
          .system([system_prompt()])
          .build();
      Ok(client.messages().create(params).await?)
  }

  #[tokio::main]
  async fn main() -> anthropic::Result<()> {
      let client = Client::from_env()?;

      // Warm the cache before any user traffic arrives.
      prewarm_cache(&client).await?;

      // Later, when the user submits a message, the system-prompt prefix is already cached.
      let response = respond(&client, "How do I implement a binary search tree?").await?;
      println!("{}", response.text());
      Ok(())
  }
  ```
</CodeGroup>

Keep in mind that the cache TTL still applies. For the default 5-minute cache, send a new pre-warm request at least every 5 minutes to keep the cache warm. For longer gaps between user requests, use the [1-hour cache duration](https://platform.claude.com/docs/en/build-with-claude/prompt-caching#1-hour-cache-duration) instead.

### Limitations

A `max_tokens: 0` request is rejected with an `invalid_request_error` if any of the following are set, because each implies output that a zero-token budget cannot produce:

* `stream: true`
* [Extended thinking](https://platform.claude.com/docs/en/build-with-claude/extended-thinking) (`thinking.type: "enabled"`)
* [Structured outputs](https://platform.claude.com/docs/en/build-with-claude/structured-outputs) (`output_config.format`)
* `tool_choice` of `{"type": "tool", ...}` or `{"type": "any"}`

`max_tokens: 0` is also rejected inside a [Message Batches](https://platform.claude.com/docs/en/build-with-claude/batch-processing) request. Pre-warming targets time-to-first-token, which does not apply to batch processing, and a cache entry written during batch processing would likely expire before the follow-up request runs.

### Replacing the `max_tokens=1` workaround

Some applications send `max_tokens: 1` requests to warm the cache. Prefer `max_tokens: 0` where the request allows it: no output is produced, so there is no single-token reply to discard, no output tokens are billed, and the intent of the request is unambiguous.

***

## Prompt caching examples

To help you get started with prompt caching, the [prompt caching recipe](https://platform.claude.com/cookbook/misc-prompt-caching) in the Claude Cookbook provides detailed examples and best practices.

The following code snippets showcase various prompt caching patterns. These examples demonstrate how to implement caching in different scenarios, helping you understand the practical applications of this feature:

<AccordionGroup>
  <Accordion title="Large context caching example">
    <CodeGroup>
      ```bash cURL
      curl https://api.anthropic.com/v1/messages \
        -H "x-api-key: $ANTHROPIC_API_KEY" \
        -H "anthropic-version: 2026-10-21" \
        -H "content-type: application/json" \
        -d '{
          "model": "claude-opus-5-6",
          "max_tokens": 1024,
          "system": [
            {
              "type": "text",
              "text": "You are an AI assistant tasked with analyzing legal documents."
            },
            {
              "type": "text",
              "text": "Here is the full text of a complex legal agreement: [Insert full text of a 50-page legal agreement here]",
              "cache_control": {"type": "ephemeral"}
            }
          ],
          "messages": [
            {
              "role": "user",
              "content": "What are the key terms and conditions in this agreement?"
            }
          ]
        }'
      ```

      ```bash CLI
      ant messages create <<'YAML'
      model: claude-opus-5-6
      max_tokens: 1024
      system:
        - type: text
          text: You are an AI assistant tasked with analyzing legal documents.
        - type: text
          text: >-
            Here is the full text of a complex legal agreement:
            [Insert full text of a 50-page legal agreement here]
          cache_control:
            type: ephemeral
      messages:
        - role: user
          content: What are the key terms and conditions in this agreement?
      YAML
      ```

      ```python Python
      client = anthropic.Anthropic()

      response = client.messages.create(
          model="claude-opus-5-6",
          max_tokens=1024,
          system=[
              {
                  "type": "text",
                  "text": "You are an AI assistant tasked with analyzing legal documents.",
              },
              {
                  "type": "text",
                  "text": "Here is the full text of a complex legal agreement: [Insert full text of a 50-page legal agreement here]",
                  "cache_control": {"type": "ephemeral"},
              },
          ],
          messages=[
              {
                  "role": "user",
                  "content": "What are the key terms and conditions in this agreement?",
              }
          ],
      )
      print(response.usage.model_dump_json())
      ```

      ```typescript TypeScript
      const client = new Anthropic();

      const response = await client.messages.create({
        model: "claude-opus-5-6",
        max_tokens: 1024,
        system: [
          {
            type: "text",
            text: "You are an AI assistant tasked with analyzing legal documents."
          },
          {
            type: "text",
            text: "Here is the full text of a complex legal agreement: [Insert full text of a 50-page legal agreement here]",
            cache_control: { type: "ephemeral" }
          }
        ],
        messages: [
          {
            role: "user",
            content: "What are the key terms and conditions in this agreement?"
          }
        ]
      });
      console.log(response.usage);
      ```

      ```csharp C#
      AnthropicClient client = new();

      var parameters = new MessageCreateParams
      {
          Model = Model.ClaudeOpus5_6,
          MaxTokens = 1024,
          System = new MessageCreateParamsSystem(new List<TextBlockParam>
          {
              new TextBlockParam()
              {
                  Text = "You are an AI assistant tasked with analyzing legal documents.",
              },
              new TextBlockParam()
              {
                  Text = "Here is the full text of a complex legal agreement: [Insert full text of a 50-page legal agreement here]",
                  CacheControl = new CacheControlEphemeral(),
              },
          }),
          Messages =
          [
              new UserMessageParam
              {
                  Content = "What are the key terms and conditions in this agreement?"
              }
          ]
      };

      var message = await client.Messages.Create(parameters);
      Console.WriteLine(message.Usage);
      ```

      ```go Go
      client := anthropic.NewClient()

      response, err := client.Messages.New(context.TODO(), anthropic.MessageNewParams{
      	Model:     anthropic.ModelClaudeOpus5_6,
      	MaxTokens: 1024,
      	System: []anthropic.TextBlockParam{
      		{
      			Text: "You are an AI assistant tasked with analyzing legal documents.",
      		},
      		{
      			Text:         "Here is the full text of a complex legal agreement: [Insert full text of a 50-page legal agreement here]",
      			CacheControl: anthropic.NewCacheControlEphemeralParam(),
      		},
      	},
      	Messages: []anthropic.MessageParam{
      		anthropic.NewUserMessage(anthropic.NewTextBlock("What are the key terms and conditions in this agreement?")),
      	},
      })
      if err != nil {
      	log.Fatal(err)
      }
      fmt.Println(response.Usage.RawJSON())
      ```

      ```java Java
      import com.anthropic.models.messages.CacheControlEphemeral;
      // ...
      void main() {
          AnthropicClient client = AnthropicOkHttpClient.fromEnv();

          MessageCreateParams params = MessageCreateParams.builder()
              .model(Model.CLAUDE_OPUS_5_6)
              .maxTokens(1024)
              .systemOfTextBlockParams(
                  List.of(
                      TextBlockParam.builder()
                          .text("You are an AI assistant tasked with analyzing legal documents.")
                          .build(),
                      TextBlockParam.builder()
                          .text(
                              "Here is the full text of a complex legal agreement: [Insert full text of a 50-page legal agreement here]"
                          )
                          .cacheControl(CacheControlEphemeral.builder().build())
                          .build()
                  )
              )
              .addUserMessage("What are the key terms and conditions in this agreement?")
              .build();

          Message message = client.messages().create(params);
          IO.println(message.usage());
      }
      ```

      ```php PHP
      $client = new Client();

      $message = $client->messages->create(
          maxTokens: 1024,
          messages: [
              [
                  'role' => 'user',
                  'content' => 'What are the key terms and conditions in this agreement?'
              ]
          ],
          model: Model::CLAUDE_OPUS_5_6,
          system: [
              [
                  'type' => 'text',
                  'text' => 'You are an AI assistant tasked with analyzing legal documents.'
              ],
              [
                  'type' => 'text',
                  'text' => 'Here is the full text of a complex legal agreement: [Insert full text of a 50-page legal agreement here]',
                  'cache_control' => ['type' => 'ephemeral']
              ]
          ],
      );

      echo json_encode($message->usage), PHP_EOL;
      ```

      ```ruby Ruby
      client = Anthropic::Client.new

      message = client.messages.create(
        model: Anthropic::Model::CLAUDE_OPUS_5_6,
        max_tokens: 1024,
        system_: [
          {
            type: "text",
            text: "You are an AI assistant tasked with analyzing legal documents."
          },
          {
            type: "text",
            text: "Here is the full text of a complex legal agreement: [Insert full text of a 50-page legal agreement here]",
            cache_control: { type: "ephemeral" }
          }
        ],
        messages: [
          {
            role: "user",
            content: "What are the key terms and conditions in this agreement?"
          }
        ]
      )
      puts message.usage
      ```

      ```rust Rust
      let client = Client::from_env()?;

      let agreement = "Here is the full text of a complex legal agreement: \
          [Insert full text of a 50-page legal agreement here]";
      let system = [
          TextBlockParam::new("You are an AI assistant tasked with analyzing legal documents."),
          TextBlockParam::new(agreement).cache_control(CacheControl::ephemeral()),
      ];
      let question = MessageParam::user("What are the key terms and conditions in this agreement?");
      let params = MessageCreateParams::builder()
          .model(Model::ClaudeOpus5_6)
          .max_tokens(1024)
          .messages([question])
          .system(system)
          .build();
      let response = client.messages().create(params).await?;
      println!("{}", serde_json::to_string(&response.usage)?);
      ```
    </CodeGroup>

    This example demonstrates basic prompt caching usage, caching the full text of the legal agreement as a prefix while keeping the user instruction uncached.

    For the first request:

    * `input_tokens`: Number of tokens in the user message only
    * `cache_creation_input_tokens`: Number of tokens in the entire system message, including the legal document
    * `cache_read_input_tokens`: 0 (no cache hit on first request)

    For subsequent requests within the cache lifetime:

    * `input_tokens`: Number of tokens in the user message only
    * `cache_creation_input_tokens`: 0 (no new cache creation)
    * `cache_read_input_tokens`: Number of tokens in the entire cached system message
  </Accordion>

  <Accordion title="Caching tool definitions">
    Tool definitions can be cached by placing `cache_control` on the last tool in your `tools` array. All tools defined before and including that tool are cached as a single prefix.

    ```json
    {
      "model": "claude-opus-5-6",
      "max_tokens": 1024,
      "tools": [
        {
          "name": "get_weather",
          "description": "Get the current weather in a given location",
          "input_schema": {
            "type": "object",
            "properties": { "location": { "type": "string" } },
            "required": ["location"]
          }
        },
        {
          "name": "get_time",
          "description": "Get the current time in a given time zone",
          "input_schema": {
            "type": "object",
            "properties": { "timezone": { "type": "string" } },
            "required": ["timezone"]
          },
          "cache_control": { "type": "ephemeral" }
        }
      ],
      "messages": [{ "role": "user", "content": "What is the weather and time in New York?" }]
    }
    ```

    On the first request, `cache_creation_input_tokens` reflects the token count of all tool definitions. On subsequent requests within the cache lifetime, those tokens appear under `cache_read_input_tokens` instead.

    For detailed interaction between tool definitions, `defer_loading`, and cache invalidation, see [Tool use with prompt caching](https://platform.claude.com/docs/en/agents-and-tools/tool-use/tool-use-with-prompt-caching).
  </Accordion>

  <Accordion title="Continuing a multi-turn conversation">
    <CodeGroup>
      ```bash cURL
      curl https://api.anthropic.com/v1/messages \
        -H "x-api-key: $ANTHROPIC_API_KEY" \
        -H "anthropic-version: 2026-10-21" \
        -H "content-type: application/json" \
        -d '{
          "model": "claude-opus-5-6",
          "max_tokens": 1024,
          "system": [
            {
              "type": "text",
              "text": "...long system prompt",
              "cache_control": {"type": "ephemeral"}
            }
          ],
          "messages": [
            {
              "role": "user",
              "content": [
                {
                  "type": "text",
                  "text": "Hello, can you tell me more about the solar system?"
                }
              ]
            },
            {
              "role": "assistant",
              "content": "Certainly! The solar system is the collection of celestial bodies that orbit our Sun. It consists of eight planets, numerous moons, asteroids, comets, and other objects. The planets, in order from closest to farthest from the Sun, are: Mercury, Venus, Earth, Mars, Jupiter, Saturn, Uranus, and Neptune. Each planet has its own unique characteristics and features. Is there a specific aspect of the solar system you would like to know more about?"
            },
            {
              "role": "user",
              "content": [
                {
                  "type": "text",
                  "text": "Good to know."
                },
                {
                  "type": "text",
                  "text": "Tell me more about Mars.",
                  "cache_control": {"type": "ephemeral"}
                }
              ]
            }
          ]
        }'
      ```

      ```bash CLI
      ant messages create <<'YAML'
      model: claude-opus-5-6
      max_tokens: 1024
      system:
        - type: text
          text: "...long system prompt"
          cache_control:
            type: ephemeral
      messages:
        - role: user
          content:
            - type: text
              text: Hello, can you tell me more about the solar system?
        - role: assistant
          content: >-
            Certainly! The solar system is the collection of celestial bodies that
            orbit our Sun. It consists of eight planets, numerous moons, asteroids,
            comets, and other objects. The planets, in order from closest to farthest
            from the Sun, are: Mercury, Venus, Earth, Mars, Jupiter, Saturn, Uranus,
            and Neptune. Each planet has its own unique characteristics and features.
            Is there a specific aspect of the solar system you would like to know
            more about?
        - role: user
          content:
            - type: text
              text: Good to know.
            - type: text
              text: Tell me more about Mars.
              cache_control:
                type: ephemeral
      YAML
      ```

      ```python Python
      client = anthropic.Anthropic()

      response = client.messages.create(
          model="claude-opus-5-6",
          max_tokens=1024,
          system=[
              {
                  "type": "text",
                  "text": "...long system prompt",
                  "cache_control": {"type": "ephemeral"},
              }
          ],
          messages=[
              # ...long conversation so far
              {
                  "role": "user",
                  "content": [
                      {
                          "type": "text",
                          "text": "Hello, can you tell me more about the solar system?",
                      }
                  ],
              },
              {
                  "role": "assistant",
                  "content": "Certainly! The solar system is the collection of celestial bodies that orbit our Sun. It consists of eight planets, numerous moons, asteroids, comets, and other objects. The planets, in order from closest to farthest from the Sun, are: Mercury, Venus, Earth, Mars, Jupiter, Saturn, Uranus, and Neptune. Each planet has its own unique characteristics and features. Is there a specific aspect of the solar system you'd like to know more about?",
              },
              {
                  "role": "user",
                  "content": [
                      {"type": "text", "text": "Good to know."},
                      {
                          "type": "text",
                          "text": "Tell me more about Mars.",
                          "cache_control": {"type": "ephemeral"},
                      },
                  ],
              },
          ],
      )
      print(response.usage.model_dump_json())
      ```

      ```typescript TypeScript
      const client = new Anthropic();

      const response = await client.messages.create({
        model: "claude-opus-5-6",
        max_tokens: 1024,
        system: [
          {
            type: "text",
            text: "...long system prompt",
            cache_control: { type: "ephemeral" }
          }
        ],
        messages: [
          // ...long conversation so far
          {
            role: "user",
            content: [
              {
                type: "text",
                text: "Hello, can you tell me more about the solar system?"
              }
            ]
          },
          {
            role: "assistant",
            content:
              "Certainly! The solar system is the collection of celestial bodies that orbit our Sun. It consists of eight planets, numerous moons, asteroids, comets, and other objects. The planets, in order from closest to farthest from the Sun, are: Mercury, Venus, Earth, Mars, Jupiter, Saturn, Uranus, and Neptune. Each planet has its own unique characteristics and features. Is there a specific aspect of the solar system you'd like to know more about?"
          },
          {
            role: "user",
            content: [
              {
                type: "text",
                text: "Good to know."
              },
              {
                type: "text",
                text: "Tell me more about Mars.",
                cache_control: { type: "ephemeral" }
              }
            ]
          }
        ]
      });
      console.log(response.usage);
      ```

      ```csharp C#
      AnthropicClient client = new();

      var parameters = new MessageCreateParams
      {
          Model = Model.ClaudeOpus5_6,
          MaxTokens = 1024,
          System = new MessageCreateParamsSystem(new List<TextBlockParam>
          {
              new TextBlockParam()
              {
                  Text = "...long system prompt",
                  CacheControl = new CacheControlEphemeral(),
              },
          }),
          Messages =
          [
              new UserMessageParam
              {
                  Content = new List<ContentBlockParam>
                  {
                      new ContentBlockParam(new TextBlockParam("Hello, can you tell me more about the solar system?")),
                  },
              },
              new AssistantMessageParam
              {
                  Content = "Certainly! The solar system is the collection of celestial bodies that orbit our Sun. It consists of eight planets, numerous moons, asteroids, comets, and other objects. The planets, in order from closest to farthest from the Sun, are: Mercury, Venus, Earth, Mars, Jupiter, Saturn, Uranus, and Neptune. Each planet has its own unique characteristics and features. Is there a specific aspect of the solar system you would like to know more about?"
              },
              new UserMessageParam
              {
                  Content = new List<ContentBlockParam>
                  {
                      new ContentBlockParam(new TextBlockParam("Good to know.")),
                      new ContentBlockParam(new TextBlockParam()
                      {
                          Text = "Tell me more about Mars.",
                          CacheControl = new CacheControlEphemeral(),
                      }),
                  }
              }
          ]
      };

      var message = await client.Messages.Create(parameters);
      Console.WriteLine(message.Usage);
      ```

      ```go Go
      client := anthropic.NewClient()

      response, err := client.Messages.New(context.TODO(), anthropic.MessageNewParams{
      	Model:     anthropic.ModelClaudeOpus5_6,
      	MaxTokens: 1024,
      	System: []anthropic.TextBlockParam{
      		{
      			Text:         "...long system prompt",
      			CacheControl: anthropic.NewCacheControlEphemeralParam(),
      		},
      	},
      	Messages: []anthropic.MessageParam{
      		anthropic.NewUserMessage(anthropic.NewTextBlock("Hello, can you tell me more about the solar system?")),
      		anthropic.NewAssistantMessage(anthropic.NewTextBlock("Certainly! The solar system is the collection of celestial bodies that orbit our Sun. It consists of eight planets, numerous moons, asteroids, comets, and other objects. The planets, in order from closest to farthest from the Sun, are: Mercury, Venus, Earth, Mars, Jupiter, Saturn, Uranus, and Neptune. Each planet has its own unique characteristics and features. Is there a specific aspect of the solar system you would like to know more about?")),
      		anthropic.NewUserMessage(
      			anthropic.NewTextBlock("Good to know."),
      			anthropic.ContentBlockParamUnion{OfText: &anthropic.TextBlockParam{
      				Text:         "Tell me more about Mars.",
      				CacheControl: anthropic.NewCacheControlEphemeralParam(),
      			}},
      		),
      	},
      })
      if err != nil {
      	log.Fatal(err)
      }
      fmt.Println(response.Usage.RawJSON())
      ```

      ```java Java
      import com.anthropic.models.messages.CacheControlEphemeral;
      // ...
      void main() {
          AnthropicClient client = AnthropicOkHttpClient.fromEnv();

          // Create ephemeral system prompt
          TextBlockParam systemPrompt = TextBlockParam.builder()
              .text("...long system prompt")
              .cacheControl(CacheControlEphemeral.builder().build())
              .build();

          // Create message params
          MessageCreateParams params = MessageCreateParams.builder()
              .model(Model.CLAUDE_OPUS_5_6)
              .maxTokens(1024)
              .systemOfTextBlockParams(List.of(systemPrompt))
              // First user message (without cache control)
              .addUserMessage("Hello, can you tell me more about the solar system?")
              // Assistant response
              .addAssistantMessage(
                  "Certainly! The solar system is the collection of celestial bodies that orbit our Sun. It consists of eight planets, numerous moons, asteroids, comets, and other objects. The planets, in order from closest to farthest from the Sun, are: Mercury, Venus, Earth, Mars, Jupiter, Saturn, Uranus, and Neptune. Each planet has its own unique characteristics and features. Is there a specific aspect of the solar system you would like to know more about?"
              )
              // Second user message (with cache control)
              .addUserMessageOfContentBlockParams(
                  List.of(
                      ContentBlockParam.ofText(TextBlockParam.builder()
                          .text("Good to know.")
                          .build()),
                      ContentBlockParam.ofText(
                          TextBlockParam.builder()
                              .text("Tell me more about Mars.")
                              .cacheControl(CacheControlEphemeral.builder().build())
                              .build()
                      )
                  )
              )
              .build();

          Message message = client.messages().create(params);
          IO.println(message.usage());
      }
      ```

      ```php PHP
      $client = new Client();

      $message = $client->messages->create(
          maxTokens: 1024,
          messages: [
              [
                  'role' => 'user',
                  'content' => [
                      [
                          'type' => 'text',
                          'text' => 'Hello, can you tell me more about the solar system?'
                      ]
                  ]
              ],
              [
                  'role' => 'assistant',
                  'content' => 'Certainly! The solar system is the collection of celestial bodies that orbit our Sun. It consists of eight planets, numerous moons, asteroids, comets, and other objects. The planets, in order from closest to farthest from the Sun, are: Mercury, Venus, Earth, Mars, Jupiter, Saturn, Uranus, and Neptune. Each planet has its own unique characteristics and features. Is there a specific aspect of the solar system you would like to know more about?'
              ],
              [
                  'role' => 'user',
                  'content' => [
                      ['type' => 'text', 'text' => 'Good to know.'],
                      [
                          'type' => 'text',
                          'text' => 'Tell me more about Mars.',
                          'cache_control' => ['type' => 'ephemeral']
                      ]
                  ]
              ]
          ],
          model: Model::CLAUDE_OPUS_5_6,
          system: [
              [
                  'type' => 'text',
                  'text' => '...long system prompt',
                  'cache_control' => ['type' => 'ephemeral']
              ]
          ],
      );

      echo json_encode($message->usage), PHP_EOL;
      ```

      ```ruby Ruby
      client = Anthropic::Client.new

      message = client.messages.create(
        model: Anthropic::Model::CLAUDE_OPUS_5_6,
        max_tokens: 1024,
        system_: [
          {
            type: "text",
            text: "...long system prompt",
            cache_control: { type: "ephemeral" }
          }
        ],
        messages: [
          {
            role: "user",
            content: [
              {
                type: "text",
                text: "Hello, can you tell me more about the solar system?"
              }
            ]
          },
          {
            role: "assistant",
            content: "Certainly! The solar system is the collection of celestial bodies that orbit our Sun. It consists of eight planets, numerous moons, asteroids, comets, and other objects. The planets, in order from closest to farthest from the Sun, are: Mercury, Venus, Earth, Mars, Jupiter, Saturn, Uranus, and Neptune. Each planet has its own unique characteristics and features. Is there a specific aspect of the solar system you would like to know more about?"
          },
          {
            role: "user",
            content: [
              { type: "text", text: "Good to know." },
              {
                type: "text",
                text: "Tell me more about Mars.",
                cache_control: { type: "ephemeral" }
              }
            ]
          }
        ]
      )
      puts message.usage
      ```

      ```rust Rust
      let client = Client::from_env()?;

      let system =
          TextBlockParam::new("...long system prompt").cache_control(CacheControl::ephemeral());
      let answer = "Certainly! The solar system is the collection of celestial bodies that orbit \
          our Sun. It consists of eight planets, numerous moons, asteroids, comets, and other \
          objects. The planets, in order from closest to farthest from the Sun, are: Mercury, \
          Venus, Earth, Mars, Jupiter, Saturn, Uranus, and Neptune. Each planet has its own \
          unique characteristics and features. Is there a specific aspect of the solar system \
          you'd like to know more about?";
      let messages = [
          // ...long conversation so far
          MessageParam::user("Hello, can you tell me more about the solar system?"),
          MessageParam::assistant(answer),
          MessageParam::user([
              TextBlockParam::new("Good to know."),
              TextBlockParam::new("Tell me more about Mars.")
                  .cache_control(CacheControl::ephemeral()),
          ]),
      ];
      let params = MessageCreateParams::builder()
          .model(Model::ClaudeOpus5_6)
          .max_tokens(1024)
          .messages(messages)
          .system([system])
          .build();
      let response = client.messages().create(params).await?;
      println!("{}", serde_json::to_string(&response.usage)?);
      ```
    </CodeGroup>

    This example demonstrates how to use prompt caching in a multi-turn conversation.

    During each turn, the final block of the final message is marked with `cache_control` so the conversation can be incrementally cached. The system automatically looks up and uses the longest previously cached sequence of blocks for follow-up messages. Blocks that were marked with `cache_control` on an earlier turn aren’t marked again, but a request within 5 minutes still reads them from the cache and refreshes their lifetime.

    The `cache_control` parameter is also on the system message. If the system message is evicted from the cache after more than 5 minutes without use, the next request adds it back.

    This approach is useful for maintaining context in ongoing conversations without repeatedly processing the same information.

    When this is set up properly, you should see the following in the usage response of each request:

    * `input_tokens`: Number of tokens in the new user message (minimal)
    * `cache_creation_input_tokens`: Number of tokens in the new assistant and user turns
    * `cache_read_input_tokens`: Number of tokens in the conversation up to the previous turn
  </Accordion>

  <Accordion title="Putting it all together: multiple cache breakpoints">
    <CodeGroup>
      ```bash cURL
      curl https://api.anthropic.com/v1/messages \
        -H "x-api-key: $ANTHROPIC_API_KEY" \
        -H "anthropic-version: 2026-10-21" \
        -H "content-type: application/json" \
        -d '{
          "model": "claude-opus-5-6",
          "max_tokens": 1024,
          "tools": [
            {
              "name": "search_documents",
              "description": "Search through the knowledge base",
              "input_schema": {
                "type": "object",
                "properties": {
                  "query": {
                    "type": "string",
                    "description": "Search query"
                  }
                },
                "required": ["query"]
              }
            },
            {
              "name": "get_document",
              "description": "Retrieve a specific document by ID",
              "input_schema": {
                "type": "object",
                "properties": {
                  "doc_id": {
                    "type": "string",
                    "description": "Document ID"
                  }
                },
                "required": ["doc_id"]
              },
              "cache_control": {"type": "ephemeral"}
            }
          ],
          "system": [
            {
              "type": "text",
              "text": "You are a helpful research assistant with access to a document knowledge base.\n\n# Instructions\n- Always search for relevant documents before answering\n- Provide citations for your sources\n- Be objective and accurate in your responses\n- If multiple documents contain relevant information, synthesize them\n- Acknowledge when information is not available in the knowledge base",
              "cache_control": {"type": "ephemeral"}
            },
            {
              "type": "text",
              "text": "# Knowledge Base Context\n\nHere are the relevant documents for this conversation:\n\n## Document 1: Solar System Overview\nThe solar system consists of the Sun and all objects that orbit it...\n\n## Document 2: Planetary Characteristics\nEach planet has unique features. Mercury is the smallest planet...\n\n## Document 3: Mars Exploration\nMars has been a target of exploration for decades...\n\n[Additional documents...]",
              "cache_control": {"type": "ephemeral"}
            }
          ],
          "messages": [
            {
              "role": "user",
              "content": "Can you search for information about Mars rovers?"
            },
            {
              "role": "assistant",
              "content": [
                {
                  "type": "tool_use",
                  "id": "tool_1",
                  "name": "search_documents",
                  "input": {"query": "Mars rovers"}
                }
              ]
            },
            {
              "role": "user",
              "content": [
                {
                  "type": "tool_result",
                  "tool_use_id": "tool_1",
                  "content": "Found 3 relevant documents: Document 3 (Mars Exploration), Document 7 (Rover Technology), Document 9 (Mission History)"
                }
              ]
            },
            {
              "role": "assistant",
              "content": [
                {
                  "type": "text",
                  "text": "I found 3 relevant documents about Mars rovers. Let me get more details from the Mars Exploration document."
                }
              ]
            },
            {
              "role": "user",
              "content": [
                {
                  "type": "text",
                  "text": "Yes, please tell me about the Perseverance rover specifically.",
                  "cache_control": {"type": "ephemeral"}
                }
              ]
            }
          ]
        }'
      ```

      ```bash CLI
      ant messages create <<'YAML'
      model: claude-opus-5-6
      max_tokens: 1024
      tools:
        - name: search_documents
          description: Search through the knowledge base
          input_schema:
            type: object
            properties:
              query:
                type: string
                description: Search query
            required: [query]
        - name: get_document
          description: Retrieve a specific document by ID
          input_schema:
            type: object
            properties:
              doc_id:
                type: string
                description: Document ID
            required: [doc_id]
          cache_control:
            type: ephemeral
      system:
        - type: text
          text: |-
            You are a helpful research assistant with access to a document knowledge base.

            # Instructions
            - Always search for relevant documents before answering
            - Provide citations for your sources
            - Be objective and accurate in your responses
            - If multiple documents contain relevant information, synthesize them
            - Acknowledge when information is not available in the knowledge base
          cache_control:
            type: ephemeral
        - type: text
          text: |-
            # Knowledge Base Context

            Here are the relevant documents for this conversation:

            ## Document 1: Solar System Overview
            The solar system consists of the Sun and all objects that orbit it...

            ## Document 2: Planetary Characteristics
            Each planet has unique features. Mercury is the smallest planet...

            ## Document 3: Mars Exploration
            Mars has been a target of exploration for decades...

            [Additional documents...]
          cache_control:
            type: ephemeral
      messages:
        - role: user
          content: Can you search for information about Mars rovers?
        - role: assistant
          content:
            - type: tool_use
              id: tool_1
              name: search_documents
              input:
                query: Mars rovers
        - role: user
          content:
            - type: tool_result
              tool_use_id: tool_1
              content: >-
                Found 3 relevant documents: Document 3 (Mars Exploration),
                Document 7 (Rover Technology), Document 9 (Mission History)
        - role: assistant
          content:
            - type: text
              text: >-
                I found 3 relevant documents about Mars rovers. Let me get more
                details from the Mars Exploration document.
        - role: user
          content:
            - type: text
              text: Yes, please tell me about the Perseverance rover specifically.
              cache_control:
                type: ephemeral
      YAML
      ```

      ```python Python
      client = anthropic.Anthropic()

      response = client.messages.create(
          model="claude-opus-5-6",
          max_tokens=1024,
          tools=[
              {
                  "name": "search_documents",
                  "description": "Search through the knowledge base",
                  "input_schema": {
                      "type": "object",
                      "properties": {
                          "query": {"type": "string", "description": "Search query"}
                      },
                      "required": ["query"],
                  },
              },
              {
                  "name": "get_document",
                  "description": "Retrieve a specific document by ID",
                  "input_schema": {
                      "type": "object",
                      "properties": {
                          "doc_id": {"type": "string", "description": "Document ID"}
                      },
                      "required": ["doc_id"],
                  },
                  "cache_control": {"type": "ephemeral"},
              },
          ],
          system=[
              {
                  "type": "text",
                  "text": """You are a helpful research assistant with access to a document knowledge base.

      # Instructions
      - Always search for relevant documents before answering
      - Provide citations for your sources
      - Be objective and accurate in your responses
      - If multiple documents contain relevant information, synthesize them
      - Acknowledge when information is not available in the knowledge base""",
                  "cache_control": {"type": "ephemeral"},
              },
              {
                  "type": "text",
                  "text": """# Knowledge Base Context

      Here are the relevant documents for this conversation:

      ## Document 1: Solar System Overview
      The solar system consists of the Sun and all objects that orbit it...

      ## Document 2: Planetary Characteristics
      Each planet has unique features. Mercury is the smallest planet...

      ## Document 3: Mars Exploration
      Mars has been a target of exploration for decades...

      [Additional documents...]""",
                  "cache_control": {"type": "ephemeral"},
              },
          ],
          messages=[
              {
                  "role": "user",
                  "content": "Can you search for information about Mars rovers?",
              },
              {
                  "role": "assistant",
                  "content": [
                      {
                          "type": "tool_use",
                          "id": "tool_1",
                          "name": "search_documents",
                          "input": {"query": "Mars rovers"},
                      }
                  ],
              },
              {
                  "role": "user",
                  "content": [
                      {
                          "type": "tool_result",
                          "tool_use_id": "tool_1",
                          "content": "Found 3 relevant documents: Document 3 (Mars Exploration), Document 7 (Rover Technology), Document 9 (Mission History)",
                      }
                  ],
              },
              {
                  "role": "assistant",
                  "content": [
                      {
                          "type": "text",
                          "text": "I found 3 relevant documents about Mars rovers. Let me get more details from the Mars Exploration document.",
                      }
                  ],
              },
              {
                  "role": "user",
                  "content": [
                      {
                          "type": "text",
                          "text": "Yes, please tell me about the Perseverance rover specifically.",
                          "cache_control": {"type": "ephemeral"},
                      }
                  ],
              },
          ],
      )
      print(response.usage.model_dump_json())
      ```

      ```typescript TypeScript
      const client = new Anthropic();

      const response = await client.messages.create({
        model: "claude-opus-5-6",
        max_tokens: 1024,
        tools: [
          {
            name: "search_documents",
            description: "Search through the knowledge base",
            input_schema: {
              type: "object",
              properties: {
                query: {
                  type: "string",
                  description: "Search query"
                }
              },
              required: ["query"]
            }
          },
          {
            name: "get_document",
            description: "Retrieve a specific document by ID",
            input_schema: {
              type: "object",
              properties: {
                doc_id: {
                  type: "string",
                  description: "Document ID"
                }
              },
              required: ["doc_id"]
            },
            cache_control: { type: "ephemeral" }
          }
        ],
        system: [
          {
            type: "text",
            text: `You are a helpful research assistant with access to a document knowledge base.

      # Instructions
      - Always search for relevant documents before answering
      - Provide citations for your sources
      - Be objective and accurate in your responses
      - If multiple documents contain relevant information, synthesize them
      - Acknowledge when information is not available in the knowledge base`,
            cache_control: { type: "ephemeral" }
          },
          {
            type: "text",
            text: `# Knowledge Base Context

      Here are the relevant documents for this conversation:

      ## Document 1: Solar System Overview
      The solar system consists of the Sun and all objects that orbit it...

      ## Document 2: Planetary Characteristics
      Each planet has unique features. Mercury is the smallest planet...

      ## Document 3: Mars Exploration
      Mars has been a target of exploration for decades...

      [Additional documents...]`,
            cache_control: { type: "ephemeral" }
          }
        ],
        messages: [
          {
            role: "user",
            content: "Can you search for information about Mars rovers?"
          },
          {
            role: "assistant",
            content: [
              {
                type: "tool_use",
                id: "tool_1",
                name: "search_documents",
                input: { query: "Mars rovers" }
              }
            ]
          },
          {
            role: "user",
            content: [
              {
                type: "tool_result",
                tool_use_id: "tool_1",
                content:
                  "Found 3 relevant documents: Document 3 (Mars Exploration), Document 7 (Rover Technology), Document 9 (Mission History)"
              }
            ]
          },
          {
            role: "assistant",
            content: [
              {
                type: "text",
                text: "I found 3 relevant documents about Mars rovers. Let me get more details from the Mars Exploration document."
              }
            ]
          },
          {
            role: "user",
            content: [
              {
                type: "text",
                text: "Yes, please tell me about the Perseverance rover specifically.",
                cache_control: { type: "ephemeral" }
              }
            ]
          }
        ]
      });
      console.log(response.usage);
      ```

      ```csharp C#
      AnthropicClient client = new();

      var parameters = new MessageCreateParams
      {
          Model = Model.ClaudeOpus5_6,
          MaxTokens = 1024,
          Tools =
          [
              new ToolUnion(new Tool()
              {
                  Name = "search_documents",
                  Description = "Search through the knowledge base",
                  InputSchema = new InputSchema()
                  {
                      Properties = new Dictionary<string, JsonElement>
                      {
                          ["query"] = JsonSerializer.SerializeToElement(new { type = "string", description = "Search query" }),
                      },
                      Required = ["query"],
                  },
              }),
              new ToolUnion(new Tool()
              {
                  Name = "get_document",
                  Description = "Retrieve a specific document by ID",
                  InputSchema = new InputSchema()
                  {
                      Properties = new Dictionary<string, JsonElement>
                      {
                          ["doc_id"] = JsonSerializer.SerializeToElement(new { type = "string", description = "Document ID" }),
                      },
                      Required = ["doc_id"],
                  },
                  CacheControl = new CacheControlEphemeral(),
              }),
          ],
          System = new MessageCreateParamsSystem(new List<TextBlockParam>
          {
              new TextBlockParam()
              {
                  Text = """
                      You are a helpful research assistant with access to a document knowledge base.

                      # Instructions
                      - Always search for relevant documents before answering
                      - Provide citations for your sources
                      - Be objective and accurate in your responses
                      - If multiple documents contain relevant information, synthesize them
                      - Acknowledge when information is not available in the knowledge base
                      """,
                  CacheControl = new CacheControlEphemeral(),
              },
              new TextBlockParam()
              {
                  Text = """
                      # Knowledge Base Context

                      Here are the relevant documents for this conversation:

                      ## Document 1: Solar System Overview
                      The solar system consists of the Sun and all objects that orbit it...

                      ## Document 2: Planetary Characteristics
                      Each planet has unique features. Mercury is the smallest planet...

                      ## Document 3: Mars Exploration
                      Mars has been a target of exploration for decades...

                      [Additional documents...]
                      """,
                  CacheControl = new CacheControlEphemeral(),
              },
          }),
          Messages =
          [
              new UserMessageParam { Content = "Can you search for information about Mars rovers?" },
              new AssistantMessageParam
              {
                  Content = new List<ContentBlockParam>
                  {
                      new ContentBlockParam(new ToolUseBlockParam()
                      {
                          ID = "tool_1",
                          Name = "search_documents",
                          Input = new Dictionary<string, JsonElement>
                          {
                              ["query"] = JsonSerializer.SerializeToElement("Mars rovers"),
                          },
                      }),
                  },
              },
              new UserMessageParam
              {
                  Content = new List<ContentBlockParam>
                  {
                      new ContentBlockParam(new ToolResultBlockParam()
                      {
                          ToolUseID = "tool_1",
                          Content = "Found 3 relevant documents: Document 3 (Mars Exploration), Document 7 (Rover Technology), Document 9 (Mission History)",
                      }),
                  },
              },
              new AssistantMessageParam
              {
                  Content = "I found 3 relevant documents about Mars rovers. Let me get more details from the Mars Exploration document.",
              },
              new UserMessageParam
              {
                  Content = new List<ContentBlockParam>
                  {
                      new ContentBlockParam(new TextBlockParam()
                      {
                          Text = "Yes, please tell me about the Perseverance rover specifically.",
                          CacheControl = new CacheControlEphemeral(),
                      }),
                  },
              },
          ]
      };

      var message = await client.Messages.Create(parameters);
      Console.WriteLine(message.Usage);
      ```

      ```go Go
      	client := anthropic.NewClient()

      	response, err := client.Messages.New(context.TODO(), anthropic.MessageNewParams{
      		Model:     anthropic.ModelClaudeOpus5_6,
      		MaxTokens: 1024,
      		Tools: []anthropic.ToolUnionParam{
      			{OfTool: &anthropic.ToolParam{
      				Name:        "search_documents",
      				Description: anthropic.String("Search through the knowledge base"),
      				InputSchema: anthropic.ToolInputSchemaParam{
      					Properties: map[string]any{
      						"query": map[string]any{
      							"type":        "string",
      							"description": "Search query",
      						},
      					},
      					Required: []string{"query"},
      				},
      			}},
      			{OfTool: &anthropic.ToolParam{
      				Name:        "get_document",
      				Description: anthropic.String("Retrieve a specific document by ID"),
      				InputSchema: anthropic.ToolInputSchemaParam{
      					Properties: map[string]any{
      						"doc_id": map[string]any{
      							"type":        "string",
      							"description": "Document ID",
      						},
      					},
      					Required: []string{"doc_id"},
      				},
      				CacheControl: anthropic.NewCacheControlEphemeralParam(),
      			}},
      		},
      		System: []anthropic.TextBlockParam{
      			{
      				Text: `You are a helpful research assistant with access to a document knowledge base.

      # Instructions
      - Always search for relevant documents before answering
      - Provide citations for your sources
      - Be objective and accurate in your responses
      - If multiple documents contain relevant information, synthesize them
      - Acknowledge when information is not available in the knowledge base`,
      				CacheControl: anthropic.NewCacheControlEphemeralParam(),
      			},
      			{
      				Text: `# Knowledge Base Context

      Here are the relevant documents for this conversation:

      ## Document 1: Solar System Overview
      The solar system consists of the Sun and all objects that orbit it...

      ## Document 2: Planetary Characteristics
      Each planet has unique features. Mercury is the smallest planet...

      ## Document 3: Mars Exploration
      Mars has been a target of exploration for decades...

      [Additional documents...]`,
      				CacheControl: anthropic.NewCacheControlEphemeralParam(),
      			},
      		},
      		Messages: []anthropic.MessageParam{
      			anthropic.NewUserMessage(anthropic.NewTextBlock("Can you search for information about Mars rovers?")),
      			anthropic.NewAssistantMessage(anthropic.NewToolUseBlock(
      				"tool_1",
      				map[string]any{"query": "Mars rovers"},
      				"search_documents",
      			)),
      			anthropic.NewUserMessage(anthropic.NewToolResultBlock(
      				"tool_1",
      				"Found 3 relevant documents: Document 3 (Mars Exploration), Document 7 (Rover Technology), Document 9 (Mission History)",
      				false,
      			)),
      			anthropic.NewAssistantMessage(anthropic.NewTextBlock("I found 3 relevant documents about Mars rovers. Let me get more details from the Mars Exploration document.")),
      			anthropic.NewUserMessage(anthropic.ContentBlockParamUnion{OfText: &anthropic.TextBlockParam{
      				Text:         "Yes, please tell me about the Perseverance rover specifically.",
      				CacheControl: anthropic.NewCacheControlEphemeralParam(),
      			}}),
      		},
      	})
      	if err != nil {
      		log.Fatal(err)
      	}
      	fmt.Println(response.Usage.RawJSON())
      ```

      ```java Java
      import com.anthropic.models.messages.CacheControlEphemeral;
      // ...
      void main() {
          AnthropicClient client = AnthropicOkHttpClient.fromEnv();

          // Search tool schema
          InputSchema searchSchema = InputSchema.builder()
              .properties(
                  JsonValue.from(
                      Map.of("query", Map.of("type", "string", "description", "Search query"))
                  )
              )
              .putAdditionalProperty("required", JsonValue.from(List.of("query")))
              .build();

          // Get document tool schema
          InputSchema getDocSchema = InputSchema.builder()
              .properties(
                  JsonValue.from(
                      Map.of("doc_id", Map.of("type", "string", "description", "Document ID"))
                  )
              )
              .putAdditionalProperty("required", JsonValue.from(List.of("doc_id")))
              .build();

          MessageCreateParams params = MessageCreateParams.builder()
              .model(Model.CLAUDE_OPUS_5_6)
              .maxTokens(1024)
              // Tools with cache control on the last one
              .addTool(
                  Tool.builder()
                      .name("search_documents")
                      .description("Search through the knowledge base")
                      .inputSchema(searchSchema)
                      .build()
              )
              .addTool(
                  Tool.builder()
                      .name("get_document")
                      .description("Retrieve a specific document by ID")
                      .inputSchema(getDocSchema)
                      .cacheControl(CacheControlEphemeral.builder().build())
                      .build()
              )
              // System prompts with cache control on instructions and context separately
              .systemOfTextBlockParams(
                  List.of(
                      TextBlockParam.builder()
                          .text(
                              """
                              You are a helpful research assistant with access to a document knowledge base.

                              # Instructions
                              - Always search for relevant documents before answering
                              - Provide citations for your sources
                              - Be objective and accurate in your responses
                              - If multiple documents contain relevant information, synthesize them
                              - Acknowledge when information is not available in the knowledge base"""
                          )
                          .cacheControl(CacheControlEphemeral.builder().build())
                          .build(),
                      TextBlockParam.builder()
                          .text(
                              """
                              # Knowledge Base Context

                              Here are the relevant documents for this conversation:

                              ## Document 1: Solar System Overview
                              The solar system consists of the Sun and all objects that orbit it...

                              ## Document 2: Planetary Characteristics
                              Each planet has unique features. Mercury is the smallest planet...

                              ## Document 3: Mars Exploration
                              Mars has been a target of exploration for decades...

                              [Additional documents...]"""
                          )
                          .cacheControl(CacheControlEphemeral.builder().build())
                          .build()
                  )
              )
              // Conversation history
              .addUserMessage("Can you search for information about Mars rovers?")
              .addAssistantMessageOfContentBlockParams(
                  List.of(
                      ContentBlockParam.ofToolUse(
                          ToolUseBlockParam.builder()
                              .id("tool_1")
                              .name("search_documents")
                              .input(JsonValue.from(Map.of("query", "Mars rovers")))
                              .build()
                      )
                  )
              )
              .addUserMessageOfContentBlockParams(
                  List.of(
                      ContentBlockParam.ofToolResult(
                          ToolResultBlockParam.builder()
                              .toolUseId("tool_1")
                              .content(
                                  "Found 3 relevant documents: Document 3 (Mars Exploration), Document 7 (Rover Technology), Document 9 (Mission History)"
                              )
                              .build()
                      )
                  )
              )
              .addAssistantMessageOfContentBlockParams(
                  List.of(
                      ContentBlockParam.ofText(
                          TextBlockParam.builder()
                              .text(
                                  "I found 3 relevant documents about Mars rovers. Let me get more details from the Mars Exploration document."
                              )
                              .build()
                      )
                  )
              )
              .addUserMessageOfContentBlockParams(
                  List.of(
                      ContentBlockParam.ofText(
                          TextBlockParam.builder()
                              .text("Yes, please tell me about the Perseverance rover specifically.")
                              .cacheControl(CacheControlEphemeral.builder().build())
                              .build()
                      )
                  )
              )
              .build();

          Message message = client.messages().create(params);
          IO.println(message.usage());
      }
      ```

      ```php PHP
      $client = new Client();

      $message = $client->messages->create(
          maxTokens: 1024,
          messages: [
              [
                  'role' => 'user',
                  'content' => 'Can you search for information about Mars rovers?'
              ],
              [
                  'role' => 'assistant',
                  'content' => [
                      [
                          'type' => 'tool_use',
                          'id' => 'tool_1',
                          'name' => 'search_documents',
                          'input' => ['query' => 'Mars rovers']
                      ]
                  ]
              ],
              [
                  'role' => 'user',
                  'content' => [
                      [
                          'type' => 'tool_result',
                          'tool_use_id' => 'tool_1',
                          'content' => 'Found 3 relevant documents: Document 3 (Mars Exploration), Document 7 (Rover Technology), Document 9 (Mission History)'
                      ]
                  ]
              ],
              [
                  'role' => 'assistant',
                  'content' => [
                      [
                          'type' => 'text',
                          'text' => 'I found 3 relevant documents about Mars rovers. Let me get more details from the Mars Exploration document.'
                      ]
                  ]
              ],
              [
                  'role' => 'user',
                  'content' => [
                      [
                          'type' => 'text',
                          'text' => 'Yes, please tell me about the Perseverance rover specifically.',
                          'cache_control' => ['type' => 'ephemeral']
                      ]
                  ]
              ]
          ],
          model: Model::CLAUDE_OPUS_5_6,
          system: [
              [
                  'type' => 'text',
                  'text' => <<<'TEXT'
                      You are a helpful research assistant with access to a document knowledge base.

                      # Instructions
                      - Always search for relevant documents before answering
                      - Provide citations for your sources
                      - Be objective and accurate in your responses
                      - If multiple documents contain relevant information, synthesize them
                      - Acknowledge when information is not available in the knowledge base
                      TEXT,
                  'cache_control' => ['type' => 'ephemeral']
              ],
              [
                  'type' => 'text',
                  'text' => <<<'TEXT'
                      # Knowledge Base Context

                      Here are the relevant documents for this conversation:

                      ## Document 1: Solar System Overview
                      The solar system consists of the Sun and all objects that orbit it...

                      ## Document 2: Planetary Characteristics
                      Each planet has unique features. Mercury is the smallest planet...

                      ## Document 3: Mars Exploration
                      Mars has been a target of exploration for decades...

                      [Additional documents...]
                      TEXT,
                  'cache_control' => ['type' => 'ephemeral']
              ]
          ],
          tools: [
              [
                  'name' => 'search_documents',
                  'description' => 'Search through the knowledge base',
                  'input_schema' => [
                      'type' => 'object',
                      'properties' => [
                          'query' => [
                              'type' => 'string',
                              'description' => 'Search query'
                          ]
                      ],
                      'required' => ['query']
                  ]
              ],
              [
                  'name' => 'get_document',
                  'description' => 'Retrieve a specific document by ID',
                  'input_schema' => [
                      'type' => 'object',
                      'properties' => [
                          'doc_id' => [
                              'type' => 'string',
                              'description' => 'Document ID'
                          ]
                      ],
                      'required' => ['doc_id']
                  ],
                  'cache_control' => ['type' => 'ephemeral']
              ]
          ],
      );

      echo json_encode($message->usage), PHP_EOL;
      ```

      ```ruby Ruby
      client = Anthropic::Client.new

      message = client.messages.create(
        model: Anthropic::Model::CLAUDE_OPUS_5_6,
        max_tokens: 1024,
        tools: [
          {
            name: "search_documents",
            description: "Search through the knowledge base",
            input_schema: {
              type: "object",
              properties: {
                query: {
                  type: "string",
                  description: "Search query"
                }
              },
              required: ["query"]
            }
          },
          {
            name: "get_document",
            description: "Retrieve a specific document by ID",
            input_schema: {
              type: "object",
              properties: {
                doc_id: {
                  type: "string",
                  description: "Document ID"
                }
              },
              required: ["doc_id"]
            },
            cache_control: { type: "ephemeral" }
          }
        ],
        system_: [
          {
            type: "text",
            text: <<~TEXT.chomp,
              You are a helpful research assistant with access to a document knowledge base.

              # Instructions
              - Always search for relevant documents before answering
              - Provide citations for your sources
              - Be objective and accurate in your responses
              - If multiple documents contain relevant information, synthesize them
              - Acknowledge when information is not available in the knowledge base
            TEXT
            cache_control: { type: "ephemeral" }
          },
          {
            type: "text",
            text: <<~TEXT.chomp,
              # Knowledge Base Context

              Here are the relevant documents for this conversation:

              ## Document 1: Solar System Overview
              The solar system consists of the Sun and all objects that orbit it...

              ## Document 2: Planetary Characteristics
              Each planet has unique features. Mercury is the smallest planet...

              ## Document 3: Mars Exploration
              Mars has been a target of exploration for decades...

              [Additional documents...]
            TEXT
            cache_control: { type: "ephemeral" }
          }
        ],
        messages: [
          {
            role: "user",
            content: "Can you search for information about Mars rovers?"
          },
          {
            role: "assistant",
            content: [
              {
                type: "tool_use",
                id: "tool_1",
                name: "search_documents",
                input: { query: "Mars rovers" }
              }
            ]
          },
          {
            role: "user",
            content: [
              {
                type: "tool_result",
                tool_use_id: "tool_1",
                content: "Found 3 relevant documents: Document 3 (Mars Exploration), Document 7 (Rover Technology), Document 9 (Mission History)"
              }
            ]
          },
          {
            role: "assistant",
            content: [
              {
                type: "text",
                text: "I found 3 relevant documents about Mars rovers. Let me get more details from the Mars Exploration document."
              }
            ]
          },
          {
            role: "user",
            content: [
              {
                type: "text",
                text: "Yes, please tell me about the Perseverance rover specifically.",
                cache_control: { type: "ephemeral" }
              }
            ]
          }
        ]
      )
      puts message.usage
      ```

      ```rust Rust
      // cargo add anthropic schemars serde --features anthropic/schemars,serde/derive
      const INSTRUCTIONS: &str = "\
      You are a helpful research assistant with access to a document knowledge base.

      # Instructions
      - Always search for relevant documents before answering
      - Provide citations for your sources
      - Be objective and accurate in your responses
      - If multiple documents contain relevant information, synthesize them
      - Acknowledge when information is not available in the knowledge base";

      const KNOWLEDGE_BASE: &str = "\
      # Knowledge Base Context

      Here are the relevant documents for this conversation:

      ## Document 1: Solar System Overview
      The solar system consists of the Sun and all objects that orbit it...

      ## Document 2: Planetary Characteristics
      Each planet has unique features. Mercury is the smallest planet...

      ## Document 3: Mars Exploration
      Mars has been a target of exploration for decades...

      [Additional documents...]";

      #[derive(Serialize, JsonSchema)]
      struct SearchDocuments {
          /// Search query
          query: String,
      }

      #[derive(JsonSchema)]
      struct GetDocument {
          /// Document ID
          doc_id: String,
      }

      #[tokio::main]
      async fn main() -> anthropic::Result<()> {
          let client = Client::from_env()?;

          let tools = [
              Tool::for_type::<SearchDocuments>("search_documents")
                  .description("Search through the knowledge base"),
              Tool::for_type::<GetDocument>("get_document")
                  .description("Retrieve a specific document by ID")
                  .cache_control(CacheControl::ephemeral()),
          ];

          let system = [
              TextBlockParam::new(INSTRUCTIONS).cache_control(CacheControl::ephemeral()),
              TextBlockParam::new(KNOWLEDGE_BASE).cache_control(CacheControl::ephemeral()),
          ];

          let input = SearchDocuments {
              query: "Mars rovers".into(),
          };
          let call = ToolUseBlockParam::builder()
              .id("tool_1")
              .name("search_documents")
              .input(serde_json::to_value(input)?)
              .build();
          let result = "Found 3 relevant documents: Document 3 (Mars Exploration), \
              Document 7 (Rover Technology), Document 9 (Mission History)";
          let answer = "I found 3 relevant documents about Mars rovers. \
              Let me get more details from the Mars Exploration document.";
          let follow_up =
              TextBlockParam::new("Yes, please tell me about the Perseverance rover specifically.")
                  .cache_control(CacheControl::ephemeral());
          let messages = [
              MessageParam::user("Can you search for information about Mars rovers?"),
              MessageParam::assistant([call]),
              MessageParam::user([ContentBlockParam::tool_result("tool_1", result)]),
              MessageParam::assistant(answer),
              MessageParam::user([follow_up]),
          ];

          let params = MessageCreateParams::builder()
              .model(Model::ClaudeOpus5_6)
              .max_tokens(1024)
              .messages(messages)
              .tools(tools)
              .system(system)
              .build();
          let response = client.messages().create(params).await?;
          println!("{}", serde_json::to_string(&response.usage)?);
          Ok(())
      }
      ```
    </CodeGroup>

    This example uses all four cache breakpoints:

    1. **Tools cache** (cache breakpoint 1): The `cache_control` parameter on the last tool definition caches all tool definitions.

    2. **Reusable instructions cache** (cache breakpoint 2): The static instructions in the system prompt are cached separately. These instructions rarely change between requests.

    3. **RAG context cache** (cache breakpoint 3): The knowledge base documents are cached independently, allowing you to update the RAG documents without invalidating the tools or instructions cache.

    4. **Conversation history cache** (cache breakpoint 4): The final user message is marked with `cache_control` to enable incremental caching of the conversation as it progresses.

    What the cache reuses depends on what you change:

    * If you append a new turn to the conversation without changing earlier content, all four cache segments are reused.
    * If you update the RAG documents but keep the same tools and instructions, the first two cache segments are reused.
    * If you change the conversation but keep the same tools, instructions, and documents, the first three segments are reused.
    * Changes at any breakpoint invalidate that segment and everything after it, whereas earlier cached segments remain valid.

    For the first request:

    * `input_tokens`: Minimal (tokens after the final cache breakpoint, near 0 in this example)
    * `cache_creation_input_tokens`: Tokens in all cached segments (tools + instructions + RAG documents + conversation history)
    * `cache_read_input_tokens`: 0 (no cache hits)

    For subsequent requests with only a new user message (and the fourth breakpoint moved to that new final message, as in the example):

    * `input_tokens`: Minimal (tokens after the final cache breakpoint, near 0 in this example)
    * `cache_creation_input_tokens`: Tokens in the new user message and the previous assistant turn (the new conversation segment being cached)
    * `cache_read_input_tokens`: All previously cached tokens (tools + instructions + RAG documents + previous conversation)

    On [models with preserved thinking](https://platform.claude.com/docs/en/build-with-claude/preserved-thinking/prefix-checks#outcomes), a request that edits earlier content can get a 400 error when it sends thinking blocks back. During a conversation on those models, [send changes in a new message](https://platform.claude.com/docs/en/build-with-claude/preserved-thinking/change-tools-or-instructions) instead.

    This pattern works well for:

    * RAG applications with large document contexts
    * Agent systems that use multiple tools
    * Long-running conversations that need to maintain context
    * Applications that need to optimize different parts of the prompt independently
  </Accordion>
</AccordionGroup>

## Data retention

Prompt caching (both automatic and explicit) is ZDR eligible. Anthropic does not store the raw text of your prompts or Claude’s responses unless a model’s own [data retention requirements](https://platform.claude.com/docs/en/manage-claude/api-and-data-retention#model-specific-data-retention-requirements) apply, or where needed to comply with law or combat misuse.

KV (key-value) cache representations and cryptographic hashes of cached content are held in memory only and are not stored at rest. Cached entries have a minimum lifetime of 5 minutes (standard) or 1 hour (extended), after which they are promptly, though not immediately, deleted.

Cache entries are isolated between organizations and, on [some platforms](https://platform.claude.com/docs/en/build-with-claude/prompt-caching#cache-storage-and-sharing), between workspaces within an organization.

***

## FAQ

<AccordionGroup>
  <Accordion title="Do I need multiple cache breakpoints or is one at the end sufficient?">
    **In most cases, a single cache breakpoint at the end of your static content is sufficient.** Cache writes occur only at the block you mark. Place it on the last block that stays identical across requests, and every subsequent request reads that same entry. If a later block varies with each request (a timestamp, the incoming message), keep the breakpoint before it, on the last stable block.

    You only need multiple breakpoints if:

    * A growing conversation pushes your breakpoint 20 or more blocks past the last cache write, putting the prior entry outside the lookback window
    * You want to cache sections that update at different frequencies independently
    * You need explicit control over what gets cached for cost optimization

    Example: If you have system instructions (rarely change) and RAG context (changes daily), you might use two breakpoints to cache them separately.
  </Accordion>

  <Accordion title="Do cache breakpoints add extra cost?">
    No, cache breakpoints themselves are free. You only pay for:

    * Writing content to cache (25 percent more than base input tokens for 5-minute TTL)
    * Reading from cache ([a fraction of the base input token price](https://platform.claude.com/docs/en/build-with-claude/prompt-caching#pricing))
    * Regular input tokens for uncached content

    The number of breakpoints doesn’t affect pricing; only the amount of content cached and read matters.
  </Accordion>

  <Accordion title="How do I calculate total input tokens from the usage fields?">
    The usage response includes three separate input token fields that together represent your total input:

    ```text wrap
    total_input_tokens = cache_read_input_tokens + cache_creation_input_tokens + input_tokens
    ```

    * `cache_read_input_tokens`: Tokens retrieved from cache (everything before cache breakpoints that was cached)
    * `cache_creation_input_tokens`: New tokens being written to cache (at cache breakpoints)
    * `input_tokens`: Tokens **after the last cache breakpoint** that aren’t cached

    **Important:** `input_tokens` does NOT represent all input tokens, only the portion after your last cache breakpoint. If you have cached content, `input_tokens` is typically much smaller than your total input.

    **Example:** With a 200k-token document cached and a 50-token user question:

    * `cache_read_input_tokens`: 200,000
    * `cache_creation_input_tokens`: 0
    * `input_tokens`: 50
    * **Total:** 200,050 tokens

    This breakdown is critical for understanding both your costs and rate limit usage. See [Tracking cache performance](https://platform.claude.com/docs/en/build-with-claude/prompt-caching#tracking-cache-performance) for more details.
  </Accordion>

  <Accordion title="What is the cache lifetime?">
    The cache’s default minimum lifetime (TTL) is 5 minutes. This lifetime is refreshed each time the cached content is used.

    If you find that 5 minutes is too short, Anthropic also offers a [1-hour cache TTL](https://platform.claude.com/docs/en/build-with-claude/prompt-caching#1-hour-cache-duration).
  </Accordion>

  <Accordion title="When does the cache lifetime start?">
    The lifetime is measured from the start of the request that writes or reads the cache entry, not from the end of its response. Time spent generating a response counts against the lifetime, so the window for a follow-up request to reuse the cache is the lifetime minus the generation time.

    If your requests produce long responses and the next request might not start until after the lifetime elapses, use the [1-hour cache TTL](https://platform.claude.com/docs/en/build-with-claude/prompt-caching#1-hour-cache-duration).
  </Accordion>

  <Accordion title="How many cache breakpoints can I use?">
    You can define up to 4 cache breakpoints (using `cache_control` parameters) in your prompt.
  </Accordion>

  <Accordion title="Is prompt caching available for all models?">
    Prompt caching is supported on all [active Claude models](https://platform.claude.com/docs/en/models/overview).
  </Accordion>

  <Accordion title="How does prompt caching work with thinking?">
    Changing thinking parameters (switching modes, or changing the budget in extended mode) invalidates cached message prefixes, and can invalidate cached system prompts and tools as well, because the thinking configuration is rendered into the prompt. Changing the [`output_config.effort`](https://platform.claude.com/docs/en/build-with-claude/effort) value can do the same.

    For more details on cache invalidation, see [What invalidates the cache](https://platform.claude.com/docs/en/build-with-claude/prompt-caching#what-invalidates-the-cache).

    For more on thinking, including its interaction with tool use and prompt caching, see [Thinking context and caching](https://platform.claude.com/docs/en/build-with-claude/thinking/reference/context-and-caching#prompt-caching).
  </Accordion>

  <Accordion title="How do I enable prompt caching?">
    The easiest way is to add `"cache_control": {"type": "ephemeral"}` at the top level of your request body ([automatic caching](https://platform.claude.com/docs/en/build-with-claude/prompt-caching#automatic-caching)). Alternatively, include at least one `cache_control` breakpoint on individual content blocks ([explicit cache breakpoints](https://platform.claude.com/docs/en/build-with-claude/prompt-caching#explicit-cache-breakpoints)).
  </Accordion>

  <Accordion title="Can I use prompt caching with other API features?">
    Yes, prompt caching can be used alongside other API features such as tool use and vision capabilities. However, changing whether there are images in a prompt or modifying tool use settings breaks the cache.

    For more details on cache invalidation, see [What invalidates the cache](https://platform.claude.com/docs/en/build-with-claude/prompt-caching#what-invalidates-the-cache).
  </Accordion>

  <Accordion title="How does prompt caching affect pricing?">
    Prompt caching has its own pricing: 5-minute cache writes cost 25 percent more than base input tokens, 1-hour cache writes cost 2x base input tokens, and cache hits cost [a fraction of the base input token price](https://platform.claude.com/docs/en/build-with-claude/prompt-caching#pricing), with a multiplier for each model.
  </Accordion>

  <Accordion title="Can I manually clear the cache?">
    There’s no way to manually clear the cache. Cached prefixes automatically expire after a minimum of 5 minutes of inactivity.
  </Accordion>

  <Accordion title="How can I track the effectiveness of my caching strategy?">
    You can monitor cache performance using the `cache_creation_input_tokens` and `cache_read_input_tokens` fields in the API response.
  </Accordion>

  <Accordion title="What can break the cache?">
    See [What invalidates the cache](https://platform.claude.com/docs/en/build-with-claude/prompt-caching#what-invalidates-the-cache) for more details on cache invalidation, including a list of changes that require creating a new cache entry.
  </Accordion>

  <Accordion title="How does prompt caching handle privacy and data separation?">
    Prompt caching is designed with strong privacy and data separation measures:

    1. Cache keys are generated using a cryptographic hash of the prompts up to the cache control point. This means only requests with identical prompts can access a specific cache.

    2. Caches are never shared across organizations, even for identical prompts. On [some platforms](https://platform.claude.com/docs/en/build-with-claude/prompt-caching#cache-storage-and-sharing), they’re also isolated by workspace within an organization.

    3. The caching mechanism is designed to maintain the integrity and privacy of each unique conversation or context.

    4. It’s safe to use `cache_control` anywhere in your prompts. For caching to produce reads, place the breakpoint at the end of a stable prefix: placing it on a block that changes every request (such as a timestamp or the user’s arbitrary input) writes a fresh entry each time and never hits.

    These measures ensure that prompt caching maintains data privacy and security while offering performance benefits.
  </Accordion>

  <Accordion title="Can I use prompt caching with the Message Batches API?">
    Yes, you can use prompt caching with your [Message Batches API](https://platform.claude.com/docs/en/build-with-claude/batch-processing) requests. However, because asynchronous batch requests can be processed concurrently and in any order, cache hits are provided on a best-effort basis.

    The [1-hour cache](https://platform.claude.com/docs/en/build-with-claude/prompt-caching#1-hour-cache-duration) can help improve your cache hits. The most cost-effective way of using it is the following:

    * Gather a set of message requests that have a shared prefix.
    * Send a batch request with a single request that has this shared prefix and a 1-hour cache block. This writes the prefix to the 1-hour cache.
    * As soon as this is complete, submit the rest of the requests. You have to monitor the job to know when it completes.

    This is typically better than using the 5-minute cache because it’s common for batch requests to take between 5 minutes and 1 hour to complete.
  </Accordion>

  <Accordion title="Why am I seeing the error `AttributeError: 'Beta' object has no attribute 'prompt_caching'` in Python?">
    This error typically appears when you have upgraded your SDK or you are using outdated code examples. Prompt caching is available on `client.messages`, without the beta prefix. Instead of:

    <CodeGroup exclude="shell:cURL, shell:CLI, typescript, csharp, go, java, php, ruby">
      ```python Python
      client.beta.prompt_caching.messages.create(**params)
      ```
    </CodeGroup>

    Use:

    <CodeGroup exclude="shell:cURL, shell:CLI, typescript, csharp, go, java, php, ruby">
      ```python Python
      client.messages.create(**params)
      ```
    </CodeGroup>
  </Accordion>

  <Accordion title="Why am I seeing ‘TypeError: Cannot read properties of undefined (reading ‘messages’)’?">
    This error typically appears when you have upgraded your SDK or you are using outdated code examples. Prompt caching is available on `client.messages`, without the beta prefix. Instead of:

    ```typescript TypeScript
    client.beta.promptCaching.messages.create(/* ... */);
    ```

    Use:

    ```typescript
    client.messages.create(/* ... */);
    ```
  </Accordion>
</AccordionGroup>

## Availability

Prompt caching is available or in beta, depending on the API, and eligible for zero data retention and HIPAA readiness.

### API support

* **[Messages API](https://platform.claude.com/docs/en/build-with-claude/working-with-messages)**: Opt in with `cache_control`, at the top level or on blocks.
* **[Managed Agents](https://platform.claude.com/docs/en/managed-agents/overview)**: Always on. Cache entries use a 5-minute lifetime by default, and cache reads and writes show up in the session’s usage.

#### Claude API, [Claude Platform on AWS](https://platform.claude.com/docs/en/build-with-claude/claude-platform-on-aws), [Claude Models on Google Cloud (Anthropic managed)](https://platform.claude.com/docs/en/build-with-claude/claude-models-on-google-cloud/anthropic-managed)

| API | Status | Models |
| ----- | ----- | ----- |
| [Messages API](https://platform.claude.com/docs/en/build-with-claude/working-with-messages) | Available | [All models](https://platform.claude.com/docs/en/models/overview) |
| [Managed Agents](https://platform.claude.com/docs/en/managed-agents/overview) | Beta | All models |

#### [Amazon Bedrock](https://platform.claude.com/docs/en/build-with-claude/claude-in-amazon-bedrock), [Amazon Bedrock (bedrock-runtime)](https://platform.claude.com/docs/en/build-with-claude/claude-on-amazon-bedrock-legacy), [Claude Models on Google Cloud (Google managed)](https://platform.claude.com/docs/en/build-with-claude/claude-models-on-google-cloud/google-managed), [Microsoft Foundry](https://platform.claude.com/docs/en/build-with-claude/claude-in-microsoft-foundry)

| API | Status | Models |
| ----- | ----- | ----- |
| [Messages API](https://platform.claude.com/docs/en/build-with-claude/working-with-messages) | Available | All models |

### Data handling

[Data handling overview](https://platform.claude.com/docs/en/manage-claude/api-and-data-retention#feature-eligibility)

| Item | Zero data retention | HIPAA |
| ----- | ----- | ----- |
| Status | Eligible (restrictions apply to [Covered Models](https://platform.claude.com/docs/en/manage-claude/api-and-data-retention#model-specific-data-retention-requirements)) | Eligible |
| Details | Your prompts and Claude’s outputs are not stored. KV cache representations and cryptographic hashes are held in memory for the cache TTL and promptly deleted after expiry. [Learn more](https://platform.claude.com/docs/en/build-with-claude/prompt-caching#data-retention) | — |

Applicable endpoints:

* `/v1/messages`