---
title: Compaction and preserved thinking
url: https://platform.claude.com/docs/en/build-with-claude/compaction-thinking-blocks
description: When thinking in turns kept after compaction, or after your own summary or cut, stays valid on models with preserved thinking, and how to check.
featureMetadata:
  status: beta
  betaHeader: compact-2026-09-04
  supportedModels:
    - claude-fable-5-2
    - claude-mythos-5-2
    - claude-fable-5-1
    - claude-mythos-5-1
    - claude-opus-5-6
    - claude-opus-5-5
    - claude-sonnet-5-6
    - claude-sonnet-5-5
    - claude-haiku-5-5
  supportedPlatforms:
    Claude API: beta
    Amazon Bedrock: beta
    Claude Platform on AWS: beta
    Claude Models on Google Cloud (Google managed): beta
    Microsoft Foundry: beta
---

Skip this page unless you send thinking blocks back to a model with [preserved thinking](https://platform.claude.com/docs/en/build-with-claude/preserved-thinking) and keep turns after the compaction block, or after your own summary or cut. Kept turns are the turns that follow the block. They’re either recent turns you left out of the compaction request, as in [Compaction that keeps recent turns](https://platform.claude.com/docs/en/build-with-claude/compaction-keep-recent-turns), or turns that arrived while the API was writing the summary, as in [Compaction in the background](https://platform.claude.com/docs/en/build-with-claude/compaction-background).

Models with preserved thinking check earlier thinking blocks against the conversation that produced them. A summary replaces part of that conversation, but the [prefix check](https://platform.claude.com/docs/en/build-with-claude/preserved-thinking/prefix-checks#prefix-check) accepts the swap when the API wrote the summary, so the thinking in kept turns can stay valid.

## Conditions for kept thinking to stay valid

The thinking blocks in kept turns stay valid while all of these hold:

* **The compaction request runs on a model with preserved thinking.** This condition covers every compaction request since a thinking block was produced, not only the latest. One way to meet it is to send every compaction request to the model the conversation uses.
* **The kept turns directly follow the summarized messages, and you send them unchanged.** Send each kept message exactly as it is in your history, and don’t send summarized messages again. Don’t skip or add a message between the last summarized message and the first kept one. The first kept message must also have a different role from the last summarized message, and it can’t be a mid-conversation `role: "system"` message. Otherwise, the API merges it into the last summarized message. One way to get the first kept message right is to compact exactly the `messages` of a request you already sent. The kept turns then start with Claude’s reply to it.
* **`system` and `tools` don’t change.** They are the same on the compaction request as on the requests that produced the kept thinking, and they stay the same on the requests that follow. The exception is a tool marked `defer_loading: true` that nothing has referenced. To change them safely, see [Change the system prompt or tools](https://platform.claude.com/docs/en/build-with-claude/compaction-thinking-blocks#change-the-system-prompt-or-tools).

If a condition doesn’t hold, the API still accepts the compaction block on later requests. What fails is the kept thinking, on the first later request that sends it. The compaction request runs the prefix check on the thinking blocks it carries, so a changed `system` or `tools`, or an edited message, can fail that request too. For what happens then, see [Set `prefix_mismatch_behavior`](https://platform.claude.com/docs/en/build-with-claude/preserved-thinking/prefix-checks#preserved-thinking-controls).

## Compact again without breaking older thinking

You can [compact again](https://platform.claude.com/docs/en/build-with-claude/compaction-on-demand#compact-again) and keep turns. The new block covers the old summary and every message that follows it in the compaction request. Any turns you leave out of that request are kept turns of the new block.

For a turn’s thinking to stay valid through two compactions, both must have run on a model with preserved thinking.

Compactions from before a thinking block was produced don’t count against it. Thinking produced after a block is in place is bound to that block, and it stays valid through later compactions that meet the conditions.

## Change the system prompt or tools

A later request can use another `system`, `tools`, or model that supports on-demand compaction, and the API still accepts the block. The change can invalidate the kept thinking.

To change `system` or `tools` without invalidating any kept thinking, compact the whole conversation first, so no turns are kept. Then change them on the next request.

To add an instruction or change the available tools without touching `system` or `tools`, append the change to `messages`, as described in [Change tools or instructions without failing the prefix check](https://platform.claude.com/docs/en/build-with-claude/preserved-thinking/change-tools-or-instructions).

The summarized turns can include mid-conversation system messages, which are `role: "system"` entries in `messages`. They’re summarized with the rest, so their text instructions and [per-message effort](https://platform.claude.com/docs/en/build-with-claude/effort-per-message) levels stop applying (see [Limits and interactions with other features](https://platform.claude.com/docs/en/build-with-claude/compaction-on-demand#how-it-fits-with-the-rest-of-the-api)). Their tool changes can carry over:

1. Send the `inline-tools-2026-09-15` beta header on the compaction request. The returned block then records the changes in a `tool_changes` field.
2. Send the block back unmodified. The API then applies the recorded changes on each request that includes the block. If the field is missing, the API accepts the block but applies nothing, so state the changes again.
3. Send the same header on every request that includes the block.

You can state an instruction, an effort level, or a tool change again. Put it in a `role: "system"` message directly after the new `user` message of your next request. The request’s `messages` then run in this order:

1. The compaction block.
2. The kept turns, if any.
3. Your `user` message.
4. The `role: "system"` message.

On later requests, leave those entries as they are, and add new turns after the system message. Don’t put the system message before or between the kept turns, where it invalidates every kept thinking block after it.

## When your code writes the summary

This section applies wherever the [prefix check runs](https://platform.claude.com/docs/en/build-with-claude/preserved-thinking/prefix-checks#enforcement), with or without on-demand compaction.

If your code writes the summary, the thinking in turns you keep after it fails the [prefix check](https://platform.claude.com/docs/en/build-with-claude/preserved-thinking/prefix-checks#prefix-check), because your summary replaced the messages that thinking came after. To keep that thinking, have the API write the summary.

The same goes for turns you keep by [pausing after compaction](https://platform.claude.com/docs/en/build-with-claude/compaction-threshold#pausing-after-compaction) at a token threshold, turns Claude produced while your code summarized in the background, and turns after a cut.

Remove those turns’ `thinking` and [`redacted_thinking`](https://platform.claude.com/docs/en/build-with-claude/thinking/reference/blocks#redacted-thinking-blocks) blocks and keep their other blocks, or send [`"drop_block"`](https://platform.claude.com/docs/en/build-with-claude/preserved-thinking/prefix-checks#preserved-thinking-controls) on every request that includes them. Either way, Claude reads those turns without that thinking, and [output tokens can increase](https://platform.claude.com/docs/en/build-with-claude/preserved-thinking/fix-bound-to-a-different-conversation#drop-block-cost).

If you send only your summary and the next instruction, as one user message, no earlier thinking is sent, and later thinking is valid.

## Check that the kept thinking held

The compaction response doesn’t say whether the kept thinking holds. The first request after the swap does. To check in your tests:

1. Have a short conversation with thinking on. Use a [model that runs the prefix check](https://platform.claude.com/docs/en/build-with-claude/preserved-thinking/prefix-checks#enforcement), and use it for every step, because a model that can’t read a thinking block drops it with no error.
2. Compact the older turns, and keep at least one turn that holds a thinking block.
3. Send the next request, with the block first, then the kept turn, then a new `user` message, and with `thinking.block_binding.prefix_mismatch_behavior` set to `"error"`.
4. Read the result. A 200 response whose `input_transformations` array is empty means no thinking block failed the prefix check or was dropped. A [400 error](https://platform.claude.com/docs/en/api/errors#thinking-block-conversation-mismatch) that says the block is bound to a different conversation means one did. The message starts with the path of the first block that failed, as [Error: The block is bound to a different conversation](https://platform.claude.com/docs/en/build-with-claude/preserved-thinking/fix-bound-to-a-different-conversation#prefix-mismatch-error) shows.

The `prefix_mismatch_behavior` setting needs the `thinking-binding-controls-2026-08-01` beta header in addition to the [`compact-2026-09-04` beta header](https://platform.claude.com/docs/en/build-with-claude/compaction-on-demand#request-a-summary).

The following program runs the four steps. It prints how many thinking blocks the kept turn holds and how many entries `input_transformations` has; no entries means the kept thinking held:

<CodeGroup exclude="shell:cURL, shell:CLI">
  <CodeGroupItem language="cURL">
    This workflow needs more logic than a single shell command. Use the Anthropic SDK to run it.
  </CodeGroupItem>

  <CodeGroupItem language="CLI">
    This workflow needs more logic than a single shell command. Use the Anthropic SDK to run it.
  </CodeGroupItem>

  ```python Python
  from anthropic.types.beta import BetaMessageParam, BetaThinkingConfigParam

  client = anthropic.Anthropic()

  # Claude Fable 5.1 is the first model that checks sent-back thinking against the conversation.
  MODEL = "claude-fable-5-1"
  BETAS = ["compact-2026-09-04", "thinking-binding-controls-2026-08-01"]
  SYSTEM = "You help plan a recipe app's release. Keep answers short."
  # With "error", a thinking block that fails the prefix check makes the request fail with a 400.
  THINKING: BetaThinkingConfigParam = {
      "type": "adaptive",
      "block_binding": {"prefix_mismatch_behavior": "error"},
  }

  # 1. Have a short conversation with thinking on.
  history: list[BetaMessageParam] = [
      {"role": "user", "content": "What are the main entities in the app's data model?"}
  ]
  first = client.beta.messages.create(
      model=MODEL,
      max_tokens=8192,
      system=SYSTEM,
      betas=BETAS,
      thinking=THINKING,
      messages=history,
  )
  history += [
      {"role": "assistant", "content": first.content},
      {
          "role": "user",
          "content": "Testing starts on Tuesday, March 3, 2026, takes 10 weekdays, and pauses on March 9 and March 16. On which date does it end?",
      },
  ]
  second = client.beta.messages.create(
      model=MODEL,
      max_tokens=8192,
      system=SYSTEM,
      betas=BETAS,
      thinking=THINKING,
      messages=history,
  )
  history.append({"role": "assistant", "content": second.content})
  thinking_blocks = sum(block.type == "thinking" for block in second.content)
  print(f"Thinking blocks in the kept turn: {thinking_blocks}")

  # 2. Summarize the first turn. The second turn stays out of the request.
  summary = client.beta.messages.create(
      model=MODEL,
      max_tokens=16000,
      system=SYSTEM,
      betas=BETAS,
      thinking=THINKING,
      messages=history[:2],
      compaction={"type": "summarize"},
  )
  if summary.stop_reason != "compaction":
      raise SystemExit(f"No summary: {summary.stop_reason}")

  # 3. Put the block in front of the kept turn and ask the next question.
  history = [
      {"role": "assistant", "content": summary.content},
      *history[2:],
      {"role": "user", "content": "Which day should the release go out?"},
  ]
  third = client.beta.messages.create(
      model=MODEL,
      max_tokens=8192,
      system=SYSTEM,
      betas=BETAS,
      thinking=THINKING,
      messages=history,
  )

  # 4. A 200 with no dropped blocks means the kept thinking held.
  print(f"Dropped thinking blocks: {len(third.input_transformations or [])}")
  ```

  ```typescript TypeScript
  const client = new Anthropic();

  // Claude Fable 5.1 is the first model that checks sent-back thinking against the conversation.
  const model: Anthropic.Model = "claude-fable-5-1";
  const betas: Anthropic.Beta.AnthropicBeta[] = [
    "compact-2026-09-04",
    "thinking-binding-controls-2026-08-01"
  ];
  const systemPrompt = "You help plan a recipe app's release. Keep answers short.";
  // With "error", a thinking block that fails the prefix check makes the request fail with a 400.
  const thinking: Anthropic.Beta.Messages.BetaThinkingConfigParam = {
    type: "adaptive",
    block_binding: { prefix_mismatch_behavior: "error" }
  };

  // 1. Have a short conversation with thinking on.
  let history: Anthropic.Beta.Messages.BetaMessageParam[] = [
    { role: "user", content: "What are the main entities in the app's data model?" }
  ];
  const first = await client.beta.messages.create({
    model,
    max_tokens: 8192,
    system: systemPrompt,
    betas,
    thinking,
    messages: history
  });
  history.push(
    { role: "assistant", content: first.content },
    {
      role: "user",
      content:
        "Testing starts on Tuesday, March 3, 2026, takes 10 weekdays, and pauses on March 9 and March 16. On which date does it end?"
    }
  );
  const second = await client.beta.messages.create({
    model,
    max_tokens: 8192,
    system: systemPrompt,
    betas,
    thinking,
    messages: history
  });
  history.push({ role: "assistant", content: second.content });
  const thinkingBlocks = second.content.filter((block) => block.type === "thinking").length;
  console.log(`Thinking blocks in the kept turn: ${thinkingBlocks}`);

  // 2. Summarize the first turn. The second turn stays out of the request.
  const summary = await client.beta.messages.create({
    model,
    max_tokens: 16000,
    system: systemPrompt,
    betas,
    thinking,
    messages: history.slice(0, 2),
    compaction: { type: "summarize" }
  });
  if (summary.stop_reason !== "compaction") {
    throw new Error(`No summary: ${summary.stop_reason}`);
  }

  // 3. Put the block in front of the kept turn and ask the next question.
  history = [
    { role: "assistant", content: summary.content },
    ...history.slice(2),
    { role: "user", content: "Which day should the release go out?" }
  ];
  const third = await client.beta.messages.create({
    model,
    max_tokens: 8192,
    system: systemPrompt,
    betas,
    thinking,
    messages: history
  });

  // 4. A 200 with no dropped blocks means the kept thinking held.
  console.log(`Dropped thinking blocks: ${third.input_transformations?.length ?? 0}`);
  ```

  ```csharp C#
  using Anthropic.Models.Beta;
  using Anthropic.Models.Beta.Messages;
  using Model = Anthropic.Models.Messages.Model;

  AnthropicClient client = new();

  // Claude Fable 5.1 is the first model that checks sent-back thinking against the conversation.
  const Model ModelId = Model.ClaudeFable5_1;
  AnthropicBeta[] betas = [AnthropicBeta.Compact2026_09_04, AnthropicBeta.ThinkingBindingControls2026_08_01];
  const string SystemPrompt = "You help plan a recipe app's release. Keep answers short.";
  // With "error", a thinking block that fails the prefix check makes the request fail with a 400.
  BetaThinkingConfigAdaptive thinking = new()
  {
      BlockBinding = new() { PrefixMismatchBehavior = BetaThinkingPrefixMismatchBehavior.Error },
  };

  // 1. Have a short conversation with thinking on.
  List<BetaMessageParam> history =
  [
      new BetaUserMessageParam { Content = "What are the main entities in the app's data model?" },
  ];
  var first = await client.Beta.Messages.Create(new MessageCreateParams
  {
      Model = ModelId,
      MaxTokens = 8192,
      System = SystemPrompt,
      Betas = [.. betas],
      Thinking = thinking,
      Messages = history,
  });
  history.AddRange(
  [
      new BetaAssistantMessageParam
      {
          Content = first.Content.Select(block => new BetaContentBlockParam(block.Json)).ToList(),
      },
      new BetaUserMessageParam
      {
          Content = "Testing starts on Tuesday, March 3, 2026, takes 10 weekdays, and pauses on March 9 and March 16. On which date does it end?",
      },
  ]);
  var second = await client.Beta.Messages.Create(new MessageCreateParams
  {
      Model = ModelId,
      MaxTokens = 8192,
      System = SystemPrompt,
      Betas = [.. betas],
      Thinking = thinking,
      Messages = history,
  });
  history.Add(new BetaAssistantMessageParam
  {
      Content = second.Content.Select(block => new BetaContentBlockParam(block.Json)).ToList(),
  });
  var thinkingBlocks = second.Content.Count(block => block.TryPickThinking(out _));
  Console.WriteLine($"Thinking blocks in the kept turn: {thinkingBlocks}");

  // 2. Summarize the first turn. The second turn stays out of the request.
  var summary = await client.Beta.Messages.Create(new MessageCreateParams
  {
      Model = ModelId,
      MaxTokens = 16000,
      System = SystemPrompt,
      Betas = [.. betas],
      Thinking = thinking,
      Messages = history[..2],
      Compaction = new BetaCompactionConfig(), // type defaults to "summarize"
  });
  if (summary.StopReason != BetaStopReason.Compaction)
  {
      throw new InvalidOperationException($"No summary: {summary.StopReason?.Raw()}");
  }

  // 3. Put the block in front of the kept turn and ask the next question.
  history =
  [
      new BetaAssistantMessageParam
      {
          Content = summary.Content.Select(block => new BetaContentBlockParam(block.Json)).ToList(),
      },
      .. history[2..],
      new BetaUserMessageParam { Content = "Which day should the release go out?" },
  ];
  var third = await client.Beta.Messages.Create(new MessageCreateParams
  {
      Model = ModelId,
      MaxTokens = 8192,
      System = SystemPrompt,
      Betas = [.. betas],
      Thinking = thinking,
      Messages = history,
  });

  // 4. A 200 with no dropped blocks means the kept thinking held.
  Console.WriteLine($"Dropped thinking blocks: {third.InputTransformations?.Count ?? 0}");
  ```

  ```go Go
  ctx := context.Background()
  client := anthropic.NewClient()

  // Claude Fable 5.1 is the first model that checks sent-back thinking against the conversation.
  const model = anthropic.ModelClaudeFable5_1
  betas := []anthropic.AnthropicBeta{
  	anthropic.AnthropicBetaCompact2026_09_04,
  	anthropic.AnthropicBetaThinkingBindingControls2026_08_01,
  }
  system := []anthropic.BetaTextBlockParam{{Text: "You help plan a recipe app's release. Keep answers short."}}
  // With "error", a thinking block that fails the prefix check makes the request fail with a 400.
  thinking := anthropic.BetaThinkingConfigParamUnion{
  	OfAdaptive: &anthropic.BetaThinkingConfigAdaptiveParam{
  		BlockBinding: anthropic.BetaThinkingBlockBindingParam{
  			PrefixMismatchBehavior: anthropic.BetaThinkingPrefixMismatchBehaviorError,
  		},
  	},
  }

  // 1. Have a short conversation with thinking on.
  history := []anthropic.BetaMessageParam{
  	anthropic.NewBetaUserMessage(anthropic.NewBetaTextBlock("What are the main entities in the app's data model?")),
  }
  first, err := client.Beta.Messages.New(ctx, anthropic.BetaMessageNewParams{
  	Model:     model,
  	MaxTokens: 8192,
  	System:    system,
  	Betas:     betas,
  	Thinking:  thinking,
  	Messages:  history,
  })
  if err != nil {
  	log.Fatal(err)
  }
  history = append(history,
  	first.ToParam(),
  	anthropic.NewBetaUserMessage(anthropic.NewBetaTextBlock("Testing starts on Tuesday, March 3, 2026, takes 10 weekdays, and pauses on March 9 and March 16. On which date does it end?")),
  )
  second, err := client.Beta.Messages.New(ctx, anthropic.BetaMessageNewParams{
  	Model:     model,
  	MaxTokens: 8192,
  	System:    system,
  	Betas:     betas,
  	Thinking:  thinking,
  	Messages:  history,
  })
  if err != nil {
  	log.Fatal(err)
  }
  history = append(history, second.ToParam())
  thinkingBlocks := 0
  for _, block := range second.Content {
  	if _, ok := block.AsAny().(anthropic.BetaThinkingBlock); ok {
  		thinkingBlocks++
  	}
  }
  fmt.Printf("Thinking blocks in the kept turn: %d\n", thinkingBlocks)

  // 2. Summarize the first turn. The second turn stays out of the request.
  summary, err := client.Beta.Messages.New(ctx, anthropic.BetaMessageNewParams{
  	Model:     model,
  	MaxTokens: 16000,
  	System:    system,
  	Betas:     betas,
  	Thinking:  thinking,
  	Messages:  history[:2],
  	Compaction: anthropic.BetaCompactionConfigUnionParam{
  		OfSummarize: &anthropic.BetaSummarizeCompactionParam{},
  	},
  })
  if err != nil {
  	log.Fatal(err)
  }
  if summary.StopReason != anthropic.BetaStopReasonCompaction {
  	log.Fatalf("No summary: %s", summary.StopReason)
  }

  // 3. Put the block in front of the kept turn and ask the next question.
  history = slices.Concat(
  	[]anthropic.BetaMessageParam{summary.ToParam()},
  	history[2:],
  	[]anthropic.BetaMessageParam{anthropic.NewBetaUserMessage(anthropic.NewBetaTextBlock("Which day should the release go out?"))},
  )
  third, err := client.Beta.Messages.New(ctx, anthropic.BetaMessageNewParams{
  	Model:     model,
  	MaxTokens: 8192,
  	System:    system,
  	Betas:     betas,
  	Thinking:  thinking,
  	Messages:  history,
  })
  if err != nil {
  	log.Fatal(err)
  }

  // 4. A 200 with no dropped blocks means the kept thinking held.
  fmt.Printf("Dropped thinking blocks: %d\n", len(third.InputTransformations))
  ```

  ```java Java
  import com.anthropic.models.beta.AnthropicBeta;
  import com.anthropic.models.beta.messages.BetaCompactionConfig;
  import com.anthropic.models.beta.messages.BetaContentBlock;
  import com.anthropic.models.beta.messages.BetaMessageParam;
  import com.anthropic.models.beta.messages.BetaStopReason;
  import com.anthropic.models.beta.messages.BetaThinkingBlockBinding;
  import com.anthropic.models.beta.messages.BetaThinkingConfigAdaptive;
  import com.anthropic.models.beta.messages.BetaThinkingPrefixMismatchBehavior;
  import com.anthropic.models.beta.messages.MessageCreateParams;

  // Claude Fable 5.1 is the first model that checks sent-back thinking against the conversation.
  static final Model MODEL = Model.CLAUDE_FABLE_5_1;
  static final List<AnthropicBeta> BETAS = List.of(
      AnthropicBeta.COMPACT_2026_09_04,
      AnthropicBeta.THINKING_BINDING_CONTROLS_2026_08_01
  );
  static final String SYSTEM = "You help plan a recipe app's release. Keep answers short.";
  // With "error", a thinking block that fails the prefix check makes the request fail with a 400.
  static final BetaThinkingConfigAdaptive THINKING = BetaThinkingConfigAdaptive.builder()
      .blockBinding(BetaThinkingBlockBinding.builder()
          .prefixMismatchBehavior(BetaThinkingPrefixMismatchBehavior.ERROR)
          .build())
      .build();

  void main() {
      var client = AnthropicOkHttpClient.fromEnv();

      // 1. Have a short conversation with thinking on.
      var history = new ArrayList<BetaMessageParam>();
      history.add(BetaMessageParam.ofUser("What are the main entities in the app's data model?"));
      var firstParams = MessageCreateParams.builder()
          .model(MODEL)
          .maxTokens(8192)
          .system(SYSTEM)
          .betas(BETAS)
          .thinking(THINKING)
          .messages(history)
          .build();
      var first = client.beta().messages().create(firstParams);
      history.add(first.toParam());
      history.add(BetaMessageParam.ofUser(
          "Testing starts on Tuesday, March 3, 2026, takes 10 weekdays, and pauses on March 9 and March 16. On which date does it end?"));
      var secondParams = MessageCreateParams.builder()
          .model(MODEL)
          .maxTokens(8192)
          .system(SYSTEM)
          .betas(BETAS)
          .thinking(THINKING)
          .messages(history)
          .build();
      var second = client.beta().messages().create(secondParams);
      history.add(second.toParam());
      long thinkingBlocks = second.content().stream().filter(BetaContentBlock::isThinking).count();
      IO.println("Thinking blocks in the kept turn: " + thinkingBlocks);

      // 2. Summarize the first turn. The second turn stays out of the request.
      var firstTurn = history.subList(0, 2);
      var summaryParams = MessageCreateParams.builder()
          .model(MODEL)
          .maxTokens(16000)
          .system(SYSTEM)
          .betas(BETAS)
          .thinking(THINKING)
          .messages(firstTurn)
          .compaction(BetaCompactionConfig.builder().build()) // type defaults to "summarize"
          .build();
      var summary = client.beta().messages().create(summaryParams);
      if (!summary.stopReason().map(BetaStopReason.COMPACTION::equals).orElse(false)) {
          throw new IllegalStateException("No summary: " + summary.stopReason().orElseThrow());
      }

      // 3. Put the block in front of the kept turn and ask the next question.
      firstTurn.clear();
      history.addFirst(summary.toParam());
      history.add(BetaMessageParam.ofUser("Which day should the release go out?"));
      var thirdParams = MessageCreateParams.builder()
          .model(MODEL)
          .maxTokens(8192)
          .system(SYSTEM)
          .betas(BETAS)
          .thinking(THINKING)
          .messages(history)
          .build();
      var third = client.beta().messages().create(thirdParams);

      // 4. A 200 with no dropped blocks means the kept thinking held.
      IO.println("Dropped thinking blocks: " + third.inputTransformations().map(List::size).orElse(0));
  }
  ```

  ```php PHP
  use Anthropic\Beta\AnthropicBeta;
  use Anthropic\Beta\Messages\BetaCompactionConfig;
  use Anthropic\Beta\Messages\BetaMessageParam;
  use Anthropic\Beta\Messages\BetaMessageParam\Role;
  use Anthropic\Beta\Messages\BetaStopReason;
  use Anthropic\Beta\Messages\BetaThinkingBlock;
  use Anthropic\Beta\Messages\BetaThinkingBlockBinding;
  use Anthropic\Beta\Messages\BetaThinkingConfigAdaptive;
  use Anthropic\Beta\Messages\BetaThinkingPrefixMismatchBehavior;

  $client = new Client();

  // Claude Fable 5.1 is the first model that checks sent-back thinking against the conversation.
  const MODEL = Model::CLAUDE_FABLE_5_1;
  const BETAS = [AnthropicBeta::COMPACT_2026_09_04, AnthropicBeta::THINKING_BINDING_CONTROLS_2026_08_01];
  const SYSTEM = "You help plan a recipe app's release. Keep answers short.";
  // With "error", a thinking block that fails the prefix check makes the request fail with a 400.
  $thinking = BetaThinkingConfigAdaptive::with(
      blockBinding: BetaThinkingBlockBinding::with(
          prefixMismatchBehavior: BetaThinkingPrefixMismatchBehavior::ERROR,
      ),
  );

  // 1. Have a short conversation with thinking on.
  $history = [
      BetaMessageParam::with(role: Role::USER, content: "What are the main entities in the app's data model?"),
  ];
  $first = $client->beta->messages->create(
      model: MODEL,
      maxTokens: 8192,
      system: SYSTEM,
      betas: BETAS,
      thinking: $thinking,
      messages: $history,
  );
  $history[] = BetaMessageParam::with(role: Role::ASSISTANT, content: $first->content);
  $history[] = BetaMessageParam::with(
      role: Role::USER,
      content: 'Testing starts on Tuesday, March 3, 2026, takes 10 weekdays, and pauses on March 9 and March 16. On which date does it end?',
  );
  $second = $client->beta->messages->create(
      model: MODEL,
      maxTokens: 8192,
      system: SYSTEM,
      betas: BETAS,
      thinking: $thinking,
      messages: $history,
  );
  $history[] = BetaMessageParam::with(role: Role::ASSISTANT, content: $second->content);
  $thinkingBlocks = count(array_filter($second->content, fn ($block) => $block instanceof BetaThinkingBlock));
  printf("Thinking blocks in the kept turn: %d\n", $thinkingBlocks);

  // 2. Summarize the first turn. The second turn stays out of the request.
  $summary = $client->beta->messages->create(
      model: MODEL,
      maxTokens: 16000,
      system: SYSTEM,
      betas: BETAS,
      thinking: $thinking,
      messages: array_slice($history, 0, 2),
      compaction: new BetaCompactionConfig(), // type defaults to 'summarize'
  );
  if ($summary->stopReason !== BetaStopReason::COMPACTION->value) {
      throw new \RuntimeException("No summary: {$summary->stopReason}");
  }

  // 3. Put the block in front of the kept turn and ask the next question.
  $history = [
      BetaMessageParam::with(role: Role::ASSISTANT, content: $summary->content),
      ...array_slice($history, 2),
      BetaMessageParam::with(role: Role::USER, content: 'Which day should the release go out?'),
  ];
  $third = $client->beta->messages->create(
      model: MODEL,
      maxTokens: 8192,
      system: SYSTEM,
      betas: BETAS,
      thinking: $thinking,
      messages: $history,
  );

  // 4. A 200 with no dropped blocks means the kept thinking held.
  printf("Dropped thinking blocks: %d\n", count($third->inputTransformations ?? []));
  ```

  ```ruby Ruby
  client = Anthropic::Client.new

  # Claude Fable 5.1 is the first model that checks sent-back thinking against the conversation.
  MODEL = Anthropic::Model::CLAUDE_FABLE_5_1
  BETAS = [
    Anthropic::AnthropicBeta::COMPACT_2026_09_04,
    Anthropic::AnthropicBeta::THINKING_BINDING_CONTROLS_2026_08_01
  ]
  SYSTEM = "You help plan a recipe app's release. Keep answers short."
  # With "error", a thinking block that fails the prefix check makes the request fail with a 400.
  THINKING = Anthropic::Beta::BetaThinkingConfigAdaptive.new(
    block_binding: Anthropic::Beta::BetaThinkingBlockBinding.new(
      prefix_mismatch_behavior: Anthropic::Beta::BetaThinkingPrefixMismatchBehavior::ERROR
    )
  )

  # 1. Have a short conversation with thinking on.
  history = [{ role: "user", content: "What are the main entities in the app's data model?" }]
  first = client.beta.messages.create(
    model: MODEL,
    max_tokens: 8192,
    system_: SYSTEM,
    betas: BETAS,
    thinking: THINKING,
    messages: history
  )
  history += [
    { role: "assistant", content: first.content },
    {
      role: "user",
      content: "Testing starts on Tuesday, March 3, 2026, takes 10 weekdays, and pauses on March 9 and March 16. On which date does it end?"
    }
  ]
  second = client.beta.messages.create(
    model: MODEL,
    max_tokens: 8192,
    system_: SYSTEM,
    betas: BETAS,
    thinking: THINKING,
    messages: history
  )
  history << { role: "assistant", content: second.content }
  thinking_blocks = second.content.count { it.is_a?(Anthropic::Beta::BetaThinkingBlock) }
  puts "Thinking blocks in the kept turn: #{thinking_blocks}"

  # 2. Summarize the first turn. The second turn stays out of the request.
  summary = client.beta.messages.create(
    model: MODEL,
    max_tokens: 16000,
    system_: SYSTEM,
    betas: BETAS,
    thinking: THINKING,
    messages: history.first(2),
    compaction: { type: "summarize" }
  )
  abort "No summary: #{summary.stop_reason}" unless summary.stop_reason == :compaction

  # 3. Put the block in front of the kept turn and ask the next question.
  history = [
    { role: "assistant", content: summary.content },
    *history.drop(2),
    { role: "user", content: "Which day should the release go out?" }
  ]
  third = client.beta.messages.create(
    model: MODEL,
    max_tokens: 8192,
    system_: SYSTEM,
    betas: BETAS,
    thinking: THINKING,
    messages: history
  )

  # 4. A 200 with no dropped blocks means the kept thinking held.
  puts "Dropped thinking blocks: #{(third.input_transformations || []).length}"
  ```

  ```rust Rust
  use anthropic::{
      Client,
      types::{
          beta::{
              AnthropicBeta,
              messages::{
                  BetaCompactionConfig, BetaContentBlock, BetaMessageParam, BetaStopReason,
                  BetaThinkingBlockBinding, BetaThinkingConfigAdaptive,
                  BetaThinkingPrefixMismatchBehavior, MessageCreateParams,
              },
          },
          messages::Model,
      },
  };
  use anyhow::{Context, ensure};

  #[tokio::main]
  async fn main() -> anyhow::Result<()> {
      let client = Client::from_env()?;

      // With Error, a thinking block that fails the prefix check makes the request fail with a 400.
      let binding = BetaThinkingBlockBinding::new()
          .prefix_mismatch_behavior(BetaThinkingPrefixMismatchBehavior::Error);
      // Claude Fable 5.1 is the first model that checks sent-back thinking against the conversation.
      let mut params = MessageCreateParams::builder()
          .model(Model::ClaudeFable5_1)
          .max_tokens(8192)
          .messages([])
          .system("You help plan a recipe app's release. Keep answers short.")
          .add_beta(AnthropicBeta::Compact2026_09_04)
          .add_beta(AnthropicBeta::ThinkingBindingControls2026_08_01)
          .thinking(BetaThinkingConfigAdaptive::new().block_binding(binding))
          .build();

      // 1. Have a short conversation with thinking on.
      let question = BetaMessageParam::user("What are the main entities in the app's data model?");
      params = params.add_message(question);
      let first = client.beta().messages().create(&params).await?;
      let question = BetaMessageParam::user(
          "Testing starts on Tuesday, March 3, 2026, takes 10 weekdays, and pauses on March 9 and \
           March 16. On which date does it end?",
      );
      params = params.add_message(first).add_message(question);
      let second = client.beta().messages().create(&params).await?;
      let thinking_blocks = second
          .content
          .iter()
          .filter(|block| matches!(block, BetaContentBlock::Thinking(_)))
          .count();
      println!("Thinking blocks in the kept turn: {thinking_blocks}");
      params = params.add_message(second);

      // 2. Summarize the first turn. The second turn stays out of the request.
      let summary_params = params
          .clone()
          .max_tokens(16_000)
          .messages(params.messages[..2].to_vec())
          .compaction(BetaCompactionConfig::summarize());
      let summary = client.beta().messages().create(summary_params).await?;
      let reason = summary.stop_reason.as_ref().context("No stop reason")?;
      ensure!(
          *reason == BetaStopReason::Compaction,
          "No summary: {reason}"
      );

      // 3. Put the block in front of the kept turn and ask the next question.
      params.messages.splice(..2, [summary.into()]);
      let question = BetaMessageParam::user("Which day should the release go out?");
      params = params.add_message(question);
      let third = client.beta().messages().create(params).await?;

      // 4. A 200 with no dropped blocks means the kept thinking held.
      let dropped = third.input_transformations.unwrap_or_default();
      println!("Dropped thinking blocks: {}", dropped.len());
      Ok(())
  }
  ```
</CodeGroup>

```text Output wrap
Thinking blocks in the kept turn: 1
Dropped thinking blocks: 0
```

In production, you can set `prefix_mismatch_behavior` (java, php: `prefixMismatchBehavior`; csharp, go: `PrefixMismatchBehavior`) to `"drop_block"` so that requests succeed when a condition doesn’t hold. The response lists each dropped block in `input_transformations` (java, php: `inputTransformations`; csharp, go: `InputTransformations`) with `reason: "prefix_binding_mismatch"`. An entry whose `path` falls in a kept turn means a condition didn’t hold for that turn’s thinking. For how to alert on those entries, see [Watch production, and find reasoning lost with no error](https://platform.claude.com/docs/en/build-with-claude/preserved-thinking/fix-bound-to-a-different-conversation#monitor).

On Claude Sonnet 5.5 and Claude Haiku 5.5, `block_binding` (java, php: `blockBinding`; csharp, go: `BlockBinding`) works only with `thinking: {"type": "adaptive"}`. With any other thinking setting on those models, make sure every condition holds, or remove the `thinking` and `redacted_thinking` blocks from the kept turns.

## Availability

Compaction and preserved thinking are in beta on select models.

### API support

#### Claude API, [Claude Models on Google Cloud (Google managed)](https://platform.claude.com/docs/en/build-with-claude/claude-models-on-google-cloud/google-managed), [Microsoft Foundry (hosted on Anthropic)](https://platform.claude.com/docs/en/build-with-claude/claude-in-microsoft-foundry)

| API | Status | Models |
| ----- | ----- | ----- |
| [Messages API](https://platform.claude.com/docs/en/build-with-claude/working-with-messages) | Beta | [Claude Fable 5.2](https://platform.claude.com/docs/en/models/fable-5-2/overview), [Claude Mythos 5.2](https://platform.claude.com/docs/en/models/mythos-5-2/overview), [Claude Fable 5.1](https://platform.claude.com/docs/en/models/fable-5-1/overview), [Claude Mythos 5.1](https://platform.claude.com/docs/en/models/mythos-5-1/overview), [Claude Opus 5.6](https://platform.claude.com/docs/en/models/opus-5-6/overview), [Claude Opus 5.5](https://platform.claude.com/docs/en/models/opus-5-5/overview), [Claude Sonnet 5.6](https://platform.claude.com/docs/en/models/sonnet-5-6/overview), [Claude Sonnet 5.5](https://platform.claude.com/docs/en/models/sonnet-5-5/overview), [Claude Haiku 5.5](https://platform.claude.com/docs/en/models/haiku-5-5/overview) |

#### [Amazon Bedrock](https://platform.claude.com/docs/en/build-with-claude/claude-in-amazon-bedrock)

| API | Status | Models |
| ----- | ----- | ----- |
| [Messages API](https://platform.claude.com/docs/en/build-with-claude/working-with-messages) | Beta | Claude Fable 5.1, Claude Opus 5.5, Claude Sonnet 5.5, Claude Haiku 5.5 |

#### [Claude Platform on AWS](https://platform.claude.com/docs/en/build-with-claude/claude-platform-on-aws)

| API | Status | Models |
| ----- | ----- | ----- |
| [Messages API](https://platform.claude.com/docs/en/build-with-claude/working-with-messages) | Beta | Claude Fable 5.2, Claude Fable 5.1, Claude Opus 5.6, Claude Opus 5.5, Claude Sonnet 5.6, Claude Sonnet 5.5, Claude Haiku 5.5 |

#### [Microsoft Foundry (hosted on Azure)](https://platform.claude.com/docs/en/build-with-claude/claude-in-microsoft-foundry)

| API | Status | Models |
| ----- | ----- | ----- |
| [Messages API](https://platform.claude.com/docs/en/build-with-claude/working-with-messages) | Beta | Claude Opus 5.5, Claude Sonnet 5.6, Claude Sonnet 5.5, Claude Haiku 5.5 |

### Required beta headers

[Beta headers overview](https://platform.claude.com/docs/en/api/beta-headers)

Beta headers allow you to access experimental features and new model capabilities before they become part of the standard API.

* `compact-2026-09-04`