---
title: Compaction at a token threshold
url: https://platform.claude.com/docs/en/build-with-claude/compaction-threshold
description: Have the API summarize older context automatically, inside an ordinary request, when the conversation reaches a token threshold you set.
featureMetadata:
  status: beta
  betaHeader: compact-2026-01-12
  zdr:
    eligibility: eligible
    note: Restrictions apply to [Covered Models](https://platform.claude.com/docs/en/manage-claude/api-and-data-retention#model-specific-data-retention-requirements). Server-side compaction results are returned and round-tripped statelessly through the API response.
  supportedModels:
    - claude-fable-5-2
    - claude-mythos-5-2
    - claude-fable-5-1
    - claude-mythos-5-1
    - claude-fable-5
    - claude-mythos-5
    - claude-mythos-preview
    - claude-opus-5-6
    - claude-opus-5-5
    - claude-opus-5
    - claude-sonnet-5-6
    - claude-sonnet-5-5
    - claude-sonnet-5
    - claude-haiku-5-5
    - claude-haiku-4-5-20251001
    - claude-opus-4-8
    - claude-opus-4-7
    - claude-opus-4-6
    - claude-sonnet-4-6
  supportedPlatforms:
    Claude API: beta
    Amazon Bedrock: beta
    Amazon Bedrock (bedrock-runtime): beta
    Claude Platform on AWS: beta
    Claude Models on Google Cloud (Anthropic managed): beta
    Claude Models on Google Cloud (Google managed): beta
    Microsoft Foundry: beta
---

**API support**: Usage differs by product.

* **Messages API**: Opt in with a `compact_20260112` edit; compaction starts at 150,000 input tokens by default.
* **Managed Agents**: Always on. It compacts the session’s conversation history to fit the context window.

Threshold compaction is the automatic kind of compaction: you set a token threshold on your ordinary requests, and the API summarizes older context partway through a request once the threshold is reached. It is supported alongside on-demand compaction, where you decide when the summary is written (see [Compaction on demand](https://platform.claude.com/docs/en/build-with-claude/compaction-on-demand)). To choose between them, see [Choose how to compact](https://platform.claude.com/docs/en/build-with-claude/compaction#choose-how-to-compact).

Compaction extends the effective context length for long-running conversations and tasks by automatically summarizing older context when approaching the context window limit. It also keeps the active context small: as a conversation grows, response quality degrades, so compaction replaces older content with a concise summary.

<Tip>
  For a deeper look at why long contexts degrade and how compaction helps, see [Effective context engineering](https://www.anthropic.com/engineering/effective-context-engineering-for-ai-agents).
</Tip>

This is ideal for:

* Chat-based, multi-turn conversations where you want users to use one chat for a long period of time
* Task-oriented prompts that require a lot of follow-up work (often tool use) that might exceed the context window

## How compaction works

When compaction is enabled, Claude automatically summarizes your conversation when it reaches the configured token threshold. The API:

1. Detects when input tokens reach your specified trigger threshold.
2. Generates a summary of the current conversation.
3. Creates a `compaction` block containing the summary.
4. Continues the response with the compacted context.

On subsequent requests, append the response to your messages. The API automatically drops all content blocks prior to the `compaction` block, continuing the conversation from the summary.

<Frame>
  ![Compaction flow: when input tokens reach the trigger, Claude writes a summary into a compaction block and continues](https://platform.claude.com/docs/images/compaction-flow.svg)

  * Where each step runs
    * Server
      * Server steps
        * Input tokens exceed trigger threshold
        * Conversation is summarized
        * Compaction block created with summary
        * Response continues with compacted context
    * next request
      * Client
      * Client steps
        * Append response to messages
  * Messages before the compaction block are dropped on next request
</Frame>

## Basic usage

Enable compaction by adding the `compact_20260112` strategy to `context_management.edits` in your Messages API request.

<CodeGroup>
  ```bash cURL
  curl https://api.anthropic.com/v1/messages \
    -H "x-api-key: $ANTHROPIC_API_KEY" \
    -H "anthropic-version: 2026-10-21" \
    -H "anthropic-beta: compact-2026-01-12" \
    -H "content-type: application/json" \
    -d '{
      "model": "claude-opus-5-6",
      "max_tokens": 16000,
      "messages": [
        {
          "role": "user",
          "content": "Help me build a website"
        }
      ],
      "context_management": {
        "edits": [
          {
            "type": "compact_20260112"
          }
        ]
      }
    }'
  ```

  ```bash CLI
  ant beta:messages create --beta compact-2026-01-12 <<'YAML'
  model: claude-opus-5-6
  max_tokens: 16000
  messages:
    - role: user
      content: Help me build a website
  context_management:
    edits:
      - type: compact_20260112
  YAML
  ```

  ```python Python
  client = anthropic.Anthropic()

  messages = [{"role": "user", "content": "Help me build a website"}]

  response = client.beta.messages.create(
      betas=["compact-2026-01-12"],
      model="claude-opus-5-6",
      max_tokens=16000,
      messages=messages,
      context_management={"edits": [{"type": "compact_20260112"}]},
  )

  # Append the response (including any compaction block) to continue the conversation
  messages.append({"role": "assistant", "content": response.content})
  ```

  ```typescript TypeScript
  const client = new Anthropic();

  const messages: Anthropic.Beta.Messages.BetaMessageParam[] = [
    { role: "user", content: "Help me build a website" }
  ];

  const response = await client.beta.messages.create({
    betas: ["compact-2026-01-12"],
    model: "claude-opus-5-6",
    max_tokens: 16000,
    messages,
    context_management: {
      edits: [
        {
          type: "compact_20260112"
        }
      ]
    }
  });

  // Append the response (including any compaction block) to continue the conversation
  messages.push({
    role: "assistant",
    content: response.content
  });
  ```

  ```csharp C#
  AnthropicClient client = new();

  var messages = new List<BetaMessageParam>
  {
      new BetaUserMessageParam { Content = "Help me build a website" }
  };

  var parameters = new MessageCreateParams
  {
      Betas = ["compact-2026-01-12"],
      Model = Model.ClaudeOpus5_6,
      MaxTokens = 16000,
      Messages = messages,
      ContextManagement = new BetaContextManagementConfig
      {
          Edits = [new BetaCompact20260112Edit()]
      }
  };

  var response = await client.Beta.Messages.Create(parameters);

  // Append the response (including any compaction block) to continue the conversation
  messages.Add(new BetaAssistantMessageParam
  {
      Content = response.Content.Select(block => new BetaContentBlockParam(block.Json)).ToList()
  });

  Console.WriteLine(response);
  ```

  ```go Go
  client := anthropic.NewClient()

  messages := []anthropic.BetaMessageParam{
  	anthropic.NewBetaUserMessage(anthropic.NewBetaTextBlock("Help me build a website")),
  }

  response, err := client.Beta.Messages.New(context.TODO(), anthropic.BetaMessageNewParams{
  	Model:     anthropic.ModelClaudeOpus5_6,
  	MaxTokens: 16000,
  	Messages:  messages,
  	ContextManagement: anthropic.BetaContextManagementConfigParam{
  		Edits: []anthropic.BetaContextManagementConfigEditUnionParam{
  			{OfCompact20260112: &anthropic.BetaCompact20260112EditParam{}},
  		},
  	},
  	Betas: []anthropic.AnthropicBeta{"compact-2026-01-12"},
  })
  if err != nil {
  	log.Fatal(err)
  }

  // Append the response (including any compaction block) to continue the conversation
  messages = append(messages, response.ToParam())

  fmt.Println(response)
  ```

  ```java Java
  import com.anthropic.models.beta.messages.BetaContextManagementConfig;
  import com.anthropic.models.beta.messages.BetaCompact20260112Edit;
  // ...

  void main() {
      AnthropicClient client = AnthropicOkHttpClient.fromEnv();

      MessageCreateParams params = MessageCreateParams.builder()
          .addBeta("compact-2026-01-12")
          .model(Model.CLAUDE_OPUS_5_6)
          .maxTokens(16000L)
          .addUserMessage("Help me build a website")
          .contextManagement(BetaContextManagementConfig.builder()
              .addEdit(BetaCompact20260112Edit.builder().build())
              .build())
          .build();

      BetaMessage response = client.beta().messages().create(params);

      // To continue the conversation, add response.toParam() (including any
      // compaction block) to the next request's messages
      System.out.println(response);
  }
  ```

  ```php PHP
  $client = new Client();

  $messages = [
      ['role' => 'user', 'content' => 'Help me build a website']
  ];

  $response = $client->beta->messages->create(
      maxTokens: 16000,
      messages: $messages,
      model: Model::CLAUDE_OPUS_5_6,
      betas: ['compact-2026-01-12'],
      contextManagement: [
          'edits' => [
              ['type' => 'compact_20260112']
          ]
      ]
  );

  // Append the response (including any compaction block) to continue the conversation
  $messages[] = ['role' => 'assistant', 'content' => $response->content];

  echo json_encode($response, JSON_PRETTY_PRINT), PHP_EOL;
  ```

  ```ruby Ruby
  client = Anthropic::Client.new

  messages = [
    { role: "user", content: "Help me build a website" }
  ]

  response = client.beta.messages.create(
    betas: ["compact-2026-01-12"],
    model: Anthropic::Model::CLAUDE_OPUS_5_6,
    max_tokens: 16000,
    messages: messages,
    context_management: {
      edits: [{ type: "compact_20260112" }]
    }
  )

  # Append the response (including any compaction block) to continue the conversation
  messages << { role: "assistant", content: response.content }

  puts response
  ```

  ```rust Rust
  let client = anthropic::Client::from_env()?;

  let edit = BetaCompact20260112Edit::new();
  let question = BetaMessageParam::user("Help me build a website");
  let params = MessageCreateParams::new(Model::ClaudeOpus5_6, [question], 16_000)
      .add_beta(AnthropicBeta::Compact2026_01_12)
      .context_management(BetaContextManagementConfig::new().add_edit(edit));
  let response = client.beta().messages().create(&params).await?;

  // Append the response (including any compaction block) to continue the conversation
  let params = params.add_message(response);
  ```
</CodeGroup>

The request’s `max_tokens` (java, php: `maxTokens`; csharp, go: `MaxTokens`) also caps the summary. If the limit is too low, the summary can be cut off or missing, and the API returns no error.

Claude Opus 5.6 writes long summaries, so set the limit to at least 16,000 on that model. At the `xhigh` or `max` [effort level](https://platform.claude.com/docs/en/build-with-claude/effort), set it to at least 64,000 and [stream the response](https://platform.claude.com/docs/en/build-with-claude/compaction-threshold#streaming).

## Parameters

| Parameter | Type | Default | Description |
| ----- | ----- | ----- | ----- |
| `type` | string | Required | Must be `"compact_20260112"` |
| `trigger` | object | `{"type": "input_tokens", "value": 150000}` | When to trigger compaction. `input_tokens` is the only supported trigger type. `value` must be at least 50,000 tokens. |
| `pause_after_compaction` | boolean | `false` | Whether to pause after generating the compaction summary |
| `instructions` | string | `null` | Custom summarization prompt. Completely replaces the default prompt when provided. |

### Trigger configuration

Configure when compaction triggers using the `trigger` parameter:

<CodeGroup>
  ```bash cURL
  curl https://api.anthropic.com/v1/messages \
    -H "x-api-key: $ANTHROPIC_API_KEY" \
    -H "anthropic-version: 2026-10-21" \
    -H "anthropic-beta: compact-2026-01-12" \
    -H "content-type: application/json" \
    -d '{
      "model": "claude-opus-5-6",
      "max_tokens": 16000,
      "messages": [
        {
          "role": "user",
          "content": "Help me build a website"
        }
      ],
      "context_management": {
        "edits": [
          {
            "type": "compact_20260112",
            "trigger": {
              "type": "input_tokens",
              "value": 150000
            }
          }
        ]
      }
    }'
  ```

  ```bash CLI
  ant beta:messages create --beta compact-2026-01-12 <<'YAML'
  model: claude-opus-5-6
  max_tokens: 16000
  messages:
    - role: user
      content: Help me build a website
  context_management:
    edits:
      - type: compact_20260112
        trigger:
          type: input_tokens
          value: 150000
  YAML
  ```

  ```python Python
  client = anthropic.Anthropic()
  messages = [{"role": "user", "content": "Help me build a website"}]
  response = client.beta.messages.create(
      betas=["compact-2026-01-12"],
      model="claude-opus-5-6",
      max_tokens=16000,
      messages=messages,
      context_management={
          "edits": [
              {
                  "type": "compact_20260112",
                  "trigger": {"type": "input_tokens", "value": 150000},
              }
          ]
      },
  )
  ```

  ```typescript TypeScript
  const client = new Anthropic();
  const messages: Anthropic.Beta.Messages.BetaMessageParam[] = [
    { role: "user", content: "Help me build a website" }
  ];

  const response = await client.beta.messages.create({
    betas: ["compact-2026-01-12"],
    model: "claude-opus-5-6",
    max_tokens: 16000,
    messages,
    context_management: {
      edits: [
        {
          type: "compact_20260112",
          trigger: {
            type: "input_tokens",
            value: 150000
          }
        }
      ]
    }
  });
  ```

  ```csharp C#
  AnthropicClient client = new();
  List<BetaMessageParam> messages = [new BetaUserMessageParam { Content = "Help me build a website" }];

  var parameters = new MessageCreateParams
  {
      Model = Model.ClaudeOpus5_6,
      MaxTokens = 16000,
      Betas = ["compact-2026-01-12"],
      Messages = messages,
      ContextManagement = new BetaContextManagementConfig
      {
          Edits = [new BetaCompact20260112Edit
          {
              Trigger = new BetaInputTokensTrigger(150000)
          }]
      }
  };

  var message = await client.Beta.Messages.Create(parameters);
  Console.WriteLine(message);
  ```

  ```go Go
  client := anthropic.NewClient()
  messages := []anthropic.BetaMessageParam{anthropic.NewBetaUserMessage(anthropic.NewBetaTextBlock("Help me build a website"))}

  response, err := client.Beta.Messages.New(context.TODO(), anthropic.BetaMessageNewParams{
  	Model:     anthropic.ModelClaudeOpus5_6,
  	MaxTokens: 16000,
  	Messages:  messages,
  	ContextManagement: anthropic.BetaContextManagementConfigParam{
  		Edits: []anthropic.BetaContextManagementConfigEditUnionParam{
  			{OfCompact20260112: &anthropic.BetaCompact20260112EditParam{
  				Trigger: anthropic.BetaInputTokensTriggerParam{Value: 150000},
  			}},
  		},
  	},
  	Betas: []anthropic.AnthropicBeta{"compact-2026-01-12"},
  })
  if err != nil {
  	log.Fatal(err)
  }
  fmt.Println(response)
  ```

  ```java Java
  import com.anthropic.models.beta.messages.BetaContextManagementConfig;
  import com.anthropic.models.beta.messages.BetaCompact20260112Edit;
  import com.anthropic.models.beta.messages.BetaInputTokensTrigger;
  // ...

  void main() {
      AnthropicClient client = AnthropicOkHttpClient.fromEnv();

      MessageCreateParams params = MessageCreateParams.builder()
          .model(Model.CLAUDE_OPUS_5_6)
          .maxTokens(16000L)
          .addBeta("compact-2026-01-12")
          .addUserMessage("Help me build a website")
          .contextManagement(BetaContextManagementConfig.builder()
              .addEdit(BetaCompact20260112Edit.builder()
                  .trigger(BetaInputTokensTrigger.builder()
                      .value(150000L)
                      .build())
                  .build())
              .build())
          .build();

      BetaMessage response = client.beta().messages().create(params);
      System.out.println(response);
  }
  ```

  ```php PHP
  $client = new Client();
  $messages = [['role' => 'user', 'content' => 'Help me build a website']];

  $message = $client->beta->messages->create(
      maxTokens: 16000,
      messages: $messages,
      model: Model::CLAUDE_OPUS_5_6,
      betas: ['compact-2026-01-12'],
      contextManagement: [
          'edits' => [
              [
                  'type' => 'compact_20260112',
                  'trigger' => [
                      'type' => 'input_tokens',
                      'value' => 150000
                  ]
              ]
          ]
      ]
  );

  echo $message;
  ```

  ```ruby Ruby
  client = Anthropic::Client.new
  messages = [{ role: "user", content: "Help me build a website" }]

  response = client.beta.messages.create(
    betas: ["compact-2026-01-12"],
    model: Anthropic::Model::CLAUDE_OPUS_5_6,
    max_tokens: 16000,
    messages: messages,
    context_management: {
      edits: [
        {
          type: "compact_20260112",
          trigger: {
            type: "input_tokens",
            value: 150000
          }
        }
      ]
    }
  )
  puts response
  ```

  ```rust Rust
  let client = anthropic::Client::from_env()?;

  let edit = BetaCompact20260112Edit::new().trigger(BetaInputTokensTrigger::new(150_000));
  let question = BetaMessageParam::user("Help me build a website");
  let params = MessageCreateParams::new(Model::ClaudeOpus5_6, [question], 16_000)
      .add_beta(AnthropicBeta::Compact2026_01_12)
      .context_management(BetaContextManagementConfig::new().add_edit(edit));
  let response = client.beta().messages().create(params).await?;
  ```
</CodeGroup>

### Custom summarization instructions

The default summarization prompt varies by model. Each default instructs Claude to write a summary inside `<summary></summary>` tags with the information needed to continue the task in a future context window. For example, this is one of the default prompts:

```text wrap
You have written a partial transcript for the initial task above. Please write a summary of the transcript. The purpose of this summary is to provide continuity so you can continue to make progress towards solving the task in a future context, where the raw history above may not be accessible and will be replaced with this summary. Write down anything that would be helpful, including the state, next steps, learnings etc. You must wrap your summary in a <summary></summary> block.
```

To use your own prompt, set `instructions` (csharp, go: `Instructions`). It replaces the default prompt completely:

<CodeGroup>
  ```bash cURL
  curl https://api.anthropic.com/v1/messages \
    -H "x-api-key: $ANTHROPIC_API_KEY" \
    -H "anthropic-version: 2026-10-21" \
    -H "anthropic-beta: compact-2026-01-12" \
    -H "content-type: application/json" \
    -d '{
      "model": "claude-opus-5-6",
      "max_tokens": 16000,
      "messages": [
        {
          "role": "user",
          "content": "Help me build a website"
        }
      ],
      "context_management": {
        "edits": [
          {
            "type": "compact_20260112",
            "instructions": "Focus on preserving code snippets, variable names, and technical decisions."
          }
        ]
      }
    }'
  ```

  ```bash CLI
  ant beta:messages create --beta compact-2026-01-12 <<'YAML'
  model: claude-opus-5-6
  max_tokens: 16000
  messages:
    - role: user
      content: Help me build a website
  context_management:
    edits:
      - type: compact_20260112
        instructions: >-
          Focus on preserving code snippets, variable names, and
          technical decisions.
  YAML
  ```

  ```python Python
  client = anthropic.Anthropic()
  messages = [{"role": "user", "content": "Help me build a website"}]
  response = client.beta.messages.create(
      betas=["compact-2026-01-12"],
      model="claude-opus-5-6",
      max_tokens=16000,
      messages=messages,
      context_management={
          "edits": [
              {
                  "type": "compact_20260112",
                  "instructions": "Focus on preserving code snippets, variable names, and technical decisions.",
              }
          ]
      },
  )
  ```

  ```typescript TypeScript
  const client = new Anthropic();
  const messages: Anthropic.Beta.Messages.BetaMessageParam[] = [
    { role: "user", content: "Help me build a website" }
  ];

  const response = await client.beta.messages.create({
    betas: ["compact-2026-01-12"],
    model: "claude-opus-5-6",
    max_tokens: 16000,
    messages,
    context_management: {
      edits: [
        {
          type: "compact_20260112",
          instructions:
            "Focus on preserving code snippets, variable names, and technical decisions."
        }
      ]
    }
  });
  ```

  ```csharp C#
  AnthropicClient client = new();

  var parameters = new MessageCreateParams
  {
      Betas = ["compact-2026-01-12"],
      Model = Model.ClaudeOpus5_6,
      MaxTokens = 16000,
      Messages =
      [
          new BetaUserMessageParam { Content = "Help me build a Python web scraper" },
          new BetaAssistantMessageParam { Content = "I'll help you build a web scraper..." },
          new BetaUserMessageParam { Content = "Add support for JavaScript-rendered pages" }
      ],
      ContextManagement = new BetaContextManagementConfig
      {
          Edits = [new BetaCompact20260112Edit
          {
              Instructions = "Focus on preserving code snippets, variable names, and technical decisions."
          }]
      }
  };

  var message = await client.Beta.Messages.Create(parameters);
  Console.WriteLine(message);
  ```

  ```go Go
  client := anthropic.NewClient()

  response, err := client.Beta.Messages.New(context.TODO(), anthropic.BetaMessageNewParams{
  	Model:     anthropic.ModelClaudeOpus5_6,
  	MaxTokens: 16000,
  	Messages: []anthropic.BetaMessageParam{
  		anthropic.NewBetaUserMessage(anthropic.NewBetaTextBlock("Help me build a Python web scraper")),
  		{OfAssistant: &anthropic.BetaAssistantMessageParam{Content: []anthropic.BetaContentBlockParamUnion{anthropic.NewBetaTextBlock("I'll help you build a web scraper...")}}},
  		anthropic.NewBetaUserMessage(anthropic.NewBetaTextBlock("Add support for JavaScript-rendered pages")),
  	},
  	ContextManagement: anthropic.BetaContextManagementConfigParam{
  		Edits: []anthropic.BetaContextManagementConfigEditUnionParam{
  			{OfCompact20260112: &anthropic.BetaCompact20260112EditParam{
  				Instructions: anthropic.String("Focus on preserving code snippets, variable names, and technical decisions."),
  			}},
  		},
  	},
  	Betas: []anthropic.AnthropicBeta{"compact-2026-01-12"},
  })
  if err != nil {
  	log.Fatal(err)
  }
  fmt.Println(response)
  ```

  ```java Java
  import com.anthropic.models.beta.messages.BetaContextManagementConfig;
  import com.anthropic.models.beta.messages.BetaCompact20260112Edit;
  // ...

  void main() {
      AnthropicClient client = AnthropicOkHttpClient.fromEnv();

      MessageCreateParams params = MessageCreateParams.builder()
          .addBeta("compact-2026-01-12")
          .model(Model.CLAUDE_OPUS_5_6)
          .maxTokens(16000L)
          .addUserMessage("Help me build a Python web scraper")
          .addAssistantMessage("I'll help you build a web scraper...")
          .addUserMessage("Add support for JavaScript-rendered pages")
          .contextManagement(BetaContextManagementConfig.builder()
              .addEdit(BetaCompact20260112Edit.builder()
                  .instructions("Focus on preserving code snippets, variable names, and technical decisions.")
                  .build())
              .build())
          .build();

      BetaMessage response = client.beta().messages().create(params);
      System.out.println(response);
  }
  ```

  ```php PHP
  $client = new Client();

  $response = $client->beta->messages->create(
      maxTokens: 16000,
      messages: [
          ['role' => 'user', 'content' => 'Help me build a Python web scraper'],
          ['role' => 'assistant', 'content' => "I'll help you build a web scraper..."],
          ['role' => 'user', 'content' => 'Add support for JavaScript-rendered pages']
      ],
      model: Model::CLAUDE_OPUS_5_6,
      betas: ['compact-2026-01-12'],
      contextManagement: [
          'edits' => [
              [
                  'type' => 'compact_20260112',
                  'instructions' => 'Focus on preserving code snippets, variable names, and technical decisions.'
              ]
          ]
      ]
  );

  echo json_encode($response, JSON_PRETTY_PRINT), PHP_EOL;
  ```

  ```ruby Ruby
  client = Anthropic::Client.new

  response = client.beta.messages.create(
    betas: ["compact-2026-01-12"],
    model: Anthropic::Model::CLAUDE_OPUS_5_6,
    max_tokens: 16000,
    messages: [
      { role: "user", content: "Help me build a Python web scraper" },
      { role: "assistant", content: "I'll help you build a web scraper..." },
      { role: "user", content: "Add support for JavaScript-rendered pages" }
    ],
    context_management: {
      edits: [
        {
          type: "compact_20260112",
          instructions:
            "Focus on preserving code snippets, variable names, and technical decisions."
        }
      ]
    }
  )

  puts response
  ```

  ```rust Rust
  let client = anthropic::Client::from_env()?;

  let edit = BetaCompact20260112Edit::new().instructions(
      "Focus on preserving code snippets, variable names, and technical decisions.",
  );
  let question = BetaMessageParam::user("Help me build a website");
  let params = MessageCreateParams::new(Model::ClaudeOpus5_6, [question], 16_000)
      .add_beta(AnthropicBeta::Compact2026_01_12)
      .context_management(BetaContextManagementConfig::new().add_edit(edit));
  let response = client.beta().messages().create(params).await?;
  ```
</CodeGroup>

On Claude Opus 5.6 and Claude Sonnet 5.6, the default prompt tells Claude to leave out values that your system prompt or system messages say not to reveal. It also says to keep the rule that protects each value, and it lets the summary include what the user shared. Give the same instructions in your own prompt. A summary can still include confidential values, so don’t show it to end users.

With custom `instructions` (csharp, go: `Instructions`), the following models summarize from the visible conversation alone, so details found only in earlier thinking blocks don’t reach the summary:

* Claude Fable 5.2 and Claude Fable 5.1
* Claude Mythos 5.2 and Claude Mythos 5.1
* Claude Opus 5.6 and Claude Opus 5.5
* Claude Sonnet 5.6 and Claude Sonnet 5.5
* Claude Haiku 5.5

If the summary needs those details, keep the default prompt.

### Pausing after compaction

Use `pause_after_compaction` to pause the API after generating the compaction summary. This allows you to add additional content blocks (such as preserving recent messages or specific instruction-oriented messages) before the API continues with the response.

When enabled, the API returns a message with the `compaction` stop reason after generating the compaction block:

<CodeGroup>
  ```bash cURL
  # pause_after_compaction stops the response right after the compaction
  # summary so you can adjust the messages before continuing. Continuing
  # needs more logic than a one-off shell command. Single paused request:
  curl https://api.anthropic.com/v1/messages \
    -H "x-api-key: $ANTHROPIC_API_KEY" \
    -H "anthropic-version: 2026-10-21" \
    -H "anthropic-beta: compact-2026-01-12" \
    -H "content-type: application/json" \
    -d '{
      "model": "claude-opus-5-6",
      "max_tokens": 16000,
      "messages": [
        {
          "role": "user",
          "content": "Help me build a website"
        }
      ],
      "context_management": {
        "edits": [
          {
            "type": "compact_20260112",
            "pause_after_compaction": true
          }
        ]
      }
    }'
  ```

  ```bash CLI
  # pause_after_compaction stops the response right after the compaction
  # summary so you can adjust the messages before continuing. Continuing
  # needs more logic than a one-off CLI command. Single paused request:
  ant beta:messages create --beta compact-2026-01-12 <<'YAML'
  model: claude-opus-5-6
  max_tokens: 16000
  messages:
    - role: user
      content: Help me build a website
  context_management:
    edits:
      - type: compact_20260112
        pause_after_compaction: true
  YAML
  ```

  ```python Python
  client = anthropic.Anthropic()
  messages = [{"role": "user", "content": "Help me build a website"}]
  response = client.beta.messages.create(
      betas=["compact-2026-01-12"],
      model="claude-opus-5-6",
      max_tokens=16000,
      messages=messages,
      context_management={
          "edits": [{"type": "compact_20260112", "pause_after_compaction": True}]
      },
  )

  # Check if compaction triggered a pause
  if response.stop_reason == "compaction":
      # Response contains only the compaction block
      messages.append({"role": "assistant", "content": response.content})

      # Continue the request
      response = client.beta.messages.create(
          betas=["compact-2026-01-12"],
          model="claude-opus-5-6",
          max_tokens=16000,
          messages=messages,
          context_management={"edits": [{"type": "compact_20260112"}]},
      )
  ```

  ```typescript TypeScript
  const client = new Anthropic();
  const messages: Anthropic.Beta.Messages.BetaMessageParam[] = [
    { role: "user", content: "Help me build a website" }
  ];

  let response = await client.beta.messages.create({
    betas: ["compact-2026-01-12"],
    model: "claude-opus-5-6",
    max_tokens: 16000,
    messages,
    context_management: {
      edits: [
        {
          type: "compact_20260112",
          pause_after_compaction: true
        }
      ]
    }
  });

  // Check if compaction triggered a pause
  if (response.stop_reason === "compaction") {
    // Response contains only the compaction block
    messages.push({
      role: "assistant",
      content: response.content
    });

    // Continue the request
    response = await client.beta.messages.create({
      betas: ["compact-2026-01-12"],
      model: "claude-opus-5-6",
      max_tokens: 16000,
      messages,
      context_management: {
        edits: [{ type: "compact_20260112" }]
      }
    });
  }
  ```

  ```csharp C#
  var client = new AnthropicClient();
  var messages = new List<BetaMessageParam>
  {
      new BetaUserMessageParam { Content = "Help me build a website" }
  };

  var parameters = new MessageCreateParams
  {
      Model = Model.ClaudeOpus5_6,
      MaxTokens = 16000,
      Betas = ["compact-2026-01-12"],
      Messages = messages,
      ContextManagement = new BetaContextManagementConfig
      {
          Edits = [new BetaCompact20260112Edit
          {
              PauseAfterCompaction = true
          }]
      }
  };

  var response = await client.Beta.Messages.Create(parameters);

  if (response.StopReason == BetaStopReason.Compaction)
  {
      messages.Add(new BetaAssistantMessageParam
      {
          Content = response.Content.Select(block => new BetaContentBlockParam(block.Json)).ToList()
      });

      parameters = new()
      {
          Model = Model.ClaudeOpus5_6,
          MaxTokens = 16000,
          Betas = ["compact-2026-01-12"],
          Messages = messages,
          ContextManagement = new BetaContextManagementConfig
          {
              Edits = [new BetaCompact20260112Edit()]
          }
      };

      response = await client.Beta.Messages.Create(parameters);
  }

  Console.WriteLine(response);
  ```

  ```go Go
  client := anthropic.NewClient()
  messages := []anthropic.BetaMessageParam{anthropic.NewBetaUserMessage(anthropic.NewBetaTextBlock("Help me build a website"))}

  compactEdit := anthropic.BetaContextManagementConfigParam{
  	Edits: []anthropic.BetaContextManagementConfigEditUnionParam{
  		{OfCompact20260112: &anthropic.BetaCompact20260112EditParam{
  			PauseAfterCompaction: anthropic.Bool(true),
  		}},
  	},
  }

  response, err := client.Beta.Messages.New(context.TODO(), anthropic.BetaMessageNewParams{
  	Model:             anthropic.ModelClaudeOpus5_6,
  	MaxTokens:         16000,
  	Messages:          messages,
  	ContextManagement: compactEdit,
  	Betas:             []anthropic.AnthropicBeta{"compact-2026-01-12"},
  })
  if err != nil {
  	log.Fatal(err)
  }

  if response.StopReason == "compaction" {
  	messages = append(messages, response.ToParam())

  	response, err = client.Beta.Messages.New(context.TODO(), anthropic.BetaMessageNewParams{
  		Model:     anthropic.ModelClaudeOpus5_6,
  		MaxTokens: 16000,
  		Messages:  messages,
  		ContextManagement: anthropic.BetaContextManagementConfigParam{
  			Edits: []anthropic.BetaContextManagementConfigEditUnionParam{
  				{OfCompact20260112: &anthropic.BetaCompact20260112EditParam{}},
  			},
  		},
  		Betas: []anthropic.AnthropicBeta{"compact-2026-01-12"},
  	})
  	if err != nil {
  		log.Fatal(err)
  	}
  }

  fmt.Println(response)
  ```

  ```java Java
  import com.anthropic.models.beta.messages.BetaContextManagementConfig;
  import com.anthropic.models.beta.messages.BetaCompact20260112Edit;
  import com.anthropic.models.beta.messages.BetaStopReason;
  // ...

  void main() {
      AnthropicClient client = AnthropicOkHttpClient.fromEnv();

      MessageCreateParams params = MessageCreateParams.builder()
          .model(Model.CLAUDE_OPUS_5_6)
          .maxTokens(16000L)
          .addBeta("compact-2026-01-12")
          .addUserMessage("Help me build a website")
          .contextManagement(BetaContextManagementConfig.builder()
              .addEdit(BetaCompact20260112Edit.builder()
                  .pauseAfterCompaction(true)
                  .build())
              .build())
          .build();

      BetaMessage response = client.beta().messages().create(params);

      // Check if compaction triggered a pause
      if (response.stopReason().isPresent()
              && response.stopReason().get().equals(BetaStopReason.COMPACTION)) {
          // Append the compaction block and continue the request
          // by building a new request with the compacted context
          MessageCreateParams continueParams = MessageCreateParams.builder()
              .model(Model.CLAUDE_OPUS_5_6)
              .maxTokens(16000L)
              .addBeta("compact-2026-01-12")
              .addUserMessage("Help me build a website")
              .addMessage(response)
              .contextManagement(BetaContextManagementConfig.builder()
                  .addEdit(BetaCompact20260112Edit.builder().build())
                  .build())
              .build();

          response = client.beta().messages().create(continueParams);
      }

      System.out.println(response);
  }
  ```

  ```php PHP
  $client = new Client();
  $messages = [['role' => 'user', 'content' => 'Help me build a website']];

  $response = $client->beta->messages->create(
      maxTokens: 16000,
      messages: $messages,
      model: Model::CLAUDE_OPUS_5_6,
      betas: ['compact-2026-01-12'],
      contextManagement: [
          'edits' => [
              [
                  'type' => 'compact_20260112',
                  'pause_after_compaction' => true
              ]
          ]
      ]
  );

  if ($response->stopReason === 'compaction') {
      $messages[] = [
          'role' => 'assistant',
          'content' => $response->content
      ];

      $response = $client->beta->messages->create(
          maxTokens: 16000,
          messages: $messages,
          model: Model::CLAUDE_OPUS_5_6,
          betas: ['compact-2026-01-12'],
          contextManagement: [
              'edits' => [
                  ['type' => 'compact_20260112']
              ]
          ]
      );
  }

  echo $response;
  ```

  ```ruby Ruby
  client = Anthropic::Client.new
  messages = [{ role: "user", content: "Help me build a website" }]

  response = client.beta.messages.create(
    betas: ["compact-2026-01-12"],
    model: Anthropic::Model::CLAUDE_OPUS_5_6,
    max_tokens: 16000,
    messages: messages,
    context_management: {
      edits: [
        {
          type: "compact_20260112",
          pause_after_compaction: true
        }
      ]
    }
  )

  if response.stop_reason == :compaction
    messages << { role: "assistant", content: response.content }

    response = client.beta.messages.create(
      betas: ["compact-2026-01-12"],
      model: Anthropic::Model::CLAUDE_OPUS_5_6,
      max_tokens: 16000,
      messages: messages,
      context_management: {
        edits: [{ type: "compact_20260112" }]
      }
    )
  end

  puts response
  ```

  ```rust Rust
  let client = anthropic::Client::from_env()?;

  let edit = BetaCompact20260112Edit::new().pause_after_compaction(true);
  let question = BetaMessageParam::user("Help me build a website");
  let params = MessageCreateParams::new(Model::ClaudeOpus5_6, [question], 16_000)
      .add_beta(AnthropicBeta::Compact2026_01_12)
      .context_management(BetaContextManagementConfig::new().add_edit(edit));
  let mut response = client.beta().messages().create(&params).await?;

  // Check if compaction triggered a pause
  if response.stop_reason == Some(BetaStopReason::Compaction) {
      // Response contains only the compaction block
      let params = params.add_message(response);

      // Continue the request
      let edit = BetaCompact20260112Edit::new();
      let params = params.context_management(BetaContextManagementConfig::new().add_edit(edit));
      response = client.beta().messages().create(params).await?;
  }
  ```
</CodeGroup>

The API pauses even if it writes no summary. The `compaction` block’s `content` (csharp, go: `Content`) is then `null` (python: `None`; ruby: `nil`; java: `Optional.empty()`; go: `""`), so keep the original messages when you continue.

The same applies if safeguards block the summary. In that case, the [stop reason is `refusal`](https://platform.claude.com/docs/en/build-with-claude/handling-stop-reasons#refusal), and `stop_details` (java, php: `stopDetails`; csharp, go: `StopDetails`) gives the policy category, if there is one. This example tests only for the `compaction` stop reason, so it misses a refusal. To catch every pause, look for the `compaction` block, as the example in [Keeping recent turns](https://platform.claude.com/docs/en/build-with-claude/compaction-threshold#keeping-recent-turns) does.

#### Enforcing a total token budget

When a model works on long tasks with many tool-use iterations, total token consumption can grow significantly. You can combine `pause_after_compaction` with a compaction counter to estimate cumulative usage and gracefully conclude the task once a budget is reached.

The request combines the `trigger` from [Trigger configuration](https://platform.claude.com/docs/en/build-with-claude/compaction-threshold#trigger-configuration) with `pause_after_compaction` from [Pausing after compaction](https://platform.claude.com/docs/en/build-with-claude/compaction-threshold#pausing-after-compaction).

<CodeGroup exclude="shell:cURL, shell:CLI">
  <CodeGroupItem language="cURL">
    This workflow needs more logic than a single shell command. Use the Anthropic SDK to run it.
  </CodeGroupItem>

  <CodeGroupItem language="CLI">
    This workflow needs more logic than a single shell command. Use the Anthropic SDK to run it.
  </CodeGroupItem>

  ```python Python
  client = anthropic.Anthropic()
  messages = [{"role": "user", "content": "Help me build a website"}]
  TRIGGER_THRESHOLD = 100_000
  TOTAL_TOKEN_BUDGET = 3_000_000
  n_compactions = 0

  response = client.beta.messages.create(
      betas=["compact-2026-01-12"],
      model="claude-opus-5-6",
      max_tokens=16000,
      messages=messages,
      context_management={
          "edits": [
              {
                  "type": "compact_20260112",
                  "trigger": {"type": "input_tokens", "value": TRIGGER_THRESHOLD},
                  "pause_after_compaction": True,
              }
          ]
      },
  )

  if response.stop_reason == "compaction":
      n_compactions += 1
      messages.append({"role": "assistant", "content": response.content})

      # Estimate total tokens consumed; prompt wrap-up if over budget
      if n_compactions * TRIGGER_THRESHOLD >= TOTAL_TOKEN_BUDGET:
          messages.append(
              {
                  "role": "user",
                  "content": "Please wrap up your current work and summarize the final state.",
              }
          )
  ```

  ```typescript TypeScript
  const client = new Anthropic();
  const messages: Anthropic.Beta.Messages.BetaMessageParam[] = [
    { role: "user", content: "Help me build a website" }
  ];
  const TRIGGER_THRESHOLD = 100_000;
  const TOTAL_TOKEN_BUDGET = 3_000_000;
  let compactionCount = 0;

  const response = await client.beta.messages.create({
    betas: ["compact-2026-01-12"],
    model: "claude-opus-5-6",
    max_tokens: 16000,
    messages,
    context_management: {
      edits: [
        {
          type: "compact_20260112",
          trigger: { type: "input_tokens", value: TRIGGER_THRESHOLD },
          pause_after_compaction: true
        }
      ]
    }
  });

  if (response.stop_reason === "compaction") {
    compactionCount += 1;
    messages.push({ role: "assistant", content: response.content });

    // Estimate total tokens consumed; prompt wrap-up if over budget
    if (compactionCount * TRIGGER_THRESHOLD >= TOTAL_TOKEN_BUDGET) {
      messages.push({
        role: "user",
        content: "Please wrap up your current work and summarize the final state."
      });
    }
  }
  ```

  ```csharp C#
  AnthropicClient client = new();
  List<BetaMessageParam> messages = [new BetaUserMessageParam { Content = "Help me build a website" }];

  const int TriggerThreshold = 100_000;
  const int TotalTokenBudget = 3_000_000;
  int compactionCount = 0;

  var response = await client.Beta.Messages.Create(new()
  {
      Betas = ["compact-2026-01-12"],
      Model = Model.ClaudeOpus5_6,
      MaxTokens = 16000,
      Messages = messages,
      ContextManagement = new BetaContextManagementConfig
      {
          Edits = [new BetaCompact20260112Edit
          {
              Trigger = new BetaInputTokensTrigger(TriggerThreshold),
              PauseAfterCompaction = true
          }]
      }
  });

  if (response.StopReason == BetaStopReason.Compaction)
  {
      compactionCount += 1;
      messages.Add(new BetaAssistantMessageParam
      {
          Content = response.Content.Select(block => new BetaContentBlockParam(block.Json)).ToList()
      });

      // Estimate total tokens consumed; prompt wrap-up if over budget
      if (compactionCount * TriggerThreshold >= TotalTokenBudget)
      {
          messages.Add(new BetaUserMessageParam
          {
              Content = "Please wrap up your current work and summarize the final state."
          });
      }
  }

  Console.WriteLine(response);
  ```

  ```go Go
  client := anthropic.NewClient()
  messages := []anthropic.BetaMessageParam{anthropic.NewBetaUserMessage(anthropic.NewBetaTextBlock("Help me build a website"))}

  const triggerThreshold = 100_000
  const totalTokenBudget = 3_000_000
  compactionCount := 0

  response, err := client.Beta.Messages.New(context.TODO(), anthropic.BetaMessageNewParams{
  	Model:     anthropic.ModelClaudeOpus5_6,
  	MaxTokens: 16000,
  	Messages:  messages,
  	ContextManagement: anthropic.BetaContextManagementConfigParam{
  		Edits: []anthropic.BetaContextManagementConfigEditUnionParam{
  			{OfCompact20260112: &anthropic.BetaCompact20260112EditParam{
  				Trigger:              anthropic.BetaInputTokensTriggerParam{Value: triggerThreshold},
  				PauseAfterCompaction: anthropic.Bool(true),
  			}},
  		},
  	},
  	Betas: []anthropic.AnthropicBeta{"compact-2026-01-12"},
  })
  if err != nil {
  	log.Fatal(err)
  }

  if response.StopReason == "compaction" {
  	compactionCount++
  	messages = append(messages, response.ToParam())

  	// Estimate total tokens consumed; prompt wrap-up if over budget
  	if compactionCount*triggerThreshold >= totalTokenBudget {
  		messages = append(messages, anthropic.NewBetaUserMessage(anthropic.NewBetaTextBlock("Please wrap up your current work and summarize the final state.")))
  	}
  }

  fmt.Println(response)
  ```

  ```java Java
  import com.anthropic.models.beta.messages.BetaContextManagementConfig;
  import com.anthropic.models.beta.messages.BetaCompact20260112Edit;
  import com.anthropic.models.beta.messages.BetaInputTokensTrigger;
  import com.anthropic.models.beta.messages.BetaStopReason;
  // ...

  void main() {
      AnthropicClient client = AnthropicOkHttpClient.fromEnv();

      long triggerThreshold = 100_000;
      long totalTokenBudget = 3_000_000;
      int compactionCount = 0;

      List<BetaMessageParam> messages = new ArrayList<>();
      messages.add(BetaMessageParam.ofUser("Help me build a website"));

      MessageCreateParams params = MessageCreateParams.builder()
          .addBeta("compact-2026-01-12")
          .model(Model.CLAUDE_OPUS_5_6)
          .maxTokens(16000L)
          .messages(messages)
          .contextManagement(BetaContextManagementConfig.builder()
              .addEdit(BetaCompact20260112Edit.builder()
                  .trigger(BetaInputTokensTrigger.builder()
                      .value(triggerThreshold)
                      .build())
                  .pauseAfterCompaction(true)
                  .build())
              .build())
          .build();

      BetaMessage response = client.beta().messages().create(params);

      if (response.stopReason().isPresent()
              && response.stopReason().get().equals(BetaStopReason.COMPACTION)) {
          compactionCount += 1;
          messages.add(response.toParam());

          // Estimate total tokens consumed; prompt wrap-up if over budget
          if (compactionCount * triggerThreshold >= totalTokenBudget) {
              messages.add(BetaMessageParam.ofUser(
                  "Please wrap up your current work and summarize the final state."));
          }
      }

      System.out.println(response);
  }
  ```

  ```php PHP
  $client = new Client();

  $triggerThreshold = 100_000;
  $totalTokenBudget = 3_000_000;
  $compactionCount = 0;

  $messages = [['role' => 'user', 'content' => 'Help me build a website']];

  $response = $client->beta->messages->create(
      maxTokens: 16000,
      messages: $messages,
      model: Model::CLAUDE_OPUS_5_6,
      betas: ['compact-2026-01-12'],
      contextManagement: [
          'edits' => [
              [
                  'type' => 'compact_20260112',
                  'trigger' => ['type' => 'input_tokens', 'value' => $triggerThreshold],
                  'pause_after_compaction' => true
              ]
          ]
      ]
  );

  if ($response->stopReason === 'compaction') {
      $compactionCount += 1;
      $messages[] = ['role' => 'assistant', 'content' => $response->content];

      // Estimate total tokens consumed; prompt wrap-up if over budget
      if ($compactionCount * $triggerThreshold >= $totalTokenBudget) {
          $messages[] = [
              'role' => 'user',
              'content' => 'Please wrap up your current work and summarize the final state.'
          ];
      }
  }
  ```

  ```ruby Ruby
  client = Anthropic::Client.new
  messages = [{ role: "user", content: "Help me build a website" }]
  TRIGGER_THRESHOLD = 100_000
  TOTAL_TOKEN_BUDGET = 3_000_000
  compaction_count = 0

  response = client.beta.messages.create(
    betas: ["compact-2026-01-12"],
    model: Anthropic::Model::CLAUDE_OPUS_5_6,
    max_tokens: 16000,
    messages: messages,
    context_management: {
      edits: [
        {
          type: "compact_20260112",
          trigger: { type: "input_tokens", value: TRIGGER_THRESHOLD },
          pause_after_compaction: true
        }
      ]
    }
  )

  if response.stop_reason == :compaction
    compaction_count += 1
    messages << { role: "assistant", content: response.content }

    # Estimate total tokens consumed; prompt wrap-up if over budget
    if compaction_count * TRIGGER_THRESHOLD >= TOTAL_TOKEN_BUDGET
      messages << {
        role: "user",
        content: "Please wrap up your current work and summarize the final state."
      }
    end
  end
  ```

  ```rust Rust
  let client = anthropic::Client::from_env()?;

  const TRIGGER_THRESHOLD: i64 = 100_000;
  const TOTAL_TOKEN_BUDGET: i64 = 3_000_000;
  let mut compactions = 0;

  let edit = BetaCompact20260112Edit::new()
      .trigger(BetaInputTokensTrigger::new(TRIGGER_THRESHOLD))
      .pause_after_compaction(true);
  let question = BetaMessageParam::user("Help me build a website");
  let mut params = MessageCreateParams::new(Model::ClaudeOpus5_6, [question], 16_000)
      .add_beta(AnthropicBeta::Compact2026_01_12)
      .context_management(BetaContextManagementConfig::new().add_edit(edit));
  let response = client.beta().messages().create(&params).await?;

  if response.stop_reason == Some(BetaStopReason::Compaction) {
      compactions += 1;
      params = params.add_message(response);

      // Estimate total tokens consumed; prompt wrap-up if over budget
      if compactions * TRIGGER_THRESHOLD >= TOTAL_TOKEN_BUDGET {
          params = params.add_message(BetaMessageParam::user(
              "Please wrap up your current work and summarize the final state.",
          ));
      }
  }
  ```
</CodeGroup>

## Working with compaction blocks

When compaction is triggered, the API returns a `compaction` block at the start of the assistant response.

A long-running conversation might result in multiple compactions. The last compaction block reflects the final state of the prompt, replacing content prior to it with the generated summary.

```json Output
{
  "content": [
    {
      "type": "compaction",
      "content": "Summary of the conversation: The user requested help building a web scraper..."
    },
    {
      "type": "text",
      "text": "Based on our conversation so far..."
    }
  ]
}
```

### Passing compaction blocks back

You must pass the `compaction` block back to the API on subsequent requests to continue the conversation with the shortened prompt. The simplest approach is to append the entire response content to your messages:

<CodeGroup exclude="shell:cURL, shell:CLI">
  <CodeGroupItem language="cURL">
    This workflow needs more logic than a single shell command. Use the [Anthropic SDK](https://platform.claude.com/docs/en/cli-sdks-libraries/overview) to run it.
  </CodeGroupItem>

  <CodeGroupItem language="CLI">
    This workflow needs more logic than a single shell command. Use the [Anthropic SDK](https://platform.claude.com/docs/en/cli-sdks-libraries/overview) to run it.
  </CodeGroupItem>

  <CodeGroupItem>
    ```python Python
    client = anthropic.Anthropic()
    messages = [{"role": "user", "content": "Help me build a website"}]
    response = client.beta.messages.create(
        betas=["compact-2026-01-12"],
        model="claude-opus-5-6",
        max_tokens=16000,
        messages=messages,
        context_management={"edits": [{"type": "compact_20260112"}]},
    )
    # After receiving a response with a compaction block
    messages.append({"role": "assistant", "content": response.content})

    # Continue the conversation
    messages.append({"role": "user", "content": "Now add error handling"})

    response = client.beta.messages.create(
        betas=["compact-2026-01-12"],
        model="claude-opus-5-6",
        max_tokens=16000,
        messages=messages,
        context_management={"edits": [{"type": "compact_20260112"}]},
    )
    ```

    In Python, use `client.beta.messages`, as the samples on this page do. If you call `client.messages` and serialize blocks yourself, a plain `model_dump()` adds `text: null` and `citations: null` to the `compaction` block. The API then rejects the request with a 400 error (`Extra inputs are not permitted`). Use `to_dict()` or `model_dump(exclude_none=True)` instead.
  </CodeGroupItem>

  ```typescript TypeScript
  const client = new Anthropic();
  const messages: Anthropic.Beta.Messages.BetaMessageParam[] = [
    { role: "user", content: "Help me build a website" }
  ];

  const response = await client.beta.messages.create({
    betas: ["compact-2026-01-12"],
    model: "claude-opus-5-6",
    max_tokens: 16000,
    messages,
    context_management: {
      edits: [{ type: "compact_20260112" }]
    }
  });

  // After receiving a response with a compaction block
  messages.push({
    role: "assistant",
    content: response.content
  });

  // Continue the conversation
  messages.push({ role: "user", content: "Now add error handling" });

  const nextResponse = await client.beta.messages.create({
    betas: ["compact-2026-01-12"],
    model: "claude-opus-5-6",
    max_tokens: 16000,
    messages,
    context_management: {
      edits: [{ type: "compact_20260112" }]
    }
  });
  ```

  ```csharp C#
  AnthropicClient client = new();

  var messages = new List<BetaMessageParam>
  {
      new BetaUserMessageParam { Content = "Help me build a web scraper" }
  };

  var response = await client.Beta.Messages.Create(new()
  {
      Betas = ["compact-2026-01-12"],
      Model = Model.ClaudeOpus5_6,
      MaxTokens = 16000,
      Messages = messages,
      ContextManagement = new BetaContextManagementConfig
      {
          Edits = [new BetaCompact20260112Edit()]
      }
  });

  messages.Add(new BetaAssistantMessageParam
  {
      Content = response.Content.Select(block => new BetaContentBlockParam(block.Json)).ToList()
  });

  messages.Add(new BetaUserMessageParam { Content = "Now add error handling" });

  var nextResponse = await client.Beta.Messages.Create(new()
  {
      Betas = ["compact-2026-01-12"],
      Model = Model.ClaudeOpus5_6,
      MaxTokens = 16000,
      Messages = messages,
      ContextManagement = new BetaContextManagementConfig
      {
          Edits = [new BetaCompact20260112Edit()]
      }
  });

  Console.WriteLine(nextResponse);
  ```

  ```go Go
  client := anthropic.NewClient()

  messages := []anthropic.BetaMessageParam{
  	anthropic.NewBetaUserMessage(anthropic.NewBetaTextBlock("Help me build a web scraper")),
  }

  compactEdit := anthropic.BetaContextManagementConfigParam{
  	Edits: []anthropic.BetaContextManagementConfigEditUnionParam{
  		{OfCompact20260112: &anthropic.BetaCompact20260112EditParam{}},
  	},
  }

  response, err := client.Beta.Messages.New(context.TODO(), anthropic.BetaMessageNewParams{
  	Model:             anthropic.ModelClaudeOpus5_6,
  	MaxTokens:         16000,
  	Messages:          messages,
  	ContextManagement: compactEdit,
  	Betas:             []anthropic.AnthropicBeta{"compact-2026-01-12"},
  })
  if err != nil {
  	log.Fatal(err)
  }

  messages = append(messages, response.ToParam())

  messages = append(messages, anthropic.NewBetaUserMessage(anthropic.NewBetaTextBlock("Now add error handling")))

  nextResponse, err := client.Beta.Messages.New(context.TODO(), anthropic.BetaMessageNewParams{
  	Model:             anthropic.ModelClaudeOpus5_6,
  	MaxTokens:         16000,
  	Messages:          messages,
  	ContextManagement: compactEdit,
  	Betas:             []anthropic.AnthropicBeta{"compact-2026-01-12"},
  })
  if err != nil {
  	log.Fatal(err)
  }

  fmt.Println(nextResponse)
  ```

  ```java Java
  import com.anthropic.models.beta.messages.BetaContextManagementConfig;
  import com.anthropic.models.beta.messages.BetaCompact20260112Edit;
  // ...

  void main() {
      AnthropicClient client = AnthropicOkHttpClient.fromEnv();

      // First request
      BetaMessage response = client.beta().messages().create(
          MessageCreateParams.builder()
              .addBeta("compact-2026-01-12")
              .model(Model.CLAUDE_OPUS_5_6)
              .maxTokens(16000L)
              .addUserMessage("Help me build a web scraper")
              .contextManagement(BetaContextManagementConfig.builder()
                  .addEdit(BetaCompact20260112Edit.builder().build())
                  .build())
              .build());

      // After receiving a response with a compaction block, append the full
      // content (including compaction blocks) and continue the conversation
      BetaMessage nextResponse = client.beta().messages().create(
          MessageCreateParams.builder()
              .addBeta("compact-2026-01-12")
              .model(Model.CLAUDE_OPUS_5_6)
              .maxTokens(16000L)
              .addUserMessage("Help me build a web scraper")
              .addMessage(response)
              .addUserMessage("Now add error handling")
              .contextManagement(BetaContextManagementConfig.builder()
                  .addEdit(BetaCompact20260112Edit.builder().build())
                  .build())
              .build());

      System.out.println(nextResponse);
  }
  ```

  ```php PHP
  $client = new Client();

  $messages = [
      ['role' => 'user', 'content' => 'Help me build a web scraper']
  ];

  $response = $client->beta->messages->create(
      maxTokens: 16000,
      messages: $messages,
      model: Model::CLAUDE_OPUS_5_6,
      betas: ['compact-2026-01-12'],
      contextManagement: [
          'edits' => [['type' => 'compact_20260112']]
      ]
  );

  $messages[] = ['role' => 'assistant', 'content' => $response->content];

  $messages[] = ['role' => 'user', 'content' => 'Now add error handling'];

  $nextResponse = $client->beta->messages->create(
      maxTokens: 16000,
      messages: $messages,
      model: Model::CLAUDE_OPUS_5_6,
      betas: ['compact-2026-01-12'],
      contextManagement: [
          'edits' => [['type' => 'compact_20260112']]
      ]
  );

  echo json_encode($nextResponse, JSON_PRETTY_PRINT), PHP_EOL;
  ```

  ```ruby Ruby
  client = Anthropic::Client.new

  messages = [
    { role: "user", content: "Help me build a web scraper" }
  ]

  response = client.beta.messages.create(
    betas: ["compact-2026-01-12"],
    model: Anthropic::Model::CLAUDE_OPUS_5_6,
    max_tokens: 16000,
    messages: messages,
    context_management: {
      edits: [{ type: "compact_20260112" }]
    }
  )

  messages << { role: "assistant", content: response.content }

  messages << { role: "user", content: "Now add error handling" }

  next_response = client.beta.messages.create(
    betas: ["compact-2026-01-12"],
    model: Anthropic::Model::CLAUDE_OPUS_5_6,
    max_tokens: 16000,
    messages: messages,
    context_management: {
      edits: [{ type: "compact_20260112" }]
    }
  )

  puts next_response.content
  ```

  ```rust Rust
  let client = anthropic::Client::from_env()?;

  let edit = BetaCompact20260112Edit::new();
  let question = BetaMessageParam::user("Help me build a website");
  let params = MessageCreateParams::new(Model::ClaudeOpus5_6, [question], 16_000)
      .add_beta(AnthropicBeta::Compact2026_01_12)
      .context_management(BetaContextManagementConfig::new().add_edit(edit));
  let response = client.beta().messages().create(&params).await?;

  // After receiving a response with a compaction block
  let params = params.add_message(response);

  // Continue the conversation
  let params = params.add_message(BetaMessageParam::user("Now add error handling"));
  let response = client.beta().messages().create(params).await?;
  ```
</CodeGroup>

When the API receives a `compaction` block, all content blocks before it are ignored. You can either:

* Keep the original messages in your list and let the API handle removing the compacted content
* Manually drop the compacted messages and only include the compaction block onward

With async tools, only the first option is always safe because a tool call can still be running at the `compaction` block. Before you drop messages, see [When an async tool call is still running](https://platform.claude.com/docs/en/build-with-claude/compaction-threshold#when-an-async-tool-call-is-still-running).

If no summary is generated, the block’s `content` is `null` and the API ignores the block. Nothing is compacted, so keep the original messages.

Thinking blocks from before a `compaction` block aren’t carried forward, so the summary is all the model has of that earlier work. If you write your own `instructions`, tell the model what the summary must retain; see [Tell the model what to preserve in compaction summaries](https://platform.claude.com/docs/en/build-with-claude/prompt-engineering/prompting-claude-fable-5-1#tell-the-model-what-to-preserve-in-compaction-summaries).

### Streaming

The compaction block streams differently from text blocks. You receive a `content_block_start` event, followed by a single `content_block_delta` with the complete summary content (no intermediate streaming), and then a `content_block_stop` event.

<CodeGroup>
  ```bash cURL
  curl https://api.anthropic.com/v1/messages \
    -H "x-api-key: $ANTHROPIC_API_KEY" \
    -H "anthropic-version: 2026-10-21" \
    -H "anthropic-beta: compact-2026-01-12" \
    -H "content-type: application/json" \
    -d '{
      "model": "claude-opus-5-6",
      "max_tokens": 16000,
      "stream": true,
      "messages": [
        {
          "role": "user",
          "content": "Help me build a website"
        }
      ],
      "context_management": {
        "edits": [
          {
            "type": "compact_20260112"
          }
        ]
      }
    }'
  ```

  ```bash CLI
  ant beta:messages create \
    --stream \
    --beta compact-2026-01-12 \
    --format jsonl <<'YAML'
  model: claude-opus-5-6
  max_tokens: 16000
  messages:
    - role: user
      content: Help me build a website
  context_management:
    edits:
      - type: compact_20260112
  YAML
  ```

  ```python Python
  client = anthropic.Anthropic()
  messages = [{"role": "user", "content": "Help me build a website"}]

  with client.beta.messages.stream(
      betas=["compact-2026-01-12"],
      model="claude-opus-5-6",
      max_tokens=16000,
      messages=messages,
      context_management={"edits": [{"type": "compact_20260112"}]},
  ) as stream:
      for event in stream:
          match event.type:
              case "content_block_start":
                  block = event.content_block
                  match block.type:
                      case "compaction":
                          print("Compaction started...")
                      case "text":
                          print("Text response started...")

              case "content_block_delta":
                  delta = event.delta
                  match delta.type:
                      case "compaction_delta":
                          print(f"Compaction complete: {len(delta.content or '')} chars")
                      case "text_delta":
                          print(delta.text, end="", flush=True)

      # Get the final accumulated message
      message = stream.get_final_message()
      messages.append({"role": "assistant", "content": message.content})
  ```

  ```typescript TypeScript
  const client = new Anthropic();
  const messages: Anthropic.Beta.Messages.BetaMessageParam[] = [
    { role: "user", content: "Help me build a website" }
  ];

  const stream = await client.beta.messages.stream({
    betas: ["compact-2026-01-12"],
    model: "claude-opus-5-6",
    max_tokens: 16000,
    messages,
    context_management: {
      edits: [{ type: "compact_20260112" }]
    }
  });

  for await (const event of stream) {
    switch (event.type) {
      case "content_block_start":
        switch (event.content_block.type) {
          case "compaction":
            console.log("Compaction started...");
            break;
          case "text":
            console.log("Text response started...");
            break;
        }
        break;
      case "content_block_delta":
        switch (event.delta.type) {
          case "compaction_delta":
            console.log(`Compaction complete: ${event.delta.content?.length ?? 0} chars`);
            break;
          case "text_delta":
            process.stdout.write(event.delta.text);
            break;
        }
        break;
    }
  }

  // Get the final accumulated message
  const message = await stream.finalMessage();
  messages.push({
    role: "assistant",
    content: message.content
  });
  ```

  ```csharp C#
  var client = new AnthropicClient();
  List<BetaMessageParam> messages = [new BetaUserMessageParam { Content = "Help me build a website" }];

  var parameters = new MessageCreateParams
  {
      Betas = ["compact-2026-01-12"],
      Model = Model.ClaudeOpus5_6,
      MaxTokens = 16000,
      Messages = messages,
      ContextManagement = new BetaContextManagementConfig
      {
          Edits = [new BetaCompact20260112Edit()]
      }
  };

  await foreach (var streamEvent in client.Beta.Messages.CreateStreaming(parameters))
  {
      if (streamEvent.TryPickContentBlockStart(out var startEvent))
      {
          if (startEvent.ContentBlock.TryPickBetaCompaction(out _))
          {
              Console.WriteLine("Compaction started...");
          }
          else if (startEvent.ContentBlock.TryPickBetaText(out _))
          {
              Console.WriteLine("Text response started...");
          }
      }
      else if (streamEvent.TryPickContentBlockDelta(out var deltaEvent))
      {
          if (deltaEvent.Delta.TryPickCompaction(out var compactionDelta))
          {
              Console.WriteLine($"Compaction complete: {compactionDelta.Content?.Length ?? 0} chars");
          }
          else if (deltaEvent.Delta.TryPickText(out var textDelta))
          {
              Console.Write(textDelta.Text);
          }
      }
  }
  ```

  ```go Go
  client := anthropic.NewClient()
  messages := []anthropic.BetaMessageParam{anthropic.NewBetaUserMessage(anthropic.NewBetaTextBlock("Help me build a website"))}

  stream := client.Beta.Messages.NewStreaming(context.TODO(), anthropic.BetaMessageNewParams{
  	Model:     anthropic.ModelClaudeOpus5_6,
  	MaxTokens: 16000,
  	Messages:  messages,
  	ContextManagement: anthropic.BetaContextManagementConfigParam{
  		Edits: []anthropic.BetaContextManagementConfigEditUnionParam{
  			{OfCompact20260112: &anthropic.BetaCompact20260112EditParam{}},
  		},
  	},
  	Betas: []anthropic.AnthropicBeta{"compact-2026-01-12"},
  })

  for stream.Next() {
  	event := stream.Current()
  	switch eventVariant := event.AsAny().(type) {
  	case anthropic.BetaRawContentBlockStartEvent:
  		switch eventVariant.ContentBlock.AsAny().(type) {
  		case anthropic.BetaCompactionBlock:
  			fmt.Println("Compaction started...")
  		case anthropic.BetaTextBlock:
  			fmt.Println("Text response started...")
  		}
  	case anthropic.BetaRawContentBlockDeltaEvent:
  		switch deltaVariant := eventVariant.Delta.AsAny().(type) {
  		case anthropic.BetaCompactionContentBlockDelta:
  			fmt.Printf("Compaction complete: %d chars\n", len(deltaVariant.Content))
  		case anthropic.BetaTextDelta:
  			fmt.Print(deltaVariant.Text)
  		}
  	}
  }
  if err := stream.Err(); err != nil {
  	log.Fatal(err)
  }
  ```

  ```java Java
  import com.anthropic.models.beta.messages.BetaContextManagementConfig;
  import com.anthropic.models.beta.messages.BetaCompact20260112Edit;
  // ...

  void main() {
      AnthropicClient client = AnthropicOkHttpClient.fromEnv();

      MessageCreateParams params = MessageCreateParams.builder()
          .model(Model.CLAUDE_OPUS_5_6)
          .maxTokens(16000L)
          .addBeta("compact-2026-01-12")
          .addUserMessage("Help me build a website")
          .contextManagement(BetaContextManagementConfig.builder()
              .addEdit(BetaCompact20260112Edit.builder().build())
              .build())
          .build();

      try (var streamResponse = client.beta().messages().createStreaming(params)) {
          streamResponse.stream().forEach(event -> {
              switch (event.type().value()) {
                  case CONTENT_BLOCK_START -> {
                      var block = event.asContentBlockStart().contentBlock();
                      switch (block.type().value()) {
                          case COMPACTION -> System.out.println("Compaction started...");
                          case TEXT -> System.out.println("Text response started...");
                          default -> {}
                      }
                  }
                  case CONTENT_BLOCK_DELTA -> {
                      var delta = event.asContentBlockDelta().delta();
                      switch (delta.type().value()) {
                          case COMPACTION_DELTA -> System.out.println("Compaction complete: " + delta.asCompaction().content().map(String::length).orElse(0) + " chars");
                          case TEXT_DELTA -> System.out.print(delta.asText().text());
                          default -> {}
                      }
                  }
                  default -> {}
              }
          });
      }
  }
  ```

  ```php PHP
  use Anthropic\Beta\Messages\BetaCompactionBlock;
  use Anthropic\Beta\Messages\BetaCompactionContentBlockDelta;
  use Anthropic\Beta\Messages\BetaRawContentBlockDeltaEvent;
  use Anthropic\Beta\Messages\BetaRawContentBlockStartEvent;
  use Anthropic\Beta\Messages\BetaTextBlock;
  use Anthropic\Beta\Messages\BetaTextDelta;
  use Anthropic\Messages\Model;

  $client = new Client();
  $messages = [['role' => 'user', 'content' => 'Help me build a website']];

  $stream = $client->beta->messages->createStream(
      maxTokens: 16000,
      messages: $messages,
      model: Model::CLAUDE_OPUS_5_6,
      betas: ['compact-2026-01-12'],
      contextManagement: [
          'edits' => [
              ['type' => 'compact_20260112']
          ]
      ]
  );

  foreach ($stream as $event) {
      switch (true) {
          case $event instanceof BetaRawContentBlockStartEvent:
              switch (true) {
                  case $event->contentBlock instanceof BetaCompactionBlock:
                      echo "Compaction started...\n";
                      break;
                  case $event->contentBlock instanceof BetaTextBlock:
                      echo "Text response started...\n";
                      break;
              }
              break;
          case $event instanceof BetaRawContentBlockDeltaEvent:
              switch (true) {
                  case $event->delta instanceof BetaCompactionContentBlockDelta:
                      echo 'Compaction complete: ' . strlen($event->delta->content ?? '') . " chars\n";
                      break;
                  case $event->delta instanceof BetaTextDelta:
                      echo $event->delta->text;
                      break;
              }
              break;
      }
  }
  ```

  ```ruby Ruby
  client = Anthropic::Client.new
  messages = [{ role: "user", content: "Help me build a website" }]

  stream = client.beta.messages.stream(
    betas: ["compact-2026-01-12"],
    model: Anthropic::Model::CLAUDE_OPUS_5_6,
    max_tokens: 16000,
    messages: messages,
    context_management: {
      edits: [{ type: "compact_20260112" }]
    }
  )

  stream.each do |event|
    case event
    when Anthropic::Models::BetaRawContentBlockStartEvent
      case event.content_block
      when Anthropic::Models::BetaCompactionBlock
        puts "Compaction started..."
      when Anthropic::Models::BetaTextBlock
        puts "Text response started..."
      end
    when Anthropic::Models::BetaRawContentBlockDeltaEvent
      delta = event.delta
      case delta
      when Anthropic::Models::BetaCompactionContentBlockDelta
        puts "Compaction complete: #{(delta.content || "").length} chars"
      when Anthropic::Models::BetaTextDelta
        print delta.text
      end
    end
  end
  ```

  ```rust Rust
  let client = anthropic::Client::from_env()?;

  let edit = BetaCompact20260112Edit::new();
  let question = BetaMessageParam::user("Help me build a website");
  let params = MessageCreateParams::new(Model::ClaudeOpus5_6, [question], 16_000)
      .add_beta(AnthropicBeta::Compact2026_01_12)
      .context_management(BetaContextManagementConfig::new().add_edit(edit));

  let call = client.beta().messages().create_stream(&params);
  let mut stream = call.accumulate().await?;
  while let Some(event) = stream.try_next().await? {
      match event {
          BetaMessageStreamEvent::ContentBlockStart(event) => match event.content_block {
              BetaContentBlockStartEventContentBlock::Compaction(_) => {
                  println!("Compaction started...")
              }
              BetaContentBlockStartEventContentBlock::Text(_) => {
                  println!("Text response started...")
              }
              _ => {}
          },
          BetaMessageStreamEvent::ContentBlockDelta(event) => match event.delta {
              BetaContentBlockDelta::Compaction(delta) => {
                  let summary = delta.content.unwrap_or_default();
                  println!("Compaction complete: {} chars", summary.chars().count());
              }
              BetaContentBlockDelta::Text(delta) => {
                  print!("{}", delta.text);
                  stdout().flush()?;
              }
              _ => {}
          },
          _ => {}
      }
  }

  // Get the final accumulated message
  let message = stream.final_message().await?;
  let params = params.add_message(message);
  ```
</CodeGroup>

### Prompt caching

Compaction works well with [prompt caching](https://platform.claude.com/docs/en/build-with-claude/prompt-caching). You can add a `cache_control` breakpoint on compaction blocks to cache the summarized content.

```json
{
  "role": "assistant",
  "content": [
    {
      "type": "compaction",
      "content": "[summary text]",
      "cache_control": { "type": "ephemeral" }
    },
    {
      "type": "text",
      "text": "Based on our conversation..."
    }
  ]
}
```

#### Maximizing cache hits with system prompts

When compaction occurs, the summary becomes new content that needs to be written to the cache. Without additional cache breakpoints, this would also invalidate any cached system prompt, requiring it to be re-cached along with the compaction summary.

To maximize cache hit rates, add a `cache_control` breakpoint at the end of your system prompt. This keeps the system prompt cached separately from the conversation, so when compaction occurs:

* The system prompt cache remains valid and is read from cache
* Only the compaction summary needs to be written as a new cache entry

<CodeGroup>
  ```bash cURL
  curl https://api.anthropic.com/v1/messages \
    -H "x-api-key: $ANTHROPIC_API_KEY" \
    -H "anthropic-version: 2026-10-21" \
    -H "anthropic-beta: compact-2026-01-12" \
    -H "content-type: application/json" \
    -d '{
      "model": "claude-opus-5-6",
      "max_tokens": 16000,
      "system": [
        {
          "type": "text",
          "text": "You are a helpful coding assistant...",
          "cache_control": {
            "type": "ephemeral"
          }
        }
      ],
      "messages": [
        {
          "role": "user",
          "content": "Help me build a website"
        }
      ],
      "context_management": {
        "edits": [
          {
            "type": "compact_20260112"
          }
        ]
      }
    }'
  ```

  ```bash CLI
  ant beta:messages create --beta compact-2026-01-12 <<'YAML'
  model: claude-opus-5-6
  max_tokens: 16000
  system:
    - type: text
      text: You are a helpful coding assistant...
      cache_control:
        type: ephemeral
  messages:
    - role: user
      content: Help me build a website
  context_management:
    edits:
      - type: compact_20260112
  YAML
  ```

  ```python Python
  client = anthropic.Anthropic()
  messages = [{"role": "user", "content": "Help me build a website"}]
  response = client.beta.messages.create(
      betas=["compact-2026-01-12"],
      model="claude-opus-5-6",
      max_tokens=16000,
      system=[
          {
              "type": "text",
              "text": "You are a helpful coding assistant...",
              "cache_control": {
                  "type": "ephemeral"
              },  # Cache the system prompt separately
          }
      ],
      messages=messages,
      context_management={"edits": [{"type": "compact_20260112"}]},
  )
  ```

  ```typescript TypeScript
  const client = new Anthropic();
  const messages: Anthropic.Beta.Messages.BetaMessageParam[] = [
    { role: "user", content: "Help me build a website" }
  ];

  const response = await client.beta.messages.create({
    betas: ["compact-2026-01-12"],
    model: "claude-opus-5-6",
    max_tokens: 16000,
    system: [
      {
        type: "text",
        text: "You are a helpful coding assistant...",
        cache_control: { type: "ephemeral" } // Cache the system prompt separately
      }
    ],
    messages,
    context_management: {
      edits: [{ type: "compact_20260112" }]
    }
  });
  ```

  ```csharp C#
  var client = new AnthropicClient();

  var parameters = new MessageCreateParams
  {
      Betas = ["compact-2026-01-12"],
      Model = Model.ClaudeOpus5_6,
      MaxTokens = 16000,
      System = new List<BetaTextBlockParam>
      {
          new()
          {
              Text = "You are a helpful coding assistant...",
              CacheControl = new BetaCacheControlEphemeral()
          }
      },
      Messages = [new BetaUserMessageParam { Content = "Help me build a website" }],
      ContextManagement = new BetaContextManagementConfig
      {
          Edits = [new BetaCompact20260112Edit()]
      }
  };

  var response = await client.Beta.Messages.Create(parameters);
  Console.WriteLine(response);
  ```

  ```go Go
  client := anthropic.NewClient()

  response, err := client.Beta.Messages.New(context.TODO(), anthropic.BetaMessageNewParams{
  	Model:     anthropic.ModelClaudeOpus5_6,
  	MaxTokens: 16000,
  	System: []anthropic.BetaTextBlockParam{
  		{
  			Text:         "You are a helpful coding assistant...",
  			CacheControl: anthropic.NewBetaCacheControlEphemeralParam(),
  		},
  	},
  	Messages: []anthropic.BetaMessageParam{anthropic.NewBetaUserMessage(anthropic.NewBetaTextBlock("Help me build a website"))},
  	ContextManagement: anthropic.BetaContextManagementConfigParam{
  		Edits: []anthropic.BetaContextManagementConfigEditUnionParam{
  			{OfCompact20260112: &anthropic.BetaCompact20260112EditParam{}},
  		},
  	},
  	Betas: []anthropic.AnthropicBeta{"compact-2026-01-12"},
  })
  if err != nil {
  	log.Fatal(err)
  }
  fmt.Println(response)
  ```

  ```java Java
  import com.anthropic.models.beta.messages.BetaContextManagementConfig;
  import com.anthropic.models.beta.messages.BetaCompact20260112Edit;
  import com.anthropic.models.beta.messages.BetaCacheControlEphemeral;
  // ...

  void main() {
      AnthropicClient client = AnthropicOkHttpClient.fromEnv();

      MessageCreateParams params = MessageCreateParams.builder()
          .model(Model.CLAUDE_OPUS_5_6)
          .maxTokens(16000L)
          .addBeta("compact-2026-01-12")
          .systemOfBetaTextBlockParams(List.of(
              BetaTextBlockParam.builder()
                  .text("You are a helpful coding assistant...")
                  .cacheControl(BetaCacheControlEphemeral.builder().build())
                  .build()
          ))
          .addUserMessage("Help me build a website")
          .contextManagement(BetaContextManagementConfig.builder()
              .addEdit(BetaCompact20260112Edit.builder().build())
              .build())
          .build();

      BetaMessage response = client.beta().messages().create(params);
      System.out.println(response);
  }
  ```

  ```php PHP
  $client = new Client();

  $response = $client->beta->messages->create(
      maxTokens: 16000,
      messages: [['role' => 'user', 'content' => 'Help me build a website']],
      model: Model::CLAUDE_OPUS_5_6,
      betas: ['compact-2026-01-12'],
      system: [
          [
              'type' => 'text',
              'text' => 'You are a helpful coding assistant...',
              'cache_control' => [
                  'type' => 'ephemeral'
              ]
          ]
      ],
      contextManagement: [
          'edits' => [
              ['type' => 'compact_20260112']
          ]
      ]
  );

  echo json_encode($response, JSON_PRETTY_PRINT), PHP_EOL;
  ```

  ```ruby Ruby
  client = Anthropic::Client.new

  response = client.beta.messages.create(
    betas: ["compact-2026-01-12"],
    model: Anthropic::Model::CLAUDE_OPUS_5_6,
    max_tokens: 16000,
    system: [
      {
        type: "text",
        text: "You are a helpful coding assistant...",
        cache_control: {
          type: "ephemeral"
        }
      }
    ],
    messages: [{ role: "user", content: "Help me build a website" }],
    context_management: {
      edits: [{ type: "compact_20260112" }]
    }
  )
  puts response
  ```

  ```rust Rust
  let client = anthropic::Client::from_env()?;

  // Cache the system prompt separately
  let system = BetaTextBlockParam::new("You are a helpful coding assistant...")
      .cache_control(BetaCacheControl::ephemeral());

  let edit = BetaCompact20260112Edit::new();
  let question = BetaMessageParam::user("Help me build a website");
  let params = MessageCreateParams::new(Model::ClaudeOpus5_6, [question], 16_000)
      .system([system])
      .add_beta(AnthropicBeta::Compact2026_01_12)
      .context_management(BetaContextManagementConfig::new().add_edit(edit));
  let response = client.beta().messages().create(params).await?;
  ```
</CodeGroup>

This keeps long system prompts cached across multiple compaction events throughout a conversation.

## Understanding usage

Compaction requires an additional sampling step, which contributes to rate limits and billing. The API returns detailed usage information in the response:

```json Output
{
  "usage": {
    "input_tokens": 23000,
    "output_tokens": 1000,
    "iterations": [
      {
        "type": "compaction",
        "input_tokens": 180000,
        "output_tokens": 3500
      },
      {
        "type": "message",
        "input_tokens": 23000,
        "output_tokens": 1000
      }
    ]
  }
}
```

The `iterations` array shows usage for each sampling iteration. When compaction occurs, you’ll see a `compaction` iteration followed by the main `message` iteration. The top-level `input_tokens` and `output_tokens` match the `message` iteration exactly in this example because there is only one non-compaction iteration. The final iteration’s token counts reflect the effective context size after compaction.

<Note>
  The top-level `input_tokens` and `output_tokens` do not include compaction iteration usage. They reflect the sum of all non-compaction iterations. To calculate total tokens consumed and billed for a request, sum across all entries in the `usage.iterations` array.

  To track cost or audit usage when compaction is enabled, aggregate across `usage.iterations` instead of reading only `usage.input_tokens` and `usage.output_tokens`. With the compaction beta enabled, every response includes `usage.iterations`, even if no compaction occurred. A `compaction` entry appears only when a new compaction is triggered during the request. Re-applying a previous `compaction` block incurs no additional compaction cost, and the top-level usage fields remain accurate in that case.
</Note>

## Combining with other features

### Server tools

When using server tools (such as web search), the compaction trigger is checked at the start of each sampling iteration. Compaction might occur multiple times within a single request depending on your trigger threshold and the amount of output generated.

### Message threads

A [message thread](https://platform.claude.com/docs/en/build-with-claude/message-threads) accepts the `compact_20260112` edit in one form: `pause_after_compaction` set to `true` and no `instructions`. You can set `trigger`. This form is available on the Claude API, Claude Platform on AWS, and Claude in Microsoft Foundry. Any other form returns a 400 error.

A thread is append-only, so you can’t replace its earlier turns with a summary. The API doesn’t store the response that contains the `compaction` block, so you can’t append that response and continue the thread. Instead, start a new thread from the summary. For create requests, continue requests, and replay, see [How message threads work](https://platform.claude.com/docs/en/build-with-claude/message-threads#how-message-threads-work).

With async tools, a new thread from the summary can’t accept the later results of a tool call that’s still running. Before you follow these steps, see [When an async tool call is still running](https://platform.claude.com/docs/en/build-with-claude/compaction-threshold#when-an-async-tool-call-is-still-running).

To compact a thread, follow these steps:

1. Send the edit and the beta headers `message-threads-2026-08-12` and `compact-2026-01-12` on every request of the thread, starting with the create request. They are fixed fields, so keep them the same, `trigger` included (see [What to send on each request](https://platform.claude.com/docs/en/build-with-claude/message-threads#what-to-send)). Below the trigger, the thread works as usual.
2. Look for a `compaction` block in each response. When the input tokens reach the trigger, the API writes the summary and stops. The response contains a `compaction` block, and `stop_reason` is `"compaction"`. It might contain other blocks too, for example those of server tools. The API doesn’t store this response or the request’s messages, so a continue request from this response’s `id` returns a 404 error.
3. Check the block’s `content`. If it is `null`, there is no summary. Stop here and see [When a thread gets no summary](https://platform.claude.com/docs/en/build-with-claude/compaction-threshold#when-a-thread-gets-no-summary).
4. Send a create request with `system`, `tools`, the edit (still with `pause_after_compaction` set to `true`), and the same beta headers. Make its first message an `assistant` message that contains only the `compaction` block. Leave out the other blocks of that response and every message from before the block. The summary covers the whole conversation, including the new messages of the request that reached the trigger, such as your `tool_result` blocks. You don’t need to send those messages again.
5. Continue the new thread from its first response `id`. Your copy of the conversation now starts at the `assistant` message that contains the block: replay from there after a 404 error.

The following example shows the body of the create request in step 4:

```json
{
  "model": "claude-opus-5-6",
  "max_tokens": 16000,
  "cache_control": { "type": "ephemeral" },
  "system": "You are a support agent for Acme. Keep replies short.",
  "thread": { "type": "create" },
  "context_management": {
    "edits": [{ "type": "compact_20260112", "pause_after_compaction": true }]
  },
  "messages": [
    {
      "role": "assistant",
      "content": [
        {
          "type": "compaction",
          "content": "Summary of the conversation: the user asked about a late order. The agent confirmed that it shipped on Monday. The user then asked how long standard shipping usually takes."
        }
      ]
    }
  ]
}
```

That request starts the new thread from the summary alone. To also keep recent turns word for word, add them after the `assistant` message and end with a `user` message. On [models with preserved thinking](https://platform.claude.com/docs/en/build-with-claude/preserved-thinking/prefix-checks#outcomes), leave the `thinking` and `redacted_thinking` blocks out of the turns that you add.

These limits apply to any thread that uses threshold compaction:

* Put the block in an `assistant` message, with no messages before it, and don’t end the request with an `assistant` message that contains anything besides the block. Otherwise, the API might serve the request but not store it, and the next continue request returns a 404 error.
* Don’t send the `task-budgets-2026-03-13` beta header for [task budgets](https://platform.claude.com/docs/en/build-with-claude/task-budgets) on a thread that uses this edit. With that header, the block might contain a value in `encrypted_content`, and the API serves but doesn’t store a create request with such a block. If you need task budgets, send the conversation without `thread`.
* Send the edit on every request that contains a `compaction` block. Without it, the request returns a 400 error.
* Use a model that supports threshold compaction. Claude Opus 4.5, Claude Sonnet 4.5, and Claude Haiku 4.5 don’t, and a request with the edit returns a 400 error on them. See [API support for threshold compaction](https://platform.claude.com/docs/en/build-with-claude/compaction-threshold#availability-feature-support).

#### When a thread gets no summary

The API stops at the trigger even if it writes no summary. The block’s `content` is then `null`, and `stop_reason` is `"compaction"`, or `"refusal"` if safeguards blocked the summary. So look for the block, and don’t test `stop_reason` alone. The API stored nothing from the request that reached the trigger, so [After a refusal](https://platform.claude.com/docs/en/build-with-claude/message-threads#after-a-refusal) doesn’t apply.

Don’t start a thread from a block whose `content` is `null`. The API ignores such a block and returns no error, so the new thread holds none of the conversation. With the `compact-2026-09-04` beta header, the request returns a 400 error instead.

Do one of the following:

* Send the same request again. For a continue request, keep the same `previous_message_id`. The API makes another summary call, which might fail again, for example when the request has `tools` (see [Current limitations](https://platform.claude.com/docs/en/build-with-claude/compaction-threshold#current-limitations)). If `stop_reason` is `"refusal"`, the same request might be refused again, so prefer the other two options.
* Write your own summary (see [Compact a conversation](https://platform.claude.com/docs/en/build-with-claude/message-threads#compaction)). With async tools, don’t use this option while a tool call is running: see [When an async tool call is still running](https://platform.claude.com/docs/en/build-with-claude/compaction-threshold#when-an-async-tool-call-is-still-running).
* Send the full conversation without `thread`. That request accepts `instructions`.

### When an async tool call is still running

With [async tools](https://platform.claude.com/docs/en/agents-and-tools/tool-use/async-tools), a tool call can still be running at the `compaction` block. An async call can have several `tool_result` blocks, and it’s running while the latest one before the `compaction` block has `status: "running"`.

In that case, pass the block back as usual and keep all the original messages before it. Keep them even after the call ends. The call then accepts its later results as usual with or without a summary in the block. Claude still receives the call and its latest result. Of those messages, only that call and that result count toward input tokens if the block has a summary. Without those messages, the API can’t pair the call’s later `tool_result` blocks with the call, and the request returns the [`unexpected tool_use_id` error](https://platform.claude.com/docs/en/agents-and-tools/tool-use/async-tool-errors#unexpected-tool-use-id-found-in-tool-result-blocks).

If a later `compaction` block has a summary and no call was running at it, you can drop all the messages before that later block. That also undoes any [`tool_addition` or `tool_removal` block](https://platform.claude.com/docs/en/build-with-claude/mid-conversation-system-messages#mid-conversation-tool-changes) among them.

#### On a message thread

Each time a response contains a `compaction` block, do the following after step 3 and before step 4 of [Message threads](https://platform.claude.com/docs/en/build-with-claude/compaction-threshold#message-threads):

* Look for a tool call whose latest `tool_result` block has `status: "running"`. Search your own copy of every message that you sent on the thread, including the request that reached the trigger.
* If you find one, skip steps 4 and 5. Send the full conversation without `thread` but still with the edit: keep the messages before the block and pass the block back after them. Go on without `thread` until a later `compaction` block has a summary and no call is running at it. Then, take steps 4 and 5 from that block. [Async tools on a message thread](https://platform.claude.com/docs/en/agents-and-tools/tool-use/async-tools-with-other-features#async-tools-on-a-message-thread) has the other rules for threads.

A new thread that starts from the block can’t accept such a call’s later results even if you add the call’s turns after the block. Such a thread keeps no record of running calls. If the block has a summary, the API serves a create request that keeps the messages before the block. But it doesn’t store that request as a thread, and the response doesn’t say so. Each continue request after it returns a 404 error.

If the block has no summary (see [When a thread gets no summary](https://platform.claude.com/docs/en/build-with-claude/compaction-threshold#when-a-thread-gets-no-summary)), don’t write your own while a call is running. A thread that starts from your summary doesn’t contain the call, so the call’s later results have no call to answer. Sending the same request again or sending the full conversation without `thread` keeps the call. If `stop_reason` is `"refusal"`, send the full conversation without `thread`.

#### When you keep only the last messages

The second example in [Examples](https://platform.claude.com/docs/en/build-with-claude/compaction-threshold#examples) replaces your message list with the block and the last three messages. Before it does, run two more checks at each compaction:

* Check whether a tool call was still running at the `compaction` block. The start of [When an async tool call is still running](https://platform.claude.com/docs/en/build-with-claude/compaction-threshold#when-an-async-tool-call-is-still-running) describes this check.
* Check whether one of the last three messages has a `tool_result` block for a call from before them.

In either case, the calls need the original messages, so keep your list, append the response, and continue the request. The sample in [Pausing after compaction](https://platform.claude.com/docs/en/build-with-claude/compaction-threshold#pausing-after-compaction) shows those last two steps. Find the block as the second example does rather than by `stop_reason`.

### Token counting

The token counting endpoint (`/v1/messages/count_tokens`) applies existing `compaction` blocks in your prompt but does not trigger new compactions. Use it to check your effective token count after previous compactions:

<CodeGroup>
  ```bash cURL
  curl https://api.anthropic.com/v1/messages/count_tokens \
    -H "x-api-key: $ANTHROPIC_API_KEY" \
    -H "anthropic-version: 2026-10-21" \
    -H "anthropic-beta: compact-2026-01-12" \
    -H "content-type: application/json" \
    -d '{
      "model": "claude-opus-5-6",
      "messages": [
        {
          "role": "user",
          "content": "Help me build a website"
        }
      ],
      "context_management": {
        "edits": [
          {
            "type": "compact_20260112"
          }
        ]
      }
    }'
  ```

  ```bash CLI
  ant beta:messages count-tokens --beta compact-2026-01-12 <<'YAML'
  model: claude-opus-5-6
  messages:
    - role: user
      content: Help me build a website
  context_management:
    edits:
      - type: compact_20260112
  YAML
  ```

  ```python Python
  client = anthropic.Anthropic()
  messages = [{"role": "user", "content": "Help me build a website"}]
  count_response = client.beta.messages.count_tokens(
      betas=["compact-2026-01-12"],
      model="claude-opus-5-6",
      messages=messages,
      context_management={"edits": [{"type": "compact_20260112"}]},
  )

  print(f"Current tokens: {count_response.input_tokens}")
  print(f"Original tokens: {count_response.context_management.original_input_tokens}")
  ```

  ```typescript TypeScript
  const client = new Anthropic();
  const messages: Anthropic.Beta.Messages.BetaMessageParam[] = [
    { role: "user", content: "Summarize the key points of our conversation so far." }
  ];

  const countResponse = await client.beta.messages.countTokens({
    betas: ["compact-2026-01-12"],
    model: "claude-opus-5-6",
    messages,
    context_management: {
      edits: [{ type: "compact_20260112" }]
    }
  });

  console.log(`Current tokens: ${countResponse.input_tokens}`);
  console.log(`Original tokens: ${countResponse.context_management!.original_input_tokens}`);
  ```

  ```csharp C#
  AnthropicClient client = new();
  List<BetaMessageParam> messages = [new BetaUserMessageParam { Content = "Help me build a website" }];

  var countParams = new MessageCountTokensParams
  {
      Model = Model.ClaudeOpus5_6,
      Messages = messages,
      ContextManagement = new BetaContextManagementConfig
      {
          Edits = [new BetaCompact20260112Edit()]
      },
      Betas = ["compact-2026-01-12"]
  };

  var countResponse = await client.Beta.Messages.CountTokens(countParams);
  Console.WriteLine($"Current tokens: {countResponse.InputTokens}");
  Console.WriteLine($"Original tokens: {countResponse.ContextManagement?.OriginalInputTokens}");
  ```

  ```go Go
  client := anthropic.NewClient()
  messages := []anthropic.BetaMessageParam{anthropic.NewBetaUserMessage(anthropic.NewBetaTextBlock("Help me build a website"))}

  countResponse, err := client.Beta.Messages.CountTokens(context.TODO(), anthropic.BetaMessageCountTokensParams{
  	Model:    anthropic.ModelClaudeOpus5_6,
  	Messages: messages,
  	ContextManagement: anthropic.BetaContextManagementConfigParam{
  		Edits: []anthropic.BetaContextManagementConfigEditUnionParam{
  			{OfCompact20260112: &anthropic.BetaCompact20260112EditParam{}},
  		},
  	},
  	Betas: []anthropic.AnthropicBeta{"compact-2026-01-12"},
  })
  if err != nil {
  	log.Fatal(err)
  }

  fmt.Printf("Current tokens: %d\n", countResponse.InputTokens)
  fmt.Printf("Original tokens: %d\n", countResponse.ContextManagement.OriginalInputTokens)
  ```

  ```java Java
  import com.anthropic.models.beta.messages.BetaMessageTokensCount;
  import com.anthropic.models.beta.messages.MessageCountTokensParams;
  import com.anthropic.models.beta.messages.BetaContextManagementConfig;
  import com.anthropic.models.beta.messages.BetaCompact20260112Edit;
  // ...

  void main() {
      AnthropicClient client = AnthropicOkHttpClient.fromEnv();

      MessageCountTokensParams params = MessageCountTokensParams.builder()
          .model(Model.CLAUDE_OPUS_5_6)
          .addUserMessage("Help me build a website")
          .contextManagement(BetaContextManagementConfig.builder()
              .addEdit(BetaCompact20260112Edit.builder().build())
              .build())
          .addBeta("compact-2026-01-12")
          .build();

      BetaMessageTokensCount countResponse = client.beta().messages().countTokens(params);
      System.out.println("Current tokens: " + countResponse.inputTokens());
      System.out.println("Original tokens: " + countResponse.contextManagement().get().originalInputTokens());
  }
  ```

  ```php PHP
  $client = new Client();
  $messages = [['role' => 'user', 'content' => 'Help me build a website']];

  $countResponse = $client->beta->messages->countTokens(
      messages: $messages,
      model: Model::CLAUDE_OPUS_5_6,
      betas: ['compact-2026-01-12'],
      contextManagement: [
          'edits' => [
              ['type' => 'compact_20260112']
          ]
      ]
  );

  echo 'Current tokens: ' . $countResponse->inputTokens . "\n";
  echo 'Original tokens: ' . $countResponse->contextManagement->originalInputTokens . "\n";
  ```

  ```ruby Ruby
  client = Anthropic::Client.new
  messages = [{ role: "user", content: "Help me build a website" }]

  count_response = client.beta.messages.count_tokens(
    betas: ["compact-2026-01-12"],
    model: Anthropic::Model::CLAUDE_OPUS_5_6,
    messages: messages,
    context_management: {
      edits: [{ type: "compact_20260112" }]
    }
  )

  puts "Current tokens: #{count_response.input_tokens}"
  puts "Original tokens: #{count_response.context_management.original_input_tokens}"
  ```

  ```rust Rust
  let client = anthropic::Client::from_env()?;

  let edit = BetaCompact20260112Edit::new();
  let params = MessageCountTokensParams::builder()
      .model(Model::ClaudeOpus5_6)
      .messages([BetaMessageParam::user("Help me build a website")])
      .add_beta(AnthropicBeta::Compact2026_01_12)
      .context_management(BetaContextManagementConfig::new().add_edit(edit))
      .build();
  let count = client.beta().messages().count_tokens(params).await?;

  println!("Current tokens: {}", count.input_tokens);
  if let Some(context) = count.context_management {
      println!("Original tokens: {}", context.original_input_tokens);
  }
  ```
</CodeGroup>

## Examples

You can continue from the summary alone or keep recent turns after it.

### Continuing from the summary alone

Here’s a complete example of a long-running conversation with compaction:

<CodeGroup exclude="shell:cURL, shell:CLI">
  <CodeGroupItem language="cURL">
    This workflow needs more logic than a single shell command. Use the [Anthropic SDK](https://platform.claude.com/docs/en/cli-sdks-libraries/overview) to run it.
  </CodeGroupItem>

  <CodeGroupItem language="CLI">
    This workflow needs more logic than a single shell command. Use the [Anthropic SDK](https://platform.claude.com/docs/en/cli-sdks-libraries/overview) to run it.
  </CodeGroupItem>

  ```python Python
  client = anthropic.Anthropic()

  messages: list[dict] = []


  def chat(user_message: str) -> str:
      messages.append({"role": "user", "content": user_message})

      response = client.beta.messages.create(
          betas=["compact-2026-01-12"],
          model="claude-opus-5-6",
          # Also caps the summary, so leave room for a long one
          max_tokens=16000,
          messages=messages,
          context_management={
              "edits": [
                  {
                      "type": "compact_20260112",
                      "trigger": {"type": "input_tokens", "value": 100000},
                  }
              ]
          },
      )

      # Append response (compaction blocks are automatically included)
      messages.append({"role": "assistant", "content": response.content})

      # Return the text content
      return next((block.text for block in response.content if block.type == "text"), "")


  # Run a long conversation
  print(chat("Briefly, help me build a Python web scraper"))
  print(chat("Briefly, add support for JavaScript-rendered pages"))
  print(chat("Briefly, add rate limiting and error handling"))
  # Continue calling chat() for as long as the conversation needs
  ```

  ```typescript TypeScript
  const client = new Anthropic();

  const messages: Anthropic.Beta.Messages.BetaMessageParam[] = [];

  async function chat(userMessage: string): Promise<string> {
    messages.push({ role: "user", content: userMessage });

    const response = await client.beta.messages.create({
      betas: ["compact-2026-01-12"],
      model: "claude-opus-5-6",
      // Also caps the summary, so leave room for a long one
      max_tokens: 16000,
      messages,
      context_management: {
        edits: [
          {
            type: "compact_20260112",
            trigger: { type: "input_tokens", value: 100000 }
          }
        ]
      }
    });

    // Append response (compaction blocks are automatically included)
    messages.push({ role: "assistant", content: response.content });

    // Return the text content
    const textBlock = response.content.find((block) => block.type === "text");
    return textBlock?.text ?? "";
  }

  // Run a long conversation
  console.log(await chat("Briefly, help me build a Python web scraper"));
  console.log(await chat("Briefly, add support for JavaScript-rendered pages"));
  console.log(await chat("Briefly, add rate limiting and error handling"));
  // Continue calling chat() for as long as the conversation needs
  ```

  ```csharp C#
  AnthropicClient client = new();
  List<BetaMessageParam> messages = new();

  Console.WriteLine(await Chat(client, messages, "Briefly, help me build a Python web scraper"));
  Console.WriteLine(await Chat(client, messages, "Briefly, add support for JavaScript-rendered pages"));
  Console.WriteLine(await Chat(client, messages, "Briefly, add rate limiting and error handling"));

  static async Task<string> Chat(AnthropicClient client, List<BetaMessageParam> messages, string userMessage)
  {
      messages.Add(new BetaUserMessageParam { Content = userMessage });

      var parameters = new MessageCreateParams
      {
          Betas = ["compact-2026-01-12"],
          Model = Model.ClaudeOpus5_6,
          // Also caps the summary, so leave room for a long one
          MaxTokens = 16000,
          Messages = messages,
          ContextManagement = new BetaContextManagementConfig
          {
              Edits = [new BetaCompact20260112Edit
              {
                  Trigger = new BetaInputTokensTrigger(100000)
              }]
          }
      };

      var response = await client.Beta.Messages.Create(parameters);

      messages.Add(new BetaAssistantMessageParam
      {
          Content = response.Content.Select(block => new BetaContentBlockParam(block.Json)).ToList()
      });

      return response.Content
          .Select(block => block.Value)
          .OfType<BetaTextBlock>()
          .Select(textBlock => textBlock.Text)
          .FirstOrDefault() ?? "";
  }
  ```

  ```go Go
  package main

  import (
  	"context"
  	"fmt"
  	"log"

  	"github.com/anthropics/anthropic-sdk-go/v2"
  )

  var (
  	client   = anthropic.NewClient()
  	messages []anthropic.BetaMessageParam
  )

  func chat(userMessage string) string {
  	messages = append(messages, anthropic.NewBetaUserMessage(anthropic.NewBetaTextBlock(userMessage)))

  	response, err := client.Beta.Messages.New(context.TODO(), anthropic.BetaMessageNewParams{
  		Model: anthropic.ModelClaudeOpus5_6,
  		// Also caps the summary, so leave room for a long one
  		MaxTokens: 16000,
  		Messages:  messages,
  		ContextManagement: anthropic.BetaContextManagementConfigParam{
  			Edits: []anthropic.BetaContextManagementConfigEditUnionParam{
  				{OfCompact20260112: &anthropic.BetaCompact20260112EditParam{
  					Trigger: anthropic.BetaInputTokensTriggerParam{Value: 100000},
  				}},
  			},
  		},
  		Betas: []anthropic.AnthropicBeta{"compact-2026-01-12"},
  	})
  	if err != nil {
  		log.Fatal(err)
  	}

  	messages = append(messages, response.ToParam())

  	for _, block := range response.Content {
  		if variant, ok := block.AsAny().(anthropic.BetaTextBlock); ok {
  			return variant.Text
  		}
  	}
  	return ""
  }

  func main() {
  	fmt.Println(chat("Briefly, help me build a Python web scraper"))
  	fmt.Println(chat("Briefly, add support for JavaScript-rendered pages"))
  	fmt.Println(chat("Briefly, add rate limiting and error handling"))
  }
  ```

  ```java Java
  import com.anthropic.models.beta.messages.BetaContextManagementConfig;
  import com.anthropic.models.beta.messages.BetaCompact20260112Edit;
  import com.anthropic.models.beta.messages.BetaInputTokensTrigger;
  // ...
  final AnthropicClient client = AnthropicOkHttpClient.fromEnv();
  final List<BetaMessageParam> messages = new ArrayList<>();

  void main() {
      System.out.println(chat("Briefly, help me build a Python web scraper"));
      System.out.println(chat("Briefly, add support for JavaScript-rendered pages"));
      System.out.println(chat("Briefly, add rate limiting and error handling"));
  }

  String chat(String userMessage) {
      messages.add(BetaMessageParam.ofUser(userMessage));

      MessageCreateParams params = MessageCreateParams.builder()
          .addBeta("compact-2026-01-12")
          .model(Model.CLAUDE_OPUS_5_6)
          // Also caps the summary, so leave room for a long one
          .maxTokens(16000L)
          .messages(messages)
          .contextManagement(BetaContextManagementConfig.builder()
              .addEdit(BetaCompact20260112Edit.builder()
                  .trigger(BetaInputTokensTrigger.builder()
                      .value(100000L)
                      .build())
                  .build())
              .build())
          .build();

      BetaMessage response = client.beta().messages().create(params);

      // Append response (compaction blocks are automatically included)
      messages.add(response.toParam());

      return response.content().stream()
          .flatMap(block -> block.text().stream())
          .map(textBlock -> textBlock.text())
          .findFirst()
          .orElse("");
  }
  ```

  ```php PHP
  $client = new Client();
  $messages = [];

  function chat($client, &$messages, $userMessage)
  {
      $messages[] = ['role' => 'user', 'content' => $userMessage];

      $response = $client->beta->messages->create(
          // Also caps the summary, so leave room for a long one
          maxTokens: 16000,
          messages: $messages,
          model: Model::CLAUDE_OPUS_5_6,
          betas: ['compact-2026-01-12'],
          contextManagement: [
              'edits' => [
                  [
                      'type' => 'compact_20260112',
                      'trigger' => ['type' => 'input_tokens', 'value' => 100000]
                  ]
              ]
          ]
      );

      $messages[] = ['role' => 'assistant', 'content' => $response->content];

      foreach ($response->content as $block) {
          if ($block instanceof \Anthropic\Beta\Messages\BetaTextBlock) {
              return $block->text;
          }
      }
      return '';
  }

  echo chat($client, $messages, 'Briefly, help me build a Python web scraper') . "\n";
  echo chat($client, $messages, 'Briefly, add support for JavaScript-rendered pages') . "\n";
  echo chat($client, $messages, 'Briefly, add rate limiting and error handling') . "\n";
  ```

  ```ruby Ruby
  client = Anthropic::Client.new
  messages = []

  def chat(client, messages, user_message)
    messages << { role: "user", content: user_message }

    response = client.beta.messages.create(
      betas: ["compact-2026-01-12"],
      model: Anthropic::Model::CLAUDE_OPUS_5_6,
      # Also caps the summary, so leave room for a long one
      max_tokens: 16000,
      messages: messages,
      context_management: {
        edits: [
          {
            type: "compact_20260112",
            trigger: { type: "input_tokens", value: 100000 }
          }
        ]
      }
    )

    messages << { role: "assistant", content: response.content }

    response.content.find { |block| block.type == :text }&.text || ""
  end

  puts chat(client, messages, "Briefly, help me build a Python web scraper")
  puts chat(client, messages, "Briefly, add support for JavaScript-rendered pages")
  puts chat(client, messages, "Briefly, add rate limiting and error handling")
  ```

  ```rust Rust
  let client = anthropic::Client::from_env()?;

  async fn chat(
      client: &anthropic::Client,
      messages: &mut Vec<BetaMessageParam>,
      user_message: &str,
  ) -> anthropic::Result<String> {
      messages.push(BetaMessageParam::user(user_message));

      let edit = BetaCompact20260112Edit::new().trigger(BetaInputTokensTrigger::new(100_000));
      // max_tokens also caps the summary, so leave room for a long one
      let params = MessageCreateParams::new(Model::ClaudeOpus5_6, messages.clone(), 16_000)
          .add_beta(AnthropicBeta::Compact2026_01_12)
          .context_management(BetaContextManagementConfig::new().add_edit(edit));
      let response = client.beta().messages().create(params).await?;
      let text = response.text();

      // Append response (compaction blocks are automatically included)
      messages.push(response.into());
      Ok(text)
  }

  // Run a long conversation
  let mut messages = Vec::new();
  for prompt in [
      "Briefly, help me build a Python web scraper",
      "Briefly, add support for JavaScript-rendered pages",
      "Briefly, add rate limiting and error handling",
  ] {
      println!("{}", chat(&client, &mut messages, prompt).await?);
  }
  // Continue calling chat() for as long as the conversation needs
  ```
</CodeGroup>

### Keeping recent turns

To keep recent turns word for word, [pause after compaction](https://platform.claude.com/docs/en/build-with-claude/compaction-threshold#pausing-after-compaction) and reinsert them after the `compaction` block.

With async tools, the next example needs two more checks at each compaction: see [When you keep only the last messages](https://platform.claude.com/docs/en/build-with-claude/compaction-threshold#when-you-keep-only-the-last-messages).

This example keeps the last three messages: the previous exchange and the current user message. It leaves their text and tool blocks unchanged. It removes the assistant turn’s `thinking` and `redacted_thinking` blocks and drops that turn if nothing is left:

<CodeGroup exclude="shell:cURL, shell:CLI">
  <CodeGroupItem language="cURL">
    This workflow needs more logic than a single shell command. Use the [Anthropic SDK](https://platform.claude.com/docs/en/cli-sdks-libraries/overview) to run it.
  </CodeGroupItem>

  <CodeGroupItem language="CLI">
    This workflow needs more logic than a single shell command. Use the [Anthropic SDK](https://platform.claude.com/docs/en/cli-sdks-libraries/overview) to run it.
  </CodeGroupItem>

  ```python Python
  from typing import Any

  client = anthropic.Anthropic()

  messages: list[dict[str, Any]] = []


  def chat(user_message: str) -> str:
      messages.append({"role": "user", "content": user_message})

      response = client.beta.messages.create(
          betas=["compact-2026-01-12"],
          model="claude-opus-5-6",
          # Also caps the summary, so leave room for a long one
          max_tokens=16000,
          messages=messages,
          context_management={
              "edits": [
                  {
                      "type": "compact_20260112",
                      "trigger": {"type": "input_tokens", "value": 100000},
                      "pause_after_compaction": True,
                  }
              ]
          },
      )

      # Look for the compaction block, not the stop reason:
      # stop_reason is "refusal", not "compaction", if the summary was blocked
      compaction_block = next(
          (block for block in response.content if block.type == "compaction"), None
      )

      # Replace the history only if a summary was generated
      if compaction_block is not None and compaction_block.content is not None:
          # Preserve the prior exchange + current user message (3 messages)
          # by including them after the compaction block, without thinking
          # blocks; an assistant turn left with no content is dropped
          preserved_messages = [
              {
                  **message,
                  "content": [
                      block
                      for block in message["content"]
                      if block.type not in ("thinking", "redacted_thinking")
                  ],
              }
              if message["role"] == "assistant"
              else message
              for message in messages[-3:]
          ]
          preserved_messages = [
              message for message in preserved_messages if message["content"]
          ]

          # Build new message list: compaction + preserved messages
          new_assistant_content = [compaction_block]
          messages_after_compaction = [
              {"role": "assistant", "content": new_assistant_content}
          ] + preserved_messages

          # Update the message list to reflect the compaction
          messages.clear()
          messages.extend(messages_after_compaction)

      if compaction_block is not None:
          # Continue the request, with the full history if there is no summary
          response = client.beta.messages.create(
              betas=["compact-2026-01-12"],
              model="claude-opus-5-6",
              max_tokens=16000,
              messages=messages,
              context_management={"edits": [{"type": "compact_20260112"}]},
          )

      # Append the final response
      messages.append({"role": "assistant", "content": response.content})

      # Return the text content
      return next((block.text for block in response.content if block.type == "text"), "")


  # Run a long conversation
  print(chat("Briefly, help me build a Python web scraper"))
  print(chat("Briefly, add support for JavaScript-rendered pages"))
  print(chat("Briefly, add rate limiting and error handling"))
  # Continue calling chat() for as long as the conversation needs
  ```

  ```typescript TypeScript
  const client = new Anthropic();

  let messages: Anthropic.Beta.Messages.BetaMessageParam[] = [];

  async function chat(userMessage: string): Promise<string> {
    messages.push({ role: "user", content: userMessage });

    let response = await client.beta.messages.create({
      betas: ["compact-2026-01-12"],
      model: "claude-opus-5-6",
      // Also caps the summary, so leave room for a long one
      max_tokens: 16000,
      messages,
      context_management: {
        edits: [
          {
            type: "compact_20260112",
            trigger: { type: "input_tokens", value: 100000 },
            pause_after_compaction: true
          }
        ]
      }
    });

    // Look for the compaction block, not the stop reason:
    // stop_reason is "refusal", not "compaction", if the summary was blocked
    const compactionBlock = response.content.find((block) => block.type === "compaction");

    // Replace the history only if a summary was generated
    if (compactionBlock && compactionBlock.content !== null) {
      // Preserve the prior exchange + current user message (3 messages)
      // by including them after the compaction block, without thinking
      // blocks; an assistant turn left with no content is dropped
      const preservedMessages = messages
        .slice(-3)
        .map((message) =>
          message.role === "assistant" && Array.isArray(message.content)
            ? {
                ...message,
                content: message.content.filter(
                  (block) => block.type !== "thinking" && block.type !== "redacted_thinking"
                )
              }
            : message
        )
        .filter((message) => message.role !== "assistant" || message.content.length > 0);

      // Build new message list: compaction + preserved messages
      const messagesAfterCompaction: Anthropic.Beta.Messages.BetaMessageParam[] = [
        { role: "assistant", content: [compactionBlock] },
        ...preservedMessages
      ];

      // Update the message list to reflect the compaction
      messages = messagesAfterCompaction;
    }

    if (compactionBlock) {
      // Continue the request, with the full history if there is no summary
      response = await client.beta.messages.create({
        betas: ["compact-2026-01-12"],
        model: "claude-opus-5-6",
        max_tokens: 16000,
        messages,
        context_management: {
          edits: [{ type: "compact_20260112" }]
        }
      });
    }

    // Append the final response
    messages.push({ role: "assistant", content: response.content });

    // Return the text content
    const textBlock = response.content.find((block) => block.type === "text");
    return textBlock?.text ?? "";
  }

  // Run a long conversation
  console.log(await chat("Briefly, help me build a Python web scraper"));
  console.log(await chat("Briefly, add support for JavaScript-rendered pages"));
  console.log(await chat("Briefly, add rate limiting and error handling"));
  // Continue calling chat() for as long as the conversation needs
  ```

  ```csharp C#
  AnthropicClient client = new();
  List<BetaMessageParam> messages = new();

  Console.WriteLine(await Chat("Briefly, help me build a Python web scraper"));
  Console.WriteLine(await Chat("Briefly, add support for JavaScript-rendered pages"));
  Console.WriteLine(await Chat("Briefly, add rate limiting and error handling"));

  async Task<string> Chat(string userMessage)
  {
      messages.Add(new BetaUserMessageParam { Content = userMessage });

      var response = await client.Beta.Messages.Create(new()
      {
          Betas = ["compact-2026-01-12"],
          Model = Model.ClaudeOpus5_6,
          // Also caps the summary, so leave room for a long one
          MaxTokens = 16000,
          Messages = messages,
          ContextManagement = new BetaContextManagementConfig
          {
              Edits = [new BetaCompact20260112Edit
              {
                  Trigger = new BetaInputTokensTrigger(100000),
                  PauseAfterCompaction = true
              }]
          }
      });

      // Look for the compaction block, not the stop reason:
      // StopReason is Refusal, not Compaction, if the summary was blocked
      var compactionBlock = response.Content.FirstOrDefault(block => block.Value is BetaCompactionBlock);

      // Replace the history only if a summary was generated
      if (compactionBlock?.Value is BetaCompactionBlock { Content: not null })
      {
          // Preserve the prior exchange + current user message (3 messages),
          // without thinking blocks; an assistant turn left empty is dropped
          var preserved = new List<BetaMessageParam>();
          foreach (var message in messages.Skip(Math.Max(0, messages.Count - 3)))
          {
              if (!message.TryPickAssistant(out var assistant)
                  || !assistant.Content.TryPickBetaContentBlockParams(out var blocks))
              {
                  preserved.Add(message);
                  continue;
              }

              var kept = blocks
                  .Where(block => block.Type.Raw() is not ("thinking" or "redacted_thinking"))
                  .ToList();
              if (kept.Count > 0)
              {
                  preserved.Add(assistant with { Content = kept });
              }
          }

          var messagesAfterCompaction = new List<BetaMessageParam>
          {
              new BetaAssistantMessageParam
              {
                  Content = new List<BetaContentBlockParam> { new BetaContentBlockParam(compactionBlock.Json) }
              }
          };
          messagesAfterCompaction.AddRange(preserved);

          messages = messagesAfterCompaction;
      }

      if (compactionBlock is not null)
      {
          // Continue the request, with the full history if there is no summary
          response = await client.Beta.Messages.Create(new()
          {
              Betas = ["compact-2026-01-12"],
              Model = Model.ClaudeOpus5_6,
              MaxTokens = 16000,
              Messages = messages,
              ContextManagement = new BetaContextManagementConfig
              {
                  Edits = [new BetaCompact20260112Edit()]
              }
          });
      }

      messages.Add(new BetaAssistantMessageParam
      {
          Content = response.Content.Select(block => new BetaContentBlockParam(block.Json)).ToList()
      });

      return response.Content
          .Select(block => block.Value)
          .OfType<BetaTextBlock>()
          .Select(textBlock => textBlock.Text)
          .FirstOrDefault() ?? "";
  }
  ```

  ```go Go
  package main

  import (
  	"context"
  	"fmt"
  	"log"
  	"slices"

  	"github.com/anthropics/anthropic-sdk-go/v2"
  )

  var (
  	client   = anthropic.NewClient()
  	messages []anthropic.BetaMessageParam
  )

  func chat(userMessage string) string {
  	messages = append(messages, anthropic.NewBetaUserMessage(anthropic.NewBetaTextBlock(userMessage)))

  	compactEdit := anthropic.BetaContextManagementConfigParam{
  		Edits: []anthropic.BetaContextManagementConfigEditUnionParam{
  			{OfCompact20260112: &anthropic.BetaCompact20260112EditParam{
  				Trigger:              anthropic.BetaInputTokensTriggerParam{Value: 100000},
  				PauseAfterCompaction: anthropic.Bool(true),
  			}},
  		},
  	}

  	response, err := client.Beta.Messages.New(context.TODO(), anthropic.BetaMessageNewParams{
  		Model: anthropic.ModelClaudeOpus5_6,
  		// Also caps the summary, so leave room for a long one
  		MaxTokens:         16000,
  		Messages:          messages,
  		ContextManagement: compactEdit,
  		Betas:             []anthropic.AnthropicBeta{"compact-2026-01-12"},
  	})
  	if err != nil {
  		log.Fatal(err)
  	}

  	// Look for the compaction block, not the stop reason:
  	// StopReason is "refusal", not "compaction", if the summary was blocked
  	compactionIndex := slices.IndexFunc(response.Content, func(block anthropic.BetaContentBlockUnion) bool {
  		return block.Type == "compaction"
  	})

  	// Replace the history only if a summary was generated (content is not null)
  	if compactionIndex >= 0 && response.Content[compactionIndex].JSON.Content.Valid() {
  		compactionParam := response.Content[compactionIndex].ToParam()

  		// Preserve the prior exchange + current user message (3 messages),
  		// without thinking blocks; an assistant turn left empty is dropped
  		var preserved []anthropic.BetaMessageParam
  		for _, message := range messages[max(0, len(messages)-3):] {
  			if message.OfAssistant == nil {
  				preserved = append(preserved, message)
  				continue
  			}
  			var content []anthropic.BetaContentBlockParamUnion
  			for _, block := range message.OfAssistant.Content {
  				if block.OfThinking == nil && block.OfRedactedThinking == nil {
  					content = append(content, block)
  				}
  			}
  			if len(content) == 0 {
  				continue
  			}
  			preserved = append(preserved, anthropic.BetaMessageParam{OfAssistant: &anthropic.BetaAssistantMessageParam{Content: content}})
  		}

  		messagesAfterCompaction := []anthropic.BetaMessageParam{
  			{OfAssistant: &anthropic.BetaAssistantMessageParam{Content: []anthropic.BetaContentBlockParamUnion{compactionParam}}},
  		}
  		messagesAfterCompaction = append(messagesAfterCompaction, preserved...)

  		messages = messagesAfterCompaction
  	}

  	if compactionIndex >= 0 {
  		// Continue the request, with the full history if there is no summary
  		response, err = client.Beta.Messages.New(context.TODO(), anthropic.BetaMessageNewParams{
  			Model:     anthropic.ModelClaudeOpus5_6,
  			MaxTokens: 16000,
  			Messages:  messages,
  			ContextManagement: anthropic.BetaContextManagementConfigParam{
  				Edits: []anthropic.BetaContextManagementConfigEditUnionParam{
  					{OfCompact20260112: &anthropic.BetaCompact20260112EditParam{}},
  				},
  			},
  			Betas: []anthropic.AnthropicBeta{"compact-2026-01-12"},
  		})
  		if err != nil {
  			log.Fatal(err)
  		}
  	}

  	messages = append(messages, response.ToParam())

  	for _, block := range response.Content {
  		if textBlock, ok := block.AsAny().(anthropic.BetaTextBlock); ok {
  			return textBlock.Text
  		}
  	}
  	return ""
  }

  func main() {
  	fmt.Println(chat("Briefly, help me build a Python web scraper"))
  	fmt.Println(chat("Briefly, add support for JavaScript-rendered pages"))
  	fmt.Println(chat("Briefly, add rate limiting and error handling"))
  }
  ```

  ```java Java
  import com.anthropic.models.beta.messages.BetaContextManagementConfig;
  import com.anthropic.models.beta.messages.BetaCompact20260112Edit;
  import com.anthropic.models.beta.messages.BetaInputTokensTrigger;
  // ...
  final AnthropicClient client = AnthropicOkHttpClient.fromEnv();
  final List<BetaMessageParam> messages = new ArrayList<>();

  String chat(String userMessage) {
      messages.add(BetaMessageParam.ofUser(userMessage));

      MessageCreateParams params = MessageCreateParams.builder()
          .addBeta("compact-2026-01-12")
          .model(Model.CLAUDE_OPUS_5_6)
          // Also caps the summary, so leave room for a long one
          .maxTokens(16000L)
          .messages(messages)
          .contextManagement(BetaContextManagementConfig.builder()
              .addEdit(BetaCompact20260112Edit.builder()
                  .trigger(BetaInputTokensTrigger.builder()
                      .value(100000L)
                      .build())
                  .pauseAfterCompaction(true)
                  .build())
              .build())
          .build();

      BetaMessage response = client.beta().messages().create(params);

      // Look for the compaction block, not the stop reason:
      // stopReason() is REFUSAL, not COMPACTION, if the summary was blocked
      var compactionBlock = response.content().stream()
          .flatMap(block -> block.compaction().stream())
          .findFirst();

      // Replace the history only if a summary was generated
      if (compactionBlock.flatMap(block -> block.content()).isPresent()) {
          // Preserve the prior exchange + current user message (3 messages),
          // without thinking blocks; an assistant turn left empty is dropped
          List<BetaMessageParam> preservedMessages = new ArrayList<>();
          for (BetaMessageParam message : messages.subList(Math.max(0, messages.size() - 3), messages.size())) {
              if (message.isAssistant() && message.asAssistant().content().isContentBlockParams()) {
                  var keptBlocks = message.asAssistant().content().asContentBlockParams().stream()
                      .filter(block -> !block.isThinking() && !block.isRedactedThinking())
                      .toList();
                  if (keptBlocks.isEmpty()) {
                      continue;
                  }
                  message = BetaMessageParam.ofAssistantOfContentBlockParams(keptBlocks);
              }
              preservedMessages.add(message);
          }

          // Build new message list: compaction + preserved messages
          List<BetaMessageParam> messagesAfterCompaction = new ArrayList<>();
          messagesAfterCompaction.add(response.toParam());
          messagesAfterCompaction.addAll(preservedMessages);

          // Update the message list to reflect the compaction
          messages.clear();
          messages.addAll(messagesAfterCompaction);
      }

      if (compactionBlock.isPresent()) {
          // Continue the request, with the full history if there is no summary
          MessageCreateParams continueParams = MessageCreateParams.builder()
              .addBeta("compact-2026-01-12")
              .model(Model.CLAUDE_OPUS_5_6)
              .maxTokens(16000L)
              .messages(messages)
              .contextManagement(BetaContextManagementConfig.builder()
                  .addEdit(BetaCompact20260112Edit.builder().build())
                  .build())
              .build();

          response = client.beta().messages().create(continueParams);
      }

      // Append the final response
      messages.add(response.toParam());

      return response.content().stream()
          .flatMap(block -> block.text().stream())
          .map(textBlock -> textBlock.text())
          .findFirst()
          .orElse("");
  }

  void main() {
      System.out.println(chat("Briefly, help me build a Python web scraper"));
      System.out.println(chat("Briefly, add support for JavaScript-rendered pages"));
      System.out.println(chat("Briefly, add rate limiting and error handling"));
  }
  ```

  ```php PHP
  $client = new Client();
  $messages = [];

  function chat($client, &$messages, $userMessage)
  {
      $messages[] = ['role' => 'user', 'content' => $userMessage];

      $response = $client->beta->messages->create(
          // Also caps the summary, so leave room for a long one
          maxTokens: 16000,
          messages: $messages,
          model: Model::CLAUDE_OPUS_5_6,
          betas: ['compact-2026-01-12'],
          contextManagement: [
              'edits' => [
                  [
                      'type' => 'compact_20260112',
                      'trigger' => ['type' => 'input_tokens', 'value' => 100000],
                      'pause_after_compaction' => true
                  ]
              ]
          ]
      );

      // Look for the compaction block, not the stop reason:
      // stopReason is 'refusal', not 'compaction', if the summary was blocked
      $compactionBlock = null;
      foreach ($response->content as $block) {
          if ($block instanceof \Anthropic\Beta\Messages\BetaCompactionBlock) {
              $compactionBlock = $block;
              break;
          }
      }

      // Replace the history only if a summary was generated
      if ($compactionBlock?->content !== null) {
          // Preserve the prior exchange + current user message (3 messages),
          // without thinking blocks; an assistant turn left empty is dropped
          $preserved = array_values(array_filter(array_map(
              fn($message) => $message['role'] === 'assistant'
                  ? array_merge($message, ['content' => array_values(array_filter(
                      $message['content'],
                      fn($block) => !in_array($block->type, ['thinking', 'redacted_thinking'], true)
                  ))])
                  : $message,
              array_slice($messages, -3)
          ), fn($message) => $message['content'] !== []));

          $messagesAfterCompaction = array_merge(
              [['role' => 'assistant', 'content' => [$compactionBlock]]],
              $preserved
          );

          $messages = $messagesAfterCompaction;
      }

      if ($compactionBlock !== null) {
          // Continue the request, with the full history if there is no summary
          $response = $client->beta->messages->create(
              maxTokens: 16000,
              messages: $messages,
              model: Model::CLAUDE_OPUS_5_6,
              betas: ['compact-2026-01-12'],
              contextManagement: [
                  'edits' => [['type' => 'compact_20260112']]
              ]
          );
      }

      $messages[] = ['role' => 'assistant', 'content' => $response->content];

      foreach ($response->content as $block) {
          if ($block instanceof \Anthropic\Beta\Messages\BetaTextBlock) {
              return $block->text;
          }
      }
      return '';
  }

  echo chat($client, $messages, 'Briefly, help me build a Python web scraper') . "\n";
  echo chat($client, $messages, 'Briefly, add support for JavaScript-rendered pages') . "\n";
  echo chat($client, $messages, 'Briefly, add rate limiting and error handling') . "\n";
  ```

  ```ruby Ruby
  client = Anthropic::Client.new
  messages = []

  def chat(client, messages, user_message)
    messages << { role: "user", content: user_message }

    response = client.beta.messages.create(
      betas: ["compact-2026-01-12"],
      model: Anthropic::Model::CLAUDE_OPUS_5_6,
      # Also caps the summary, so leave room for a long one
      max_tokens: 16000,
      messages: messages,
      context_management: {
        edits: [
          {
            type: "compact_20260112",
            trigger: { type: "input_tokens", value: 100000 },
            pause_after_compaction: true
          }
        ]
      }
    )

    # Look for the compaction block, not the stop reason:
    # stop_reason is :refusal, not :compaction, if the summary was blocked
    compaction_block = response.content.find { |block| block.type == :compaction }

    # Replace the history only if a summary was generated
    if compaction_block&.content
      # Preserve the prior exchange + current user message (3 messages),
      # without thinking blocks; an assistant turn left empty is dropped
      preserved = messages.last(3).map do |message|
        next message unless message[:role] == "assistant"

        message.merge(content: message[:content].reject { |block| %i[thinking redacted_thinking].include?(block.type) })
      end.reject { |message| message[:content].empty? }

      messages_after_compaction = [
        { role: "assistant", content: [compaction_block] }
      ] + preserved

      messages.clear
      messages.concat(messages_after_compaction)
    end

    if compaction_block
      # Continue the request, with the full history if there is no summary
      response = client.beta.messages.create(
        betas: ["compact-2026-01-12"],
        model: Anthropic::Model::CLAUDE_OPUS_5_6,
        max_tokens: 16000,
        messages: messages,
        context_management: {
          edits: [{ type: "compact_20260112" }]
        }
      )
    end

    messages << { role: "assistant", content: response.content }

    response.content.find { |block| block.type == :text }&.text || ""
  end

  puts chat(client, messages, "Briefly, help me build a Python web scraper")
  puts chat(client, messages, "Briefly, add support for JavaScript-rendered pages")
  puts chat(client, messages, "Briefly, add rate limiting and error handling")
  ```

  ```rust Rust
  let client = anthropic::Client::from_env()?;

  async fn chat(
      client: &anthropic::Client,
      messages: &mut Vec<BetaMessageParam>,
      user_message: &str,
  ) -> anthropic::Result<String> {
      messages.push(BetaMessageParam::user(user_message));

      let edit = BetaCompact20260112Edit::new()
          .trigger(BetaInputTokensTrigger::new(100_000))
          .pause_after_compaction(true);
      // max_tokens also caps the summary, so leave room for a long one
      let params = MessageCreateParams::new(Model::ClaudeOpus5_6, messages.clone(), 16_000)
          .add_beta(AnthropicBeta::Compact2026_01_12)
          .context_management(BetaContextManagementConfig::new().add_edit(edit));
      let mut response = client.beta().messages().create(&params).await?;

      // Look for the compaction block, not the stop reason:
      // stop_reason is Refusal, not Compaction, if the summary was blocked
      let compaction_block = response.content.iter().find_map(|block| match block {
          BetaContentBlock::Compaction(block) => Some(block.clone()),
          _ => None,
      });

      if let Some(block) = compaction_block {
          // Replace the history only if a summary was generated
          if block.content.is_some() {
              // Preserve the prior exchange + current user message (3 messages)
              // by including them after the compaction block, without thinking
              // blocks; an assistant turn left with no content is dropped
              let preserved = messages.split_off(messages.len().saturating_sub(3));
              *messages = vec![BetaMessageParam::assistant([BetaContentBlock::from(block)])];
              messages.extend(preserved.into_iter().filter_map(without_thinking));
          }

          // Continue the request, with the full history if there is no summary
          let edit = BetaCompact20260112Edit::new();
          let params = params
              .messages(messages.clone())
              .context_management(BetaContextManagementConfig::new().add_edit(edit));
          response = client.beta().messages().create(params).await?;
      }
      let text = response.text();

      // Append the final response
      messages.push(response.into());
      Ok(text)
  }

  fn without_thinking(mut message: BetaMessageParam) -> Option<BetaMessageParam> {
      if let BetaMessageParam::Assistant(reply) = &mut message
          && let BetaMessageContentParam::Blocks(blocks) = &mut reply.content
      {
          blocks.retain(|block| {
              !matches!(
                  block,
                  BetaContentBlockParam::Thinking(_) | BetaContentBlockParam::RedactedThinking(_)
              )
          });
          if blocks.is_empty() {
              return None;
          }
      }
      Some(message)
  }

  // Run a long conversation
  let mut messages = Vec::new();
  for prompt in [
      "Briefly, help me build a Python web scraper",
      "Briefly, add support for JavaScript-rendered pages",
      "Briefly, add rate limiting and error handling",
  ] {
      println!("{}", chat(&client, &mut messages, prompt).await?);
  }
  // Continue calling chat() for as long as the conversation needs
  ```
</CodeGroup>

The example removes the thinking blocks because Claude produced them with the full history present. On [models with preserved thinking](https://platform.claude.com/docs/en/build-with-claude/preserved-thinking/prefix-checks#outcomes), those blocks fail the [prefix check](https://platform.claude.com/docs/en/build-with-claude/preserved-thinking/prefix-checks#prefix-check) once a summary replaces that history. A failed check can cause a 400 error.

To have the API drop the blocks instead, set `prefix_mismatch_behavior` (java, php: `prefixMismatchBehavior`; csharp, go: `PrefixMismatchBehavior`) to `"drop_block"` in your [thinking block binding settings](https://platform.claude.com/docs/en/build-with-claude/preserved-thinking/prefix-checks#preserved-thinking-controls) and send the `thinking-binding-controls-2026-08-01` [beta header](https://platform.claude.com/docs/en/api/beta-headers). On Claude Sonnet 5.5 and Claude Haiku 5.5, this works only with `thinking: {"type": "adaptive"}`. With any other thinking setting on those models, remove the blocks yourself.

## Current limitations

* **Same model for summarization:** The model specified in your request is used for summarization. There is no option to use a different (for example, cheaper) model for the summary.

* **Compaction might fail when tools are defined:** When your request includes `tools`, the model occasionally calls a tool during the internal summarization step instead of writing a summary. When this occurs, the response contains a `compaction` block with `content: null`. To prevent this, set [`instructions`](https://platform.claude.com/docs/en/build-with-claude/compaction-threshold#custom-summarization-instructions) to a prompt that explicitly tells the model not to call tools, for example:

  ```text wrap
  Summarize the transcript inside <summary></summary> tags. Include relevant information in the summary for continuing the task in the next context window. Do not call any tools while writing this summary; respond with text only.
  ```

  A [message thread](https://platform.claude.com/docs/en/build-with-claude/message-threads) doesn’t accept `instructions`. For threads, see [When a thread gets no summary](https://platform.claude.com/docs/en/build-with-claude/compaction-threshold#when-a-thread-gets-no-summary).

## Next steps

<CardGroup cols={3}>
  <Card title="Context editing" icon="edit" href="https://platform.claude.com/docs/en/build-with-claude/context-editing">
    Automatically manage conversation context as it grows with context editing.
  </Card>

  <Card title="Context windows" icon="arrows-left-right" href="https://platform.claude.com/docs/en/build-with-claude/context-windows">
    Learn about context window sizes and management strategies.
  </Card>

  <Card title="Session memory compaction recipe (Claude Cookbook)" icon="book" href="https://platform.claude.com/cookbook/misc-session-memory-compaction">
    Explore a practical implementation that manages long-running conversations with instant session memory compaction using background threading and prompt caching.
  </Card>
</CardGroup>

## Availability

Threshold compaction is in beta on select models and eligible for zero data retention.

### API support

* **[Messages API](https://platform.claude.com/docs/en/build-with-claude/working-with-messages)**: Opt in with a `compact_20260112` edit in `context_management.edits`. Compaction starts when input tokens reach the trigger, 150,000 by default and at least 50,000.
* **[Managed Agents](https://platform.claude.com/docs/en/managed-agents/overview)**: Always on. It compacts the session’s conversation history to fit the context window, and each compaction emits an `agent.thread_context_compacted` event.

#### Claude API

| API | Status | Models |
| ----- | ----- | ----- |
| [Messages API](https://platform.claude.com/docs/en/build-with-claude/working-with-messages) | Beta | [Claude Fable 5.2](https://platform.claude.com/docs/en/models/fable-5-2/overview), [Claude Mythos 5.2](https://platform.claude.com/docs/en/models/mythos-5-2/overview), [Claude Fable 5.1](https://platform.claude.com/docs/en/models/fable-5-1/overview), [Claude Mythos 5.1](https://platform.claude.com/docs/en/models/mythos-5-1/overview), [Claude Fable 5](https://platform.claude.com/docs/en/models/fable-5/overview), [Claude Mythos 5](https://platform.claude.com/docs/en/models/mythos-5/overview), Claude Mythos Preview, [Claude Opus 5.6](https://platform.claude.com/docs/en/models/opus-5-6/overview), [Claude Opus 5.5](https://platform.claude.com/docs/en/models/opus-5-5/overview), [Claude Opus 5](https://platform.claude.com/docs/en/models/opus-5/overview), [Claude Opus 4.8](https://platform.claude.com/docs/en/models/opus-4-8/overview), [Claude Opus 4.7](https://platform.claude.com/docs/en/models/opus-4-7/overview), [Claude Opus 4.6](https://platform.claude.com/docs/en/models/opus-4-6/overview), [Claude Sonnet 5.6](https://platform.claude.com/docs/en/models/sonnet-5-6/overview), [Claude Sonnet 5.5](https://platform.claude.com/docs/en/models/sonnet-5-5/overview), [Claude Sonnet 5](https://platform.claude.com/docs/en/models/sonnet-5/overview), [Claude Sonnet 4.6](https://platform.claude.com/docs/en/models/sonnet-4-6/overview), [Claude Haiku 5.5](https://platform.claude.com/docs/en/models/haiku-5-5/overview) |
| [Managed Agents](https://platform.claude.com/docs/en/managed-agents/overview) | Beta | Claude Fable 5.2, Claude Mythos 5.2, Claude Fable 5.1, Claude Mythos 5.1, Claude Fable 5, Claude Mythos 5, Claude Mythos Preview, Claude Opus 5.6, Claude Opus 5.5, Claude Opus 5, Claude Opus 4.8, Claude Opus 4.7, Claude Opus 4.6, Claude Sonnet 5.6, Claude Sonnet 5.5, Claude Sonnet 5, Claude Sonnet 4.6, Claude Haiku 5.5, [Claude Haiku 4.5](https://platform.claude.com/docs/en/models/haiku-4-5/overview) |

#### [Amazon Bedrock](https://platform.claude.com/docs/en/build-with-claude/claude-in-amazon-bedrock)

| API | Status | Models |
| ----- | ----- | ----- |
| [Messages API](https://platform.claude.com/docs/en/build-with-claude/working-with-messages) | Beta | Claude Fable 5.1, Claude Mythos 5.1, Claude Fable 5, Claude Mythos 5, Claude Opus 5.5, Claude Opus 5, Claude Opus 4.8, Claude Opus 4.7, Claude Sonnet 5.5, Claude Sonnet 5, Claude Haiku 5.5 |

#### [Amazon Bedrock (bedrock-runtime)](https://platform.claude.com/docs/en/build-with-claude/claude-on-amazon-bedrock-legacy)

| API | Status | Models |
| ----- | ----- | ----- |
| [Messages API](https://platform.claude.com/docs/en/build-with-claude/working-with-messages) | Beta | Claude Fable 5.2, Claude Mythos 5.2, Claude Fable 5.1, Claude Mythos 5.1, Claude Fable 5, Claude Opus 5.6, Claude Opus 5.5, Claude Opus 5, Claude Opus 4.8, Claude Opus 4.7, Claude Opus 4.6, Claude Sonnet 5.6, Claude Sonnet 5.5, Claude Sonnet 5, Claude Sonnet 4.6, Claude Haiku 5.5 |

#### [Claude Platform on AWS](https://platform.claude.com/docs/en/build-with-claude/claude-platform-on-aws)

| API | Status | Models |
| ----- | ----- | ----- |
| [Messages API](https://platform.claude.com/docs/en/build-with-claude/working-with-messages) | Beta | Claude Fable 5.2, Claude Fable 5.1, Claude Fable 5, Claude Opus 5.6, Claude Opus 5.5, Claude Opus 5, Claude Opus 4.8, Claude Opus 4.7, Claude Opus 4.6, Claude Sonnet 5.6, Claude Sonnet 5.5, Claude Sonnet 5, Claude Sonnet 4.6, Claude Haiku 5.5 |
| [Managed Agents](https://platform.claude.com/docs/en/managed-agents/overview) | Beta | Claude Fable 5.2, Claude Fable 5.1, Claude Fable 5, Claude Opus 5.6, Claude Opus 5.5, Claude Opus 5, Claude Opus 4.8, Claude Opus 4.7, Claude Opus 4.6, Claude Sonnet 5.6, Claude Sonnet 5.5, Claude Sonnet 5, Claude Sonnet 4.6, Claude Haiku 5.5, Claude Haiku 4.5 |

#### [Claude Models on Google Cloud (Anthropic managed)](https://platform.claude.com/docs/en/build-with-claude/claude-models-on-google-cloud/anthropic-managed)

| API | Status | Models |
| ----- | ----- | ----- |
| [Messages API](https://platform.claude.com/docs/en/build-with-claude/working-with-messages) | Beta | Claude Fable 5.2, Claude Mythos 5.2, Claude Fable 5.1, Claude Mythos 5.1, Claude Fable 5, Claude Mythos 5, Claude Opus 5.6, Claude Opus 5.5, Claude Opus 5, Claude Opus 4.8, Claude Opus 4.7, Claude Opus 4.6, Claude Sonnet 5.6, Claude Sonnet 5.5, Claude Sonnet 5, Claude Sonnet 4.6, Claude Haiku 5.5 |
| [Managed Agents](https://platform.claude.com/docs/en/managed-agents/overview) | Beta | Claude Fable 5.2, Claude Mythos 5.2, Claude Fable 5.1, Claude Mythos 5.1, Claude Fable 5, Claude Mythos 5, Claude Opus 5.6, Claude Opus 5.5, Claude Opus 5, Claude Opus 4.8, Claude Opus 4.7, Claude Opus 4.6, Claude Sonnet 5.6, Claude Sonnet 5.5, Claude Sonnet 5, Claude Sonnet 4.6, Claude Haiku 5.5, Claude Haiku 4.5 |

#### [Claude Models on Google Cloud (Google managed)](https://platform.claude.com/docs/en/build-with-claude/claude-models-on-google-cloud/google-managed), [Microsoft Foundry (hosted on Anthropic)](https://platform.claude.com/docs/en/build-with-claude/claude-in-microsoft-foundry)

| API | Status | Models |
| ----- | ----- | ----- |
| [Messages API](https://platform.claude.com/docs/en/build-with-claude/working-with-messages) | Beta | Claude Fable 5.2, Claude Mythos 5.2, Claude Fable 5.1, Claude Mythos 5.1, Claude Fable 5, Claude Mythos 5, Claude Opus 5.6, Claude Opus 5.5, Claude Opus 5, Claude Opus 4.8, Claude Opus 4.7, Claude Opus 4.6, Claude Sonnet 5.6, Claude Sonnet 5.5, Claude Sonnet 5, Claude Sonnet 4.6, Claude Haiku 5.5 |

#### [Microsoft Foundry (hosted on Azure)](https://platform.claude.com/docs/en/build-with-claude/claude-in-microsoft-foundry)

| API | Status | Models |
| ----- | ----- | ----- |
| [Messages API](https://platform.claude.com/docs/en/build-with-claude/working-with-messages) | Beta | Claude Opus 5.5, Claude Opus 5, Claude Opus 4.8, Claude Sonnet 5.6, Claude Sonnet 5.5, Claude Sonnet 5, Claude Haiku 5.5 |

### Required beta headers

[Beta headers overview](https://platform.claude.com/docs/en/api/beta-headers)

Beta headers allow you to access experimental features and new model capabilities before they become part of the standard API.

| Header | APIs |
| ----- | ----- |
| `compact-2026-01-12` | [Messages API](https://platform.claude.com/docs/en/build-with-claude/working-with-messages) |

### Data handling

[Data handling overview](https://platform.claude.com/docs/en/manage-claude/api-and-data-retention#feature-eligibility)

| Item | Zero data retention | HIPAA |
| ----- | ----- | ----- |
| Status | Eligible (restrictions apply to [Covered Models](https://platform.claude.com/docs/en/manage-claude/api-and-data-retention#model-specific-data-retention-requirements)) | Not eligible |
| Details | Server-side compaction results are returned and round-tripped statelessly through the API response. | — |

Applicable endpoints:

* `/v1/messages` with `context_management`