---
title: Compaction in the background
url: https://platform.claude.com/docs/en/build-with-claude/compaction-background
description: Request an on-demand compaction summary while the conversation continues on its full history, then swap the block in when it arrives.
featureMetadata:
  status: beta
  betaHeader: compact-2026-09-04
  supportedModels:
    - claude-fable-5-2
    - claude-mythos-5-2
    - claude-fable-5-1
    - claude-mythos-5-1
    - claude-fable-5
    - claude-mythos-5
    - claude-mythos-preview
    - claude-opus-5-6
    - claude-opus-5-5
    - claude-opus-5
    - claude-sonnet-5-6
    - claude-sonnet-5-5
    - claude-sonnet-5
    - claude-haiku-5-5
    - claude-opus-4-8
    - claude-opus-4-7
    - claude-opus-4-6
    - claude-sonnet-4-6
  supportedPlatforms:
    Claude API: beta
    Amazon Bedrock: beta
    Amazon Bedrock (bedrock-runtime):
      availability: beta
      note: Available through the InvokeModel API. Send the beta in the request body, as the `bedrock-runtime` page's [Send a beta through InvokeModel](https://platform.claude.com/docs/en/build-with-claude/claude-on-amazon-bedrock-legacy#send-a-beta-through-invoke-model) section shows.
    Claude Platform on AWS: beta
    Claude Models on Google Cloud (Google managed): beta
    Microsoft Foundry: beta
---

Background compaction, often called async compaction, changes two things in the [compaction loop](https://platform.claude.com/docs/en/build-with-claude/compaction-on-demand#compact-in-a-loop): the compaction request runs while the conversation continues on its full history, and the swap waits until the block arrives. [Continue from the summary](https://platform.claude.com/docs/en/build-with-claude/compaction-on-demand#continue-from-the-summary) and [Handle a missing summary or an error](https://platform.claude.com/docs/en/build-with-claude/compaction-on-demand#when-no-summary-comes-back) apply unchanged.

## How the swap works while work continues

The compaction request and the block it returns are the same as in the loop. Your history grows between sending the request and using its result, and the swap must leave that growth in place.

1. Send the [compaction request](https://platform.claude.com/docs/en/build-with-claude/compaction-on-demand#request-a-summary) with your history as it stands, and record how many messages it held.
2. While that request runs, keep the conversation going on the full history. Append each new turn, don’t edit anything already in the history, and don’t start another compaction request until this one is swapped in or has failed.
3. When the response arrives with `stop_reason` `"compaction"`, drop exactly the messages you sent from the front of your history and put the returned message in their place. Every turn appended since step 1 stays after it.
4. Send the swapped history on the first request after the block arrives, so that thinking produced while the summary was being written stays valid.

For example, if the compaction request held messages 1 to 5 and the conversation gained messages 6 to 8 while it ran, after the swap your history is the block followed by messages 6 to 8.

<Frame>
  ![Messages 6 to 8 join the full history while messages 1 to 5 are summarized; the arriving block then replaces messages 1 to 5](https://platform.claude.com/docs/images/compaction-background-timeline.svg)

  * The message history at three moments
    * Request sent
      * messages 1–5
      * Messages of the request
        * 1
        * 2
        * 3
        * 4
        * 5
    * While it runs
      * 6–8 arrive
      * History while the request runs
        * 1
        * 2
        * 3
        * 4
        * 5
        * 6
        * 7
        * 8
      * In the background
        * compaction request: 1–5
    * After the swap
      * block, then 6–8
      * History after the swap
        * compaction block
        * 6
        * 7
        * 8
</Frame>

If the response has any other `stop_reason`, no summary was produced, which counts as a failure in step 2. Keep the full history; [Handle a missing summary or an error](https://platform.claude.com/docs/en/build-with-claude/compaction-on-demand#when-no-summary-comes-back) lists the causes and what to do for each.

## Request the summary in the background

The compaction request counts against your rate limits like any other request, and while it runs your application has two requests open at once. The conversation keeps growing on its full history until the swap, so start the compaction request while the context window still has room for the turns that arrive meanwhile.

The following program is the loop from [Compact in a loop](https://platform.claude.com/docs/en/build-with-claude/compaction-on-demand#compact-in-a-loop) with the compaction request taken off the conversation’s path. The highlighted lines show where it differs from the loop, and the following list takes them in the order the program runs them.

<CodeGroup exclude="shell:cURL, shell:CLI, php">
  <CodeGroupItem language="cURL">
    This workflow needs more logic than a single shell command. Use the Anthropic SDK to run it.
  </CodeGroupItem>

  <CodeGroupItem language="CLI">
    This workflow needs more logic than a single shell command. Use the Anthropic SDK to run it.
  </CodeGroupItem>

  ```python Python
  from concurrent.futures import Future, ThreadPoolExecutor

  import anthropic
  from anthropic.types.beta import BetaMessage, BetaMessageParam

  client = anthropic.Anthropic()
  executor = ThreadPoolExecutor(max_workers=1)

  # Set this near your real input budget. It is low here so a short conversation compacts.
  COMPACT_AT_TOKENS = 2000
  SYSTEM = "You help design a recipe app's data model. Keep answers short."

  QUESTIONS = [
      "What are the main entities in the data model?",
      "Which fields should Recipe have?",
      "Which fields should Ingredient have?",
      "Which fields should RecipeIngredient have?",
      "Which fields should Step have?",
      "Which indexes should these tables have?",
      "Which fields should be required?",
      "Which fields should have default values?",
  ]


  def swap_in(history: list[BetaMessageParam], summary: BetaMessage, sent: int) -> None:
      if summary.stop_reason == "compaction":
          # Replace exactly the messages the compaction request held.
          # Later turns stay after the block.
          history[:sent] = [{"role": "assistant", "content": summary.content}]
          print(f"Swapped {sent} messages")


  history: list[BetaMessageParam] = []
  pending: Future[BetaMessage] | None = None
  sent = 0
  for turn, question in enumerate(QUESTIONS, start=1):
      if pending is not None and pending.done():
          swap_in(history, pending.result(), sent)
          pending = None

      history.append({"role": "user", "content": question})
      response = client.beta.messages.create(
          model="claude-opus-5-6",
          max_tokens=8192,
          system=SYSTEM,
          betas=["compact-2026-09-04"],
          messages=history,
      )
      history.append({"role": "assistant", "content": response.content})

      # The next request sends this reply too, so count it.
      conversation_tokens = response.usage.input_tokens + response.usage.output_tokens
      if (
          conversation_tokens > COMPACT_AT_TOKENS
          and turn < len(QUESTIONS)
          and pending is None
      ):
          sent = len(history)
          pending = executor.submit(
              client.beta.messages.create,
              model="claude-opus-5-6",
              max_tokens=16000,
              system=SYSTEM,
              betas=["compact-2026-09-04"],
              messages=history.copy(),
              compaction={"type": "summarize"},
          )

  # Swap in a summary that is still on its way before you save
  # or continue the conversation.
  if pending is not None:
      swap_in(history, pending.result(), sent)
  executor.shutdown()
  ```

  ```typescript TypeScript
  const client = new Anthropic();

  // Set this near your real input budget. It is low here so a short conversation compacts.
  const compactAtTokens = 2000;
  const systemPrompt = "You help design a recipe app's data model. Keep answers short.";

  const questions = [
    "What are the main entities in the data model?",
    "Which fields should Recipe have?",
    "Which fields should Ingredient have?",
    "Which fields should RecipeIngredient have?",
    "Which fields should Step have?",
    "Which indexes should these tables have?",
    "Which fields should be required?",
    "Which fields should have default values?"
  ];

  function swapIn(
    history: Anthropic.Beta.Messages.BetaMessageParam[],
    summary: Anthropic.Beta.Messages.BetaMessage,
    sent: number
  ): Anthropic.Beta.Messages.BetaMessageParam[] {
    if (summary.stop_reason !== "compaction") {
      return history;
    }
    console.log(`Swapped ${sent} messages`);
    // Replace exactly the messages the compaction request held. Later turns stay after the block.
    return [{ role: "assistant", content: summary.content }, ...history.slice(sent)];
  }

  let history: Anthropic.Beta.Messages.BetaMessageParam[] = [];
  let pending: Promise<Anthropic.Beta.Messages.BetaMessage> | undefined;
  let settled = false;
  let sent = 0;
  for (const [index, question] of questions.entries()) {
    const turn = index + 1;
    if (pending && settled) {
      history = swapIn(history, await pending, sent);
      pending = undefined;
      settled = false;
    }

    history.push({ role: "user", content: question });
    const response = await client.beta.messages.create({
      model: "claude-opus-5-6",
      max_tokens: 8192,
      system: systemPrompt,
      betas: ["compact-2026-09-04"],
      messages: history
    });
    history.push({ role: "assistant", content: response.content });

    // The next request sends this reply too, so count it.
    const conversationTokens = response.usage.input_tokens + response.usage.output_tokens;
    if (conversationTokens > compactAtTokens && turn < questions.length && !pending) {
      sent = history.length;
      pending = client.beta.messages.create({
        model: "claude-opus-5-6",
        max_tokens: 16000,
        system: systemPrompt,
        betas: ["compact-2026-09-04"],
        messages: [...history],
        compaction: { type: "summarize" }
      });
      // Mark the request settled either way. Awaiting it then returns the summary or throws.
      const markSettled = () => {
        settled = true;
      };
      pending.then(markSettled, markSettled);
    }
  }

  // Swap in a summary that is still on its way before you save or continue the conversation.
  if (pending) {
    history = swapIn(history, await pending, sent);
  }
  ```

  ```csharp C#
  using Anthropic.Models.Beta;
  using Anthropic.Models.Beta.Messages;
  using Model = Anthropic.Models.Messages.Model;

  AnthropicClient client = new();

  // Set this near your real input budget. It is low here so a short conversation compacts.
  const int CompactAtTokens = 2000;
  const string SystemPrompt = "You help design a recipe app's data model. Keep answers short.";

  string[] questions =
  [
      "What are the main entities in the data model?",
      "Which fields should Recipe have?",
      "Which fields should Ingredient have?",
      "Which fields should RecipeIngredient have?",
      "Which fields should Step have?",
      "Which indexes should these tables have?",
      "Which fields should be required?",
      "Which fields should have default values?",
  ];

  static List<BetaMessageParam> SwapIn(List<BetaMessageParam> history, BetaMessage summary, int sent)
  {
      if (summary.StopReason != BetaStopReason.Compaction)
      {
          return history;
      }
      Console.WriteLine($"Swapped {sent} messages");
      // Replace exactly the messages the compaction request held. Later turns stay after the block.
      return
      [
          new BetaAssistantMessageParam
          {
              Content = summary.Content.Select(block => new BetaContentBlockParam(block.Json)).ToList(),
          },
          .. history[sent..],
      ];
  }

  List<BetaMessageParam> history = [];
  Task<BetaMessage>? pending = null;
  var sent = 0;
  foreach (var (index, question) in questions.Index())
  {
      var turn = index + 1;
      if (pending is { IsCompleted: true })
      {
          history = SwapIn(history, await pending, sent);
          pending = null;
      }

      history.Add(new BetaUserMessageParam { Content = question });
      var response = await client.Beta.Messages.Create(new MessageCreateParams
      {
          Model = Model.ClaudeOpus5_6,
          MaxTokens = 8192,
          System = SystemPrompt,
          Betas = [AnthropicBeta.Compact2026_09_04],
          Messages = history,
      });
      history.Add(new BetaAssistantMessageParam
      {
          Content = response.Content.Select(block => new BetaContentBlockParam(block.Json)).ToList(),
      });

      // The next request sends this reply too, so count it.
      var conversationTokens = response.Usage.InputTokens + response.Usage.OutputTokens;
      if (conversationTokens > CompactAtTokens && turn < questions.Length && pending is null)
      {
          sent = history.Count;
          pending = client.Beta.Messages.Create(new MessageCreateParams
          {
              Model = Model.ClaudeOpus5_6,
              MaxTokens = 16000,
              System = SystemPrompt,
              Betas = [AnthropicBeta.Compact2026_09_04],
              Messages = [.. history],
              Compaction = new BetaCompactionConfig(), // type defaults to "summarize"
          });
      }
  }

  // Swap in a summary that is still on its way before you save or continue the conversation.
  if (pending is not null)
  {
      history = SwapIn(history, await pending, sent);
  }
  ```

  ```go Go
  ctx := context.Background()
  client := anthropic.NewClient()

  // Set this near your real input budget. It is low here so a short conversation compacts.
  const compactAtTokens = 2000
  system := []anthropic.BetaTextBlockParam{{Text: "You help design a recipe app's data model. Keep answers short."}}

  questions := []string{
  	"What are the main entities in the data model?",
  	"Which fields should Recipe have?",
  	"Which fields should Ingredient have?",
  	"Which fields should RecipeIngredient have?",
  	"Which fields should Step have?",
  	"Which indexes should these tables have?",
  	"Which fields should be required?",
  	"Which fields should have default values?",
  }

  var history []anthropic.BetaMessageParam
  var pending chan *anthropic.BetaMessage
  var sent int
  swapIn := func(summary *anthropic.BetaMessage) {
  	if summary.StopReason != anthropic.BetaStopReasonCompaction {
  		return
  	}
  	fmt.Printf("Swapped %d messages\n", sent)
  	// Replace exactly the messages the compaction request held. Later turns stay after the block.
  	history = slices.Replace(history, 0, sent, summary.ToParam())
  }

  for i, question := range questions {
  	turn := i + 1
  	// Receiving from a nil channel never succeeds, so this skips when nothing is pending.
  	select {
  	case summary := <-pending:
  		swapIn(summary)
  		pending = nil
  	default:
  	}

  	history = append(history, anthropic.NewBetaUserMessage(anthropic.NewBetaTextBlock(question)))
  	response, err := client.Beta.Messages.New(ctx, anthropic.BetaMessageNewParams{
  		Model:     anthropic.ModelClaudeOpus5_6,
  		MaxTokens: 8192,
  		System:    system,
  		Betas:     []anthropic.AnthropicBeta{anthropic.AnthropicBetaCompact2026_09_04},
  		Messages:  history,
  	})
  	if err != nil {
  		log.Fatal(err)
  	}
  	history = append(history, response.ToParam())

  	// The next request sends this reply too, so count it.
  	conversationTokens := response.Usage.InputTokens + response.Usage.OutputTokens
  	if conversationTokens > compactAtTokens && turn < len(questions) && pending == nil {
  		sent = len(history)
  		pending = make(chan *anthropic.BetaMessage, 1)
  		go func(messages []anthropic.BetaMessageParam, result chan<- *anthropic.BetaMessage) {
  			summary, err := client.Beta.Messages.New(ctx, anthropic.BetaMessageNewParams{
  				Model:     anthropic.ModelClaudeOpus5_6,
  				MaxTokens: 16000,
  				System:    system,
  				Betas:     []anthropic.AnthropicBeta{anthropic.AnthropicBetaCompact2026_09_04},
  				Messages:  messages,
  				Compaction: anthropic.BetaCompactionConfigUnionParam{
  					OfSummarize: &anthropic.BetaSummarizeCompactionParam{},
  				},
  			})
  			if err != nil {
  				log.Fatal(err)
  			}
  			result <- summary
  		}(slices.Clone(history), pending)
  	}
  }

  // Swap in a summary that is still on its way before you save or continue the conversation.
  if pending != nil {
  	swapIn(<-pending)
  }
  ```

  ```java Java
  import com.anthropic.models.beta.AnthropicBeta;
  import com.anthropic.models.beta.messages.BetaCompactionConfig;
  import com.anthropic.models.beta.messages.BetaMessage;
  import com.anthropic.models.beta.messages.BetaMessageParam;
  import com.anthropic.models.beta.messages.BetaStopReason;
  import com.anthropic.models.beta.messages.MessageCreateParams;

  // Set this near your real input budget. It is low here so a short conversation compacts.
  static final long COMPACT_AT_TOKENS = 2000;
  static final String SYSTEM = "You help design a recipe app's data model. Keep answers short.";

  void swapIn(List<BetaMessageParam> history, BetaMessage summary, int sent) {
      if (!summary.stopReason().map(BetaStopReason.COMPACTION::equals).orElse(false)) {
          return;
      }
      IO.println("Swapped " + sent + " messages");
      // Replace exactly the messages the compaction request held. Later turns stay after the block.
      history.subList(0, sent).clear();
      history.addFirst(summary.toParam());
  }

  void main() {
      var client = AnthropicOkHttpClient.fromEnv();

      var questions = List.of(
          "What are the main entities in the data model?",
          "Which fields should Recipe have?",
          "Which fields should Ingredient have?",
          "Which fields should RecipeIngredient have?",
          "Which fields should Step have?",
          "Which indexes should these tables have?",
          "Which fields should be required?",
          "Which fields should have default values?"
      );

      var history = new ArrayList<BetaMessageParam>();
      CompletableFuture<BetaMessage> pending = null;
      int sent = 0;
      for (int turn = 1; turn <= questions.size(); turn++) {
          if (pending != null && pending.isDone()) {
              swapIn(history, pending.join(), sent);
              pending = null;
          }

          history.add(BetaMessageParam.ofUser(questions.get(turn - 1)));
          var params = MessageCreateParams.builder()
              .model(Model.CLAUDE_OPUS_5_6)
              .maxTokens(8192)
              .system(SYSTEM)
              .addBeta(AnthropicBeta.COMPACT_2026_09_04)
              .messages(history)
              .build();
          var response = client.beta().messages().create(params);
          history.add(response.toParam());

          // The next request sends this reply too, so count it.
          long conversationTokens = response.usage().inputTokens() + response.usage().outputTokens();
          if (conversationTokens > COMPACT_AT_TOKENS && turn < questions.size() && pending == null) {
              sent = history.size();
              var summaryParams = MessageCreateParams.builder()
                  .model(Model.CLAUDE_OPUS_5_6)
                  .maxTokens(16000)
                  .system(SYSTEM)
                  .addBeta(AnthropicBeta.COMPACT_2026_09_04)
                  .messages(List.copyOf(history))
                  .compaction(BetaCompactionConfig.builder().build()) // type defaults to "summarize"
                  .build();
              pending = client.async().beta().messages().create(summaryParams);
          }
      }

      // Swap in a summary that is still on its way before you save or continue the conversation.
      if (pending != null) {
          swapIn(history, pending.join(), sent);
      }
      client.close();
  }
  ```

  <CodeGroupItem language="PHP">
    The PHP SDK sends requests synchronously, so it can’t run the compaction request in the background while the conversation goes on.
  </CodeGroupItem>

  ```ruby Ruby
  client = Anthropic::Client.new

  # Set this near your real input budget. It is low here so a short conversation compacts.
  COMPACT_AT_TOKENS = 2000
  SYSTEM = "You help design a recipe app's data model. Keep answers short."

  questions = [
    "What are the main entities in the data model?",
    "Which fields should Recipe have?",
    "Which fields should Ingredient have?",
    "Which fields should RecipeIngredient have?",
    "Which fields should Step have?",
    "Which indexes should these tables have?",
    "Which fields should be required?",
    "Which fields should have default values?"
  ]

  def swap_in(history, summary, sent)
    return history unless summary.stop_reason == :compaction

    puts "Swapped #{sent} messages"
    # Replace exactly the messages the compaction request held. Later turns stay after the block.
    [{ role: "assistant", content: summary.content }, *history[sent..]]
  end

  history = []
  pending = nil
  sent = 0
  questions.each.with_index(1) do |question, turn|
    if pending && !pending.alive?
      history = swap_in(history, pending.value, sent)
      pending = nil
    end

    history << { role: "user", content: question }
    response = client.beta.messages.create(
      model: Anthropic::Model::CLAUDE_OPUS_5_6,
      max_tokens: 8192,
      system_: SYSTEM,
      betas: [Anthropic::AnthropicBeta::COMPACT_2026_09_04],
      messages: history
    )
    history << { role: "assistant", content: response.content }

    # The next request sends this reply too, so count it.
    conversation_tokens = response.usage.input_tokens + response.usage.output_tokens
    if conversation_tokens > COMPACT_AT_TOKENS && turn < questions.length && pending.nil?
      sent = history.length
      pending = Thread.new(history.dup) do |snapshot|
        client.beta.messages.create(
          model: Anthropic::Model::CLAUDE_OPUS_5_6,
          max_tokens: 16000,
          system_: SYSTEM,
          betas: [Anthropic::AnthropicBeta::COMPACT_2026_09_04],
          messages: snapshot,
          compaction: { type: "summarize" }
        )
      end
    end
  end

  # Swap in a summary that is still on its way before you save or continue the conversation.
  history = swap_in(history, pending.value, sent) if pending
  ```

  ```rust Rust
  use anthropic::{
      Client,
      types::{
          beta::{
              AnthropicBeta,
              messages::{
                  BetaCompactionConfig, BetaMessage, BetaMessageParam, BetaStopReason,
                  MessageCreateParams,
              },
          },
          messages::Model,
      },
  };
  use tokio::task::JoinHandle;

  fn swap_in(history: &mut Vec<BetaMessageParam>, summary: BetaMessage, sent: usize) {
      if summary.stop_reason == Some(BetaStopReason::Compaction) {
          // Replace exactly the messages the compaction request held.
          // Later turns stay after the block.
          history.splice(..sent, [summary.into()]);
          println!("Swapped {sent} messages");
      }
  }

  #[tokio::main]
  async fn main() -> anyhow::Result<()> {
      let client = Client::from_env()?;

      // Set this near your real input budget. It is low here so a short conversation compacts.
      const COMPACT_AT_TOKENS: i64 = 2000;
      const SYSTEM: &str = "You help design a recipe app's data model. Keep answers short.";

      let questions = [
          "What are the main entities in the data model?",
          "Which fields should Recipe have?",
          "Which fields should Ingredient have?",
          "Which fields should RecipeIngredient have?",
          "Which fields should Step have?",
          "Which indexes should these tables have?",
          "Which fields should be required?",
          "Which fields should have default values?",
      ];

      let mut params = MessageCreateParams::builder()
          .model(Model::ClaudeOpus5_6)
          .max_tokens(8192)
          .messages([])
          .system(SYSTEM)
          .add_beta(AnthropicBeta::Compact2026_09_04)
          .build();
      let mut pending: Option<JoinHandle<Result<BetaMessage, _>>> = None;
      let mut sent = 0;
      for (turn, question) in (1..).zip(questions) {
          if let Some(task) = pending.take_if(|task| task.is_finished()) {
              swap_in(&mut params.messages, task.await??, sent);
          }

          params = params.add_message(BetaMessageParam::user(question));
          let response = client.beta().messages().create(&params).await?;
          // The next request sends this reply too, so count it.
          let conversation_tokens = response.usage.input_tokens + response.usage.output_tokens;
          params = params.add_message(response);

          if conversation_tokens > COMPACT_AT_TOKENS && turn < questions.len() && pending.is_none() {
              sent = params.messages.len();
              let summary_params = params
                  .clone()
                  .max_tokens(16_000)
                  .compaction(BetaCompactionConfig::summarize());
              let call = client.beta().messages().create(summary_params);
              pending = Some(tokio::spawn(call.send()));
          }
      }

      // Swap in a summary that is still on its way before you save
      // or continue the conversation.
      if let Some(task) = pending {
          swap_in(&mut params.messages, task.await??, sent);
      }
      Ok(())
  }
  ```
</CodeGroup>

* **Deciding when to compact:** The size check also requires that no compaction request is pending.
* **Starting the request:** Where the loop waits for the compaction response, this version records how many messages the history holds, starts the request on a copy of the history with the language’s own concurrency tool, and goes on to the next turn without waiting.
* **Checking for the result:** At the top of each turn, the program checks whether the pending request has completed. If it has, the program makes the swap before it sends that turn’s request.
* **Making the swap:** Where the loop replaces the whole history with the returned message, this version’s swap function replaces only the messages the request held, counted from the front, and keeps everything appended since.
* **Ending the loop:** If the compaction request is still pending when the loop ends, the program waits for it and makes the swap, so a summary that is still on its way isn’t lost before you save or continue the conversation.

The `stop_reason` check is unchanged from the loop: a response without a block leaves the history as it was. Because nothing is pending any more, the program can then start a new compaction request.

## Keep thinking valid while the summary is built

Turns that arrive while the summary is being written are kept turns. If you send thinking blocks back on a model with [preserved thinking](https://platform.claude.com/docs/en/build-with-claude/preserved-thinking), the thinking in those turns stays valid only while the [conditions for kept thinking](https://platform.claude.com/docs/en/build-with-claude/compaction-thinking-blocks#conditions-for-kept-thinking-to-stay-valid) hold.

## Availability

Background compaction is in beta on select models.

### API support

#### Claude API

| API | Status | Models |
| ----- | ----- | ----- |
| [Messages API](https://platform.claude.com/docs/en/build-with-claude/working-with-messages) | Beta | [Claude Fable 5.2](https://platform.claude.com/docs/en/models/fable-5-2/overview), [Claude Mythos 5.2](https://platform.claude.com/docs/en/models/mythos-5-2/overview), [Claude Fable 5.1](https://platform.claude.com/docs/en/models/fable-5-1/overview), [Claude Mythos 5.1](https://platform.claude.com/docs/en/models/mythos-5-1/overview), [Claude Fable 5](https://platform.claude.com/docs/en/models/fable-5/overview), [Claude Mythos 5](https://platform.claude.com/docs/en/models/mythos-5/overview), Claude Mythos Preview, [Claude Opus 5.6](https://platform.claude.com/docs/en/models/opus-5-6/overview), [Claude Opus 5.5](https://platform.claude.com/docs/en/models/opus-5-5/overview), [Claude Opus 5](https://platform.claude.com/docs/en/models/opus-5/overview), [Claude Opus 4.8](https://platform.claude.com/docs/en/models/opus-4-8/overview), [Claude Opus 4.7](https://platform.claude.com/docs/en/models/opus-4-7/overview), [Claude Opus 4.6](https://platform.claude.com/docs/en/models/opus-4-6/overview), [Claude Sonnet 5.6](https://platform.claude.com/docs/en/models/sonnet-5-6/overview), [Claude Sonnet 5.5](https://platform.claude.com/docs/en/models/sonnet-5-5/overview), [Claude Sonnet 5](https://platform.claude.com/docs/en/models/sonnet-5/overview), [Claude Sonnet 4.6](https://platform.claude.com/docs/en/models/sonnet-4-6/overview), [Claude Haiku 5.5](https://platform.claude.com/docs/en/models/haiku-5-5/overview) |

#### [Amazon Bedrock](https://platform.claude.com/docs/en/build-with-claude/claude-in-amazon-bedrock)

| API | Status | Models |
| ----- | ----- | ----- |
| [Messages API](https://platform.claude.com/docs/en/build-with-claude/working-with-messages) | Beta | Claude Fable 5.1, Claude Mythos 5.1, Claude Fable 5, Claude Mythos 5, Claude Opus 5.5, Claude Opus 5, Claude Opus 4.8, Claude Opus 4.7, Claude Sonnet 5.5, Claude Sonnet 5, Claude Haiku 5.5 |

#### [Amazon Bedrock (bedrock-runtime)](https://platform.claude.com/docs/en/build-with-claude/claude-on-amazon-bedrock-legacy)

| API | Status | Models |
| ----- | ----- | ----- |
| [Messages API](https://platform.claude.com/docs/en/build-with-claude/working-with-messages) | Beta<sup>1</sup> | Claude Fable 5.2, Claude Mythos 5.2, Claude Fable 5.1, Claude Mythos 5.1, Claude Fable 5, Claude Opus 5.6, Claude Opus 5.5, Claude Opus 5, Claude Opus 4.8, Claude Opus 4.7, Claude Opus 4.6, Claude Sonnet 5.6, Claude Sonnet 5.5, Claude Sonnet 5, Claude Sonnet 4.6, Claude Haiku 5.5 |

1. Available through the InvokeModel API. Send the beta in the request body, as the `bedrock-runtime` page’s [Send a beta through InvokeModel](https://platform.claude.com/docs/en/build-with-claude/claude-on-amazon-bedrock-legacy#send-a-beta-through-invoke-model) section shows.

#### [Claude Platform on AWS](https://platform.claude.com/docs/en/build-with-claude/claude-platform-on-aws)

| API | Status | Models |
| ----- | ----- | ----- |
| [Messages API](https://platform.claude.com/docs/en/build-with-claude/working-with-messages) | Beta | Claude Fable 5.2, Claude Fable 5.1, Claude Fable 5, Claude Opus 5.6, Claude Opus 5.5, Claude Opus 5, Claude Opus 4.8, Claude Opus 4.7, Claude Opus 4.6, Claude Sonnet 5.6, Claude Sonnet 5.5, Claude Sonnet 5, Claude Sonnet 4.6, Claude Haiku 5.5 |

#### [Claude Models on Google Cloud (Google managed)](https://platform.claude.com/docs/en/build-with-claude/claude-models-on-google-cloud/google-managed), [Microsoft Foundry (hosted on Anthropic)](https://platform.claude.com/docs/en/build-with-claude/claude-in-microsoft-foundry)

| API | Status | Models |
| ----- | ----- | ----- |
| [Messages API](https://platform.claude.com/docs/en/build-with-claude/working-with-messages) | Beta | Claude Fable 5.2, Claude Mythos 5.2, Claude Fable 5.1, Claude Mythos 5.1, Claude Fable 5, Claude Mythos 5, Claude Opus 5.6, Claude Opus 5.5, Claude Opus 5, Claude Opus 4.8, Claude Opus 4.7, Claude Opus 4.6, Claude Sonnet 5.6, Claude Sonnet 5.5, Claude Sonnet 5, Claude Sonnet 4.6, Claude Haiku 5.5 |

#### [Microsoft Foundry (hosted on Azure)](https://platform.claude.com/docs/en/build-with-claude/claude-in-microsoft-foundry)

| API | Status | Models |
| ----- | ----- | ----- |
| [Messages API](https://platform.claude.com/docs/en/build-with-claude/working-with-messages) | Beta | Claude Opus 5.5, Claude Opus 5, Claude Opus 4.8, Claude Sonnet 5.6, Claude Sonnet 5.5, Claude Sonnet 5, Claude Haiku 5.5 |

### Required beta headers

[Beta headers overview](https://platform.claude.com/docs/en/api/beta-headers)

Beta headers allow you to access experimental features and new model capabilities before they become part of the standard API.

* `compact-2026-09-04`