---
title: Compaction on demand
url: https://platform.claude.com/docs/en/build-with-claude/compaction-on-demand
description: Ask Claude to summarize a conversation when your application chooses, then continue from the summary.
featureMetadata:
  status: beta
  betaHeader: compact-2026-09-04
  supportedModels:
    - claude-fable-5-2
    - claude-mythos-5-2
    - claude-fable-5-1
    - claude-mythos-5-1
    - claude-fable-5
    - claude-mythos-5
    - claude-mythos-preview
    - claude-opus-5-6
    - claude-opus-5-5
    - claude-opus-5
    - claude-sonnet-5-6
    - claude-sonnet-5-5
    - claude-sonnet-5
    - claude-haiku-5-5
    - claude-opus-4-8
    - claude-opus-4-7
    - claude-opus-4-6
    - claude-sonnet-4-6
  supportedPlatforms:
    Claude API: beta
    Amazon Bedrock: beta
    Amazon Bedrock (bedrock-runtime):
      availability: beta
      note: Available through the InvokeModel API. Send the beta in the request body, as the `bedrock-runtime` page's [Send a beta through InvokeModel](https://platform.claude.com/docs/en/build-with-claude/claude-on-amazon-bedrock-legacy#send-a-beta-through-invoke-model) section shows.
    Claude Platform on AWS: beta
    Claude Models on Google Cloud (Anthropic managed): beta
    Claude Models on Google Cloud (Google managed): beta
    Microsoft Foundry: beta
---

With on-demand compaction, your application determines when a conversation is summarized: you send one request with the `compaction` parameter, and Claude returns a summary in place of a reply.

## How on-demand compaction works

A compaction request is separate from your conversation turns. You send the conversation as it stands with the `compaction` parameter, and the response contains a single `compaction` block. The block holds the summary as text you can read, and a signature. Send it in future requests exactly as it came.

From then on the block takes the place of the messages it summarizes. It goes first in `messages`, the summarized messages are removed, and your next turn follows it. Claude receives the summary where those messages were.

<Frame>
  ![A compaction request with four messages returns one compaction block, no reply; the next request opens with it in their place](https://platform.claude.com/docs/images/compaction-on-demand-swap.svg)

  * Two requests and the response between them
    * Compaction request
      * four messages
      * Messages of the compaction request
        * user 1
        * asst 1
        * user 2
        * asst 2
    * Response
      * one block, no reply
      * Contents of the response
        * compaction block
    * Next request
      * block first
      * Contents of the next request
        * compaction block
        * user 3
</Frame>

## Request a summary

Send the conversation as it stands, with `"compaction": {"type": "summarize"}` and the `compact-2026-09-04` beta header. Every later request that carries the signed block needs the header too.

Use the same system prompt and tools as in the rest of the conversation. The conversation in this example has neither:

<CodeGroup>
  ```bash cURL
  # max_tokens caps the whole call, including any thinking, so leave room for a long summary.
  curl https://api.anthropic.com/v1/messages \
    -H "x-api-key: $ANTHROPIC_API_KEY" \
    -H "anthropic-version: 2026-10-21" \
    -H "anthropic-beta: compact-2026-09-04" \
    -H "content-type: application/json" \
    -d '{
      "model": "claude-opus-5-6",
      "max_tokens": 16000,
      "messages": [
        {"role": "user", "content": "I am building a recipe app. Help me name the main entities in the data model."},
        {"role": "assistant", "content": "Start with Recipe, Ingredient, and Step. Add a RecipeIngredient entry that holds the quantity and unit for each ingredient in a recipe."},
        {"role": "user", "content": "Good. Now suggest field names for Recipe."}
      ],
      "compaction": {"type": "summarize"}
    }'
  ```

  ```bash CLI
  ant beta:messages create --beta compact-2026-09-04 <<'YAML'
  model: claude-opus-5-6
  # max_tokens caps the whole call, including any thinking, so leave room for a long summary.
  max_tokens: 16000
  messages:
    - role: user
      content: I am building a recipe app. Help me name the main entities in the data model.
    - role: assistant
      content: Start with Recipe, Ingredient, and Step. Add a RecipeIngredient entry that holds the quantity and unit for each ingredient in a recipe.
    - role: user
      content: Good. Now suggest field names for Recipe.
  compaction:
    type: summarize
  YAML
  ```

  ```python Python
  from anthropic.types.beta import BetaMessageParam

  client = anthropic.Anthropic()

  history: list[BetaMessageParam] = [
      {
          "role": "user",
          "content": "I am building a recipe app. Help me name the main entities in the data model.",
      },
      {
          "role": "assistant",
          "content": "Start with Recipe, Ingredient, and Step. Add a RecipeIngredient entry that holds the quantity and unit for each ingredient in a recipe.",
      },
      {"role": "user", "content": "Good. Now suggest field names for Recipe."},
  ]

  response = client.beta.messages.create(
      model="claude-opus-5-6",
      # max_tokens caps the whole call, including any thinking, so leave room for a long summary.
      max_tokens=16000,
      betas=["compact-2026-09-04"],
      messages=history,
      compaction={"type": "summarize"},
  )
  print(f"Stop reason: {response.stop_reason}")
  ```

  ```typescript TypeScript
  const client = new Anthropic();

  const history: Anthropic.Beta.Messages.BetaMessageParam[] = [
    {
      role: "user",
      content: "I am building a recipe app. Help me name the main entities in the data model."
    },
    {
      role: "assistant",
      content:
        "Start with Recipe, Ingredient, and Step. Add a RecipeIngredient entry that holds the quantity and unit for each ingredient in a recipe."
    },
    { role: "user", content: "Good. Now suggest field names for Recipe." }
  ];

  const response = await client.beta.messages.create({
    model: "claude-opus-5-6",
    // max_tokens caps the whole call, including any thinking, so leave room for a long summary.
    max_tokens: 16000,
    betas: ["compact-2026-09-04"],
    messages: history,
    compaction: { type: "summarize" }
  });
  console.log(`Stop reason: ${response.stop_reason}`);
  ```

  ```csharp C#
  using Anthropic.Models.Beta;
  using Anthropic.Models.Beta.Messages;
  using Model = Anthropic.Models.Messages.Model;

  AnthropicClient client = new();

  List<BetaMessageParam> history =
  [
      new BetaUserMessageParam
      {
          Content = "I am building a recipe app. Help me name the main entities in the data model.",
      },
      new BetaAssistantMessageParam
      {
          Content = "Start with Recipe, Ingredient, and Step. Add a RecipeIngredient entry that holds the quantity and unit for each ingredient in a recipe.",
      },
      new BetaUserMessageParam { Content = "Good. Now suggest field names for Recipe." },
  ];

  var response = await client.Beta.Messages.Create(new MessageCreateParams
  {
      Model = Model.ClaudeOpus5_6,
      // MaxTokens caps the whole call, including any thinking, so leave room for a long summary.
      MaxTokens = 16000,
      Betas = [AnthropicBeta.Compact2026_09_04],
      Messages = history,
      Compaction = new BetaCompactionConfig(), // type defaults to "summarize"
  });

  Console.WriteLine($"Stop reason: {response.StopReason?.Raw()}");
  ```

  ```go Go
  client := anthropic.NewClient()

  history := []anthropic.BetaMessageParam{
  	anthropic.NewBetaUserMessage(anthropic.NewBetaTextBlock("I am building a recipe app. Help me name the main entities in the data model.")),
  	{OfAssistant: &anthropic.BetaAssistantMessageParam{
  		Content: []anthropic.BetaContentBlockParamUnion{anthropic.NewBetaTextBlock("Start with Recipe, Ingredient, and Step. Add a RecipeIngredient entry that holds the quantity and unit for each ingredient in a recipe.")},
  	}},
  	anthropic.NewBetaUserMessage(anthropic.NewBetaTextBlock("Good. Now suggest field names for Recipe.")),
  }

  response, err := client.Beta.Messages.New(context.TODO(), anthropic.BetaMessageNewParams{
  	Model: anthropic.ModelClaudeOpus5_6,
  	// MaxTokens caps the whole call, including any thinking, so leave room for a long summary.
  	MaxTokens: 16000,
  	Betas:     []anthropic.AnthropicBeta{anthropic.AnthropicBetaCompact2026_09_04},
  	Messages:  history,
  	Compaction: anthropic.BetaCompactionConfigUnionParam{
  		OfSummarize: &anthropic.BetaSummarizeCompactionParam{},
  	},
  })
  if err != nil {
  	log.Fatal(err)
  }
  fmt.Println("Stop reason:", response.StopReason)
  ```

  ```java Java
  import com.anthropic.models.beta.AnthropicBeta;
  import com.anthropic.models.beta.messages.BetaCompactionConfig;
  import com.anthropic.models.beta.messages.MessageCreateParams;

  void main() {
      var client = AnthropicOkHttpClient.fromEnv();

      var params = MessageCreateParams.builder()
          .model(Model.CLAUDE_OPUS_5_6)
          // maxTokens caps the whole call, including any thinking, so leave room for a long summary.
          .maxTokens(16000)
          .addBeta(AnthropicBeta.COMPACT_2026_09_04)
          .addUserMessage("I am building a recipe app. Help me name the main entities in the data model.")
          .addAssistantMessage("Start with Recipe, Ingredient, and Step. Add a RecipeIngredient entry that holds the quantity and unit for each ingredient in a recipe.")
          .addUserMessage("Good. Now suggest field names for Recipe.")
          .compaction(BetaCompactionConfig.builder().build()) // type defaults to "summarize"
          .build();

      var response = client.beta().messages().create(params);
      response.stopReason().ifPresent(reason -> IO.println("Stop reason: " + reason));
  }
  ```

  ```php PHP
  use Anthropic\Beta\AnthropicBeta;
  use Anthropic\Beta\Messages\BetaCompactionConfig;
  use Anthropic\Beta\Messages\BetaMessageParam;
  use Anthropic\Beta\Messages\BetaMessageParam\Role;

  $client = new Client();

  $history = [
      BetaMessageParam::with(
          role: Role::USER,
          content: 'I am building a recipe app. Help me name the main entities in the data model.',
      ),
      BetaMessageParam::with(
          role: Role::ASSISTANT,
          content: 'Start with Recipe, Ingredient, and Step. Add a RecipeIngredient entry that holds the quantity and unit for each ingredient in a recipe.',
      ),
      BetaMessageParam::with(role: Role::USER, content: 'Good. Now suggest field names for Recipe.'),
  ];

  $response = $client->beta->messages->create(
      model: Model::CLAUDE_OPUS_5_6,
      // maxTokens caps the whole call, including any thinking, so leave room for a long summary.
      maxTokens: 16000,
      betas: [AnthropicBeta::COMPACT_2026_09_04],
      messages: $history,
      compaction: BetaCompactionConfig::with(), // type defaults to 'summarize'
  );

  echo "Stop reason: {$response->stopReason}", PHP_EOL;
  ```

  ```ruby Ruby
  client = Anthropic::Client.new

  history = [
    {
      role: "user",
      content: "I am building a recipe app. Help me name the main entities in the data model."
    },
    {
      role: "assistant",
      content: "Start with Recipe, Ingredient, and Step. Add a RecipeIngredient entry that holds the quantity and unit for each ingredient in a recipe."
    },
    { role: "user", content: "Good. Now suggest field names for Recipe." }
  ]

  response = client.beta.messages.create(
    model: Anthropic::Model::CLAUDE_OPUS_5_6,
    # max_tokens caps the whole call, including any thinking, so leave room for a long summary.
    max_tokens: 16000,
    betas: [Anthropic::AnthropicBeta::COMPACT_2026_09_04],
    messages: history,
    compaction: { type: "summarize" }
  )
  puts "Stop reason: #{response.stop_reason}"
  ```

  ```rust Rust
  use anthropic::types::{
      beta::{
          AnthropicBeta,
          messages::{BetaCompactionConfig, BetaMessageParam, MessageCreateParams},
      },
      messages::Model,
  };

  let client = anthropic::Client::from_env()?;

  let history = [
      BetaMessageParam::user(
          "I am building a recipe app. Help me name the main entities in the data model.",
      ),
      BetaMessageParam::assistant(
          "Start with Recipe, Ingredient, and Step. Add a RecipeIngredient entry that holds \
           the quantity and unit for each ingredient in a recipe.",
      ),
      BetaMessageParam::user("Good. Now suggest field names for Recipe."),
  ];

  // max_tokens caps the whole call, including any thinking, so leave room for a long summary.
  let params = MessageCreateParams::new(Model::ClaudeOpus5_6, history, 16_000)
      .add_beta(AnthropicBeta::Compact2026_09_04)
      .compaction(BetaCompactionConfig::summarize());
  let response = client.beta().messages().create(params).await?;
  if let Some(stop_reason) = response.stop_reason {
      println!("Stop reason: {stop_reason}");
  }
  ```
</CodeGroup>

The API summarizes every message in the request once. It returns the block alone, with no reply or thinking, and the stop reason is `"compaction"`:

```json Response
{
  "id": "msg_013Zva2CMHLNnXjNJJKqJ2EF",
  "type": "message",
  "role": "assistant",
  "model": "claude-opus-5-6",
  "content": [
    {
      "type": "compaction",
      "content": "Summary of the conversation: the user is designing the data model for a recipe app. The entities agreed so far are Recipe, Ingredient, Step, and RecipeIngredient, which holds the quantity and unit. The user then asked for field names for Recipe.",
      "signature": "EuYBCkQY..."
    }
  ],
  "stop_reason": "compaction",
  "usage": {
    "input_tokens": 0,
    "output_tokens": 0,
    "iterations": [{ "type": "compaction", "input_tokens": 144, "output_tokens": 276 }]
  }
}
```

The summarization call uses the request’s model, system prompt, tools, and thinking settings. It reads the tool definitions but never runs a tool. [Count compaction usage](https://platform.claude.com/docs/en/build-with-claude/compaction-on-demand#understanding-usage) shows how the call is billed.

When you stream the response, the block arrives whole. You get one `content_block_start` event carrying the complete block, then `content_block_stop`, with no `content_block_delta` events. `ping` events can arrive before or between them.

### Leave room for the summary

The request’s `max_tokens` (java, php: `maxTokens`; csharp, go: `MaxTokens`) caps the whole call, including any thinking before the summary. A call that reaches the limit [returns no summary](https://platform.claude.com/docs/en/build-with-claude/compaction-on-demand#when-no-summary-comes-back). The example allows 16,000 tokens.

Claude Opus 5.6 writes long summaries, so set the limit to at least 16,000 on that model. At the `xhigh` or `max` [effort level](https://platform.claude.com/docs/en/build-with-claude/effort), set it to at least 64,000 and [stream the response](https://platform.claude.com/docs/en/build-with-claude/streaming).

### Check the request before you send it

A compaction request has these requirements:

* **Model:** The model must support on-demand compaction. To check, call the [Models API](https://platform.claude.com/docs/en/api/beta/models/list) with the beta header and read the model’s `capabilities.compaction` (csharp, go: `Capabilities.Compaction`).
* **Conversation size:** The conversation must still fit the model’s context window, so compact before you outgrow it.
* **System prompt and tools:** Match the rest of the conversation. On a model with [preserved thinking](https://platform.claude.com/docs/en/build-with-claude/preserved-thinking), a mismatch invalidates the thinking in any turns that you keep.
* **Tool calls:** If the last `assistant` turn ends in a tool call, send that turn’s tool results first. Otherwise, the API rejects the request.
* **Context management:** Leave out `context_management` (java, php: `contextManagement`; csharp, go: `ContextManagement`). You can’t combine it with on-demand compaction on one request.
* **Output controls:** Leave out `stop_sequences` (java, php: `stopSequences`; csharp, go: `StopSequences`), `output_config.format` (ruby: `output_config.format_`; java, php: `outputConfig.format`; csharp, go: `OutputConfig.Format`), and a `tool_choice` (java, php: `toolChoice`; csharp, go: `ToolChoice`) of type `any` or `tool`. They would do nothing on a summarization call, and the API rejects them.

## Continue from the summary

In your history, replace the messages you sent with the returned assistant message. Keep the `compaction` block exactly as the API returned it, including its `signature`. Any turns taken after you sent the compaction request follow the block unchanged, which is what [Compaction in the background](https://platform.claude.com/docs/en/build-with-claude/compaction-background) builds on. Send the block first on every later request, with the beta header:

```json
{
  "model": "claude-opus-5-6",
  "max_tokens": 2048,
  "messages": [
    {
      "role": "assistant",
      "content": [
        {
          "type": "compaction",
          "content": "Summary of the conversation: the user is designing the data model for a recipe app. The entities agreed so far are Recipe, Ingredient, Step, and RecipeIngredient, which holds the quantity and unit. The user then asked for field names for Recipe.",
          "signature": "EuYBCkQY..."
        }
      ]
    },
    {
      "role": "assistant",
      "content": "For Recipe, use title, description, servings, prep_minutes, and cook_minutes. Add created_at and updated_at timestamps."
    },
    { "role": "user", "content": "Now do the same for Ingredient." }
  ]
}
```

This example continues the request sample, which ended on a `user` turn. The diagram shows the simpler case, where nobody takes a turn while the API writes the summary. Here the second `assistant` message is the reply to the last summarized `user` turn. It arrived while the API was writing the summary, so the summary doesn’t cover it. Two `assistant` messages in a row are fine here, because the block still comes first.

The API puts the summary where the block stands and passes every later message to Claude unchanged. Follow these rules:

* Put the block first in `messages`, either as an `assistant` message of its own or as the first content block of the first message, whether that is a `user` or `assistant` message.
* Remove exactly the summarized messages. If any remain in front of the block, the request returns a 400 error (`compaction_block_misplaced`).
* Send exactly one `compaction` block on every later request.

<Warning>
  Two mistakes in the swap can pass without an error:

  * **The block is left out of a later request:** Claude gets no summary.
  * **Summarized messages stay after the block:** the API sends them to Claude again.
</Warning>

On [models with preserved thinking](https://platform.claude.com/docs/en/build-with-claude/preserved-thinking/prefix-checks#outcomes), each also [invalidates thinking](https://platform.claude.com/docs/en/build-with-claude/preserved-thinking/prefix-checks#mismatch-behavior):

* **Block left out:** thinking since the swap, and earlier thinking unless you resend the full history.
* **Summarized messages left in:** thinking already in them and after them.

Threshold compaction works the other way around: its block follows the messages it summarizes, and the API drops them for you. See [Passing compaction blocks back](https://platform.claude.com/docs/en/build-with-claude/compaction-threshold#passing-compaction-blocks-back).

For kept turns, see [Conditions for kept thinking to stay valid](https://platform.claude.com/docs/en/build-with-claude/compaction-thinking-blocks#conditions-for-kept-thinking-to-stay-valid).

### Compact again

To compact a conversation that already starts with a block, send `compaction` again. The new block summarizes the old summary and everything after it. From then on, send only the newest block.

## Compact in a loop

After each turn, the loop adds the last response’s input and output tokens, because the next request sends the reply too. When that total passes a limit and another turn is still to come, it sends a compaction request with the same model and system prompt. It then checks the stop reason, replaces its history with the returned message, and prints the turn it compacted before. The sample’s limit of 2,000 tokens is deliberately low, so that a short conversation compacts. Set yours near your real input budget.

<CodeGroup exclude="shell:cURL, shell:CLI">
  <CodeGroupItem language="cURL">
    This workflow needs more logic than a single shell command. Use the Anthropic SDK to run it.
  </CodeGroupItem>

  <CodeGroupItem language="CLI">
    This workflow needs more logic than a single shell command. Use the Anthropic SDK to run it.
  </CodeGroupItem>

  ```python Python
  from anthropic.types.beta import BetaMessageParam

  client = anthropic.Anthropic()

  # Set this near your real input budget. It is low here so a short conversation compacts.
  COMPACT_AT_TOKENS = 2000
  SYSTEM = "You help design a recipe app's data model. Keep answers short."

  QUESTIONS = [
      "What are the main entities in the data model?",
      "Which fields should Recipe have?",
      "Which fields should Ingredient have?",
      "Which fields should RecipeIngredient have?",
      "Which fields should Step have?",
      "Which indexes should these tables have?",
      "Which fields should be required?",
      "Which fields should have default values?",
  ]

  history: list[BetaMessageParam] = []
  for turn, question in enumerate(QUESTIONS, start=1):
      history.append({"role": "user", "content": question})
      response = client.beta.messages.create(
          model="claude-opus-5-6",
          max_tokens=8192,
          system=SYSTEM,
          betas=["compact-2026-09-04"],
          messages=history,
      )
      history.append({"role": "assistant", "content": response.content})

      # The next request sends this reply too, so count it.
      conversation_tokens = response.usage.input_tokens + response.usage.output_tokens
      if conversation_tokens > COMPACT_AT_TOKENS and turn < len(QUESTIONS):
          summary = client.beta.messages.create(
              model="claude-opus-5-6",
              max_tokens=16000,
              system=SYSTEM,
              betas=["compact-2026-09-04"],
              messages=history,
              compaction={"type": "summarize"},
          )
          if summary.stop_reason == "compaction":
              # Use client.beta.messages. If you call client.messages and serialize blocks yourself,
              # use to_dict() or model_dump(exclude_none=True): a plain model_dump() adds
              # citations: null and text: null to the block, and the API rejects it.
              history = [{"role": "assistant", "content": summary.content}]
              print(f"Compacted before turn {turn + 1}")
  ```

  ```typescript TypeScript
  const client = new Anthropic();

  // Set this near your real input budget. It is low here so a short conversation compacts.
  const compactAtTokens = 2000;
  const systemPrompt = "You help design a recipe app's data model. Keep answers short.";

  const questions = [
    "What are the main entities in the data model?",
    "Which fields should Recipe have?",
    "Which fields should Ingredient have?",
    "Which fields should RecipeIngredient have?",
    "Which fields should Step have?",
    "Which indexes should these tables have?",
    "Which fields should be required?",
    "Which fields should have default values?"
  ];

  let history: Anthropic.Beta.Messages.BetaMessageParam[] = [];
  for (const [index, question] of questions.entries()) {
    const turn = index + 1;
    history.push({ role: "user", content: question });
    const response = await client.beta.messages.create({
      model: "claude-opus-5-6",
      max_tokens: 8192,
      system: systemPrompt,
      betas: ["compact-2026-09-04"],
      messages: history
    });
    history.push({ role: "assistant", content: response.content });

    // The next request sends this reply too, so count it.
    const conversationTokens = response.usage.input_tokens + response.usage.output_tokens;
    if (conversationTokens > compactAtTokens && turn < questions.length) {
      const summary = await client.beta.messages.create({
        model: "claude-opus-5-6",
        max_tokens: 16000,
        system: systemPrompt,
        betas: ["compact-2026-09-04"],
        messages: history,
        compaction: { type: "summarize" }
      });
      if (summary.stop_reason === "compaction") {
        history = [{ role: "assistant", content: summary.content }];
        console.log(`Compacted before turn ${turn + 1}`);
      }
    }
  }
  ```

  ```csharp C#
  using Anthropic.Models.Beta;
  using Anthropic.Models.Beta.Messages;
  using Model = Anthropic.Models.Messages.Model;

  AnthropicClient client = new();

  // Set this near your real input budget. It is low here so a short conversation compacts.
  const int CompactAtTokens = 2000;
  const string SystemPrompt = "You help design a recipe app's data model. Keep answers short.";

  string[] questions =
  [
      "What are the main entities in the data model?",
      "Which fields should Recipe have?",
      "Which fields should Ingredient have?",
      "Which fields should RecipeIngredient have?",
      "Which fields should Step have?",
      "Which indexes should these tables have?",
      "Which fields should be required?",
      "Which fields should have default values?",
  ];

  List<BetaMessageParam> history = [];
  foreach (var (index, question) in questions.Index())
  {
      var turn = index + 1;
      history.Add(new BetaUserMessageParam { Content = question });
      var response = await client.Beta.Messages.Create(new MessageCreateParams
      {
          Model = Model.ClaudeOpus5_6,
          MaxTokens = 8192,
          System = SystemPrompt,
          Betas = [AnthropicBeta.Compact2026_09_04],
          Messages = history,
      });
      history.Add(new BetaAssistantMessageParam
      {
          Content = response.Content.Select(block => new BetaContentBlockParam(block.Json)).ToList(),
      });

      // The next request sends this reply too, so count it.
      var conversationTokens = response.Usage.InputTokens + response.Usage.OutputTokens;
      if (conversationTokens > CompactAtTokens && turn < questions.Length)
      {
          var summary = await client.Beta.Messages.Create(new MessageCreateParams
          {
              Model = Model.ClaudeOpus5_6,
              MaxTokens = 16000,
              System = SystemPrompt,
              Betas = [AnthropicBeta.Compact2026_09_04],
              Messages = history,
              Compaction = new BetaCompactionConfig(), // type defaults to "summarize"
          });
          if (summary.StopReason == BetaStopReason.Compaction)
          {
              history =
              [
                  new BetaAssistantMessageParam
                  {
                      Content = summary.Content.Select(block => new BetaContentBlockParam(block.Json)).ToList(),
                  },
              ];
              Console.WriteLine($"Compacted before turn {turn + 1}");
          }
      }
  }
  ```

  ```go Go
  ctx := context.Background()
  client := anthropic.NewClient()

  // Set this near your real input budget. It is low here so a short conversation compacts.
  const compactAtTokens = 2000
  system := []anthropic.BetaTextBlockParam{{Text: "You help design a recipe app's data model. Keep answers short."}}

  questions := []string{
  	"What are the main entities in the data model?",
  	"Which fields should Recipe have?",
  	"Which fields should Ingredient have?",
  	"Which fields should RecipeIngredient have?",
  	"Which fields should Step have?",
  	"Which indexes should these tables have?",
  	"Which fields should be required?",
  	"Which fields should have default values?",
  }

  var history []anthropic.BetaMessageParam
  for index, question := range questions {
  	turn := index + 1
  	history = append(history, anthropic.NewBetaUserMessage(anthropic.NewBetaTextBlock(question)))
  	response, err := client.Beta.Messages.New(ctx, anthropic.BetaMessageNewParams{
  		Model:     anthropic.ModelClaudeOpus5_6,
  		MaxTokens: 8192,
  		System:    system,
  		Betas:     []anthropic.AnthropicBeta{anthropic.AnthropicBetaCompact2026_09_04},
  		Messages:  history,
  	})
  	if err != nil {
  		log.Fatal(err)
  	}
  	history = append(history, response.ToParam())

  	// The next request sends this reply too, so count it.
  	conversationTokens := response.Usage.InputTokens + response.Usage.OutputTokens
  	if conversationTokens > compactAtTokens && turn < len(questions) {
  		summary, err := client.Beta.Messages.New(ctx, anthropic.BetaMessageNewParams{
  			Model:     anthropic.ModelClaudeOpus5_6,
  			MaxTokens: 16000,
  			System:    system,
  			Betas:     []anthropic.AnthropicBeta{anthropic.AnthropicBetaCompact2026_09_04},
  			Messages:  history,
  			Compaction: anthropic.BetaCompactionConfigUnionParam{
  				OfSummarize: &anthropic.BetaSummarizeCompactionParam{},
  			},
  		})
  		if err != nil {
  			log.Fatal(err)
  		}
  		if summary.StopReason == anthropic.BetaStopReasonCompaction {
  			history = []anthropic.BetaMessageParam{summary.ToParam()}
  			fmt.Printf("Compacted before turn %d\n", turn+1)
  		}
  	}
  }
  ```

  ```java Java
  import com.anthropic.models.beta.AnthropicBeta;
  import com.anthropic.models.beta.messages.BetaCompactionConfig;
  import com.anthropic.models.beta.messages.BetaMessageParam;
  import com.anthropic.models.beta.messages.BetaStopReason;
  import com.anthropic.models.beta.messages.MessageCreateParams;

  // Set this near your real input budget. It is low here so a short conversation compacts.
  static final long COMPACT_AT_TOKENS = 2000;
  static final String SYSTEM = "You help design a recipe app's data model. Keep answers short.";

  void main() {
      var client = AnthropicOkHttpClient.fromEnv();

      var questions = List.of(
          "What are the main entities in the data model?",
          "Which fields should Recipe have?",
          "Which fields should Ingredient have?",
          "Which fields should RecipeIngredient have?",
          "Which fields should Step have?",
          "Which indexes should these tables have?",
          "Which fields should be required?",
          "Which fields should have default values?"
      );

      var history = new ArrayList<BetaMessageParam>();
      for (int turn = 1; turn <= questions.size(); turn++) {
          history.add(BetaMessageParam.ofUser(questions.get(turn - 1)));
          var params = MessageCreateParams.builder()
              .model(Model.CLAUDE_OPUS_5_6)
              .maxTokens(8192)
              .system(SYSTEM)
              .addBeta(AnthropicBeta.COMPACT_2026_09_04)
              .messages(history)
              .build();
          var response = client.beta().messages().create(params);
          history.add(response.toParam());

          // The next request sends this reply too, so count it.
          long conversationTokens = response.usage().inputTokens() + response.usage().outputTokens();
          if (conversationTokens > COMPACT_AT_TOKENS && turn < questions.size()) {
              var summaryParams = MessageCreateParams.builder()
                  .model(Model.CLAUDE_OPUS_5_6)
                  .maxTokens(16000)
                  .system(SYSTEM)
                  .addBeta(AnthropicBeta.COMPACT_2026_09_04)
                  .messages(history)
                  .compaction(BetaCompactionConfig.builder().build()) // type defaults to "summarize"
                  .build();
              var summary = client.beta().messages().create(summaryParams);
              if (summary.stopReason().map(BetaStopReason.COMPACTION::equals).orElse(false)) {
                  history.clear();
                  history.add(summary.toParam());
                  IO.println("Compacted before turn " + (turn + 1));
              }
          }
      }
  }
  ```

  ```php PHP
  use Anthropic\Beta\AnthropicBeta;
  use Anthropic\Beta\Messages\BetaCompactionConfig;
  use Anthropic\Beta\Messages\BetaMessageParam;
  use Anthropic\Beta\Messages\BetaMessageParam\Role;
  use Anthropic\Beta\Messages\BetaStopReason;

  $client = new Client();

  // Set this near your real input budget. It is low here so a short conversation compacts.
  const COMPACT_AT_TOKENS = 2000;
  const SYSTEM = "You help design a recipe app's data model. Keep answers short.";

  $questions = [
      'What are the main entities in the data model?',
      'Which fields should Recipe have?',
      'Which fields should Ingredient have?',
      'Which fields should RecipeIngredient have?',
      'Which fields should Step have?',
      'Which indexes should these tables have?',
      'Which fields should be required?',
      'Which fields should have default values?',
  ];

  $history = [];
  foreach ($questions as $index => $question) {
      $turn = $index + 1;
      $history[] = BetaMessageParam::with(role: Role::USER, content: $question);
      $response = $client->beta->messages->create(
          model: Model::CLAUDE_OPUS_5_6,
          maxTokens: 8192,
          system: SYSTEM,
          betas: [AnthropicBeta::COMPACT_2026_09_04],
          messages: $history,
      );
      $history[] = BetaMessageParam::with(role: Role::ASSISTANT, content: $response->content);

      // The next request sends this reply too, so count it.
      $conversationTokens = $response->usage->inputTokens + $response->usage->outputTokens;
      if ($conversationTokens > COMPACT_AT_TOKENS && $turn < count($questions)) {
          $summary = $client->beta->messages->create(
              model: Model::CLAUDE_OPUS_5_6,
              maxTokens: 16000,
              system: SYSTEM,
              betas: [AnthropicBeta::COMPACT_2026_09_04],
              messages: $history,
              compaction: new BetaCompactionConfig(), // type defaults to 'summarize'
          );
          if ($summary->stopReason === BetaStopReason::COMPACTION->value) {
              $history = [BetaMessageParam::with(role: Role::ASSISTANT, content: $summary->content)];
              printf("Compacted before turn %d\n", $turn + 1);
          }
      }
  }
  ```

  ```ruby Ruby
  client = Anthropic::Client.new

  # Set this near your real input budget. It is low here so a short conversation compacts.
  COMPACT_AT_TOKENS = 2000
  SYSTEM = "You help design a recipe app's data model. Keep answers short."

  questions = [
    "What are the main entities in the data model?",
    "Which fields should Recipe have?",
    "Which fields should Ingredient have?",
    "Which fields should RecipeIngredient have?",
    "Which fields should Step have?",
    "Which indexes should these tables have?",
    "Which fields should be required?",
    "Which fields should have default values?"
  ]

  history = []
  questions.each.with_index(1) do |question, turn|
    history << { role: "user", content: question }
    response = client.beta.messages.create(
      model: Anthropic::Model::CLAUDE_OPUS_5_6,
      max_tokens: 8192,
      system_: SYSTEM,
      betas: [Anthropic::AnthropicBeta::COMPACT_2026_09_04],
      messages: history
    )
    history << { role: "assistant", content: response.content }

    # The next request sends this reply too, so count it.
    conversation_tokens = response.usage.input_tokens + response.usage.output_tokens
    if conversation_tokens > COMPACT_AT_TOKENS && turn < questions.length
      summary = client.beta.messages.create(
        model: Anthropic::Model::CLAUDE_OPUS_5_6,
        max_tokens: 16000,
        system_: SYSTEM,
        betas: [Anthropic::AnthropicBeta::COMPACT_2026_09_04],
        messages: history,
        compaction: { type: "summarize" }
      )
      if summary.stop_reason == :compaction
        history = [{ role: "assistant", content: summary.content }]
        puts "Compacted before turn #{turn + 1}"
      end
    end
  end
  ```

  ```rust Rust
  use anthropic::types::{
      beta::{
          AnthropicBeta,
          messages::{
              BetaCompactionConfig, BetaMessageParam, BetaStopReason, MessageCreateParams,
          },
      },
      messages::Model,
  };

  let client = anthropic::Client::from_env()?;

  // Set this near your real input budget. It is low here so a short conversation compacts.
  const COMPACT_AT_TOKENS: i64 = 2000;
  const SYSTEM: &str = "You help design a recipe app's data model. Keep answers short.";

  let questions = [
      "What are the main entities in the data model?",
      "Which fields should Recipe have?",
      "Which fields should Ingredient have?",
      "Which fields should RecipeIngredient have?",
      "Which fields should Step have?",
      "Which indexes should these tables have?",
      "Which fields should be required?",
      "Which fields should have default values?",
  ];

  let mut params = MessageCreateParams::new(Model::ClaudeOpus5_6, [], 8192)
      .system(SYSTEM)
      .add_beta(AnthropicBeta::Compact2026_09_04);
  for (turn, question) in (1..).zip(questions) {
      params = params.add_message(BetaMessageParam::user(question));
      let response = client.beta().messages().create(&params).await?;
      // The next request sends this reply too, so count it.
      let conversation_tokens = response.usage.input_tokens + response.usage.output_tokens;
      params = params.add_message(response);

      if conversation_tokens > COMPACT_AT_TOKENS && turn < questions.len() {
          let summary_params = params
              .clone()
              .max_tokens(16_000)
              .compaction(BetaCompactionConfig::summarize());
          let summary = client.beta().messages().create(summary_params).await?;
          if summary.stop_reason == Some(BetaStopReason::Compaction) {
              params.messages = vec![summary.into()];
              println!("Compacted before turn {}", turn + 1);
          }
      }
  }
  ```
</CodeGroup>

The check on `stop_reason` comes before the code looks for the block; [Handle a missing summary or an error](https://platform.claude.com/docs/en/build-with-claude/compaction-on-demand#when-no-summary-comes-back) says why. The history is replaced, not appended to: the returned message replaces every message the request carried, under the rules in [Continue from the summary](https://platform.claude.com/docs/en/build-with-claude/compaction-on-demand#continue-from-the-summary). When no summary comes back, the loop keeps its history and asks again after the next turn.

### Compact with the tool runner

The SDK [tool runner](https://platform.claude.com/docs/en/agents-and-tools/tool-use/tool-runner) can send the compaction request for you. When you decide to compact, call `compact_before_next_turn()` (ruby: `compact_before_next_turn`; typescript, java, php: `compactBeforeNextTurn()`; csharp, go: `CompactBeforeNextTurn()`) on the runner. Once the current turn and its tool calls complete, the runner sends the compaction request and replaces its history with the returned message. Create the runner with the `compact-2026-09-04` beta, because the runner doesn’t add it.

The runner builds the compaction request from its own parameters:

* **Context management:** It leaves out `context_management` (java, php: `contextManagement`; csharp, go: `ContextManagement`). It can’t compact while that field has a compaction edit, so use one kind of compaction on a runner.
* **Output controls:** It leaves out the [output controls that the API rejects](https://platform.claude.com/docs/en/build-with-claude/compaction-on-demand#check-the-request-before-you-send-it), then sends them again on later requests. If one of them causes a 400 error on the compaction request, upgrade to the [latest version of your SDK](https://platform.claude.com/docs/en/cli-sdks-libraries/overview#latest-versions).
* **Task budget:** It sends a [task budget](https://platform.claude.com/docs/en/build-with-claude/task-budgets) unchanged. Leave `output_config.task_budget.remaining` (java, php: `outputConfig.taskBudget.remaining`; csharp, go: `OutputConfig.TaskBudget.Remaining`) unset, or the compaction request [returns a 400 error](https://platform.claude.com/docs/en/build-with-claude/compaction-on-demand#how-it-fits-with-the-rest-of-the-api).

### When to compact

You can send a compaction request after any completed turn, so your code determines when.

To estimate how large the next request will be, add `input_tokens` and `output_tokens` from the last response’s `usage`, as the loop does. With [prompt caching](https://platform.claude.com/docs/en/build-with-claude/prompt-caching#tracking-cache-performance), `input_tokens` counts only the tokens after the last cache breakpoint, so add `cache_read_input_tokens` and `cache_creation_input_tokens` as well. You can also send the same messages to the [token counting](https://platform.claude.com/docs/en/build-with-claude/token-counting) endpoint.

Compare that number with a limit you choose, below the model’s [context window](https://platform.claude.com/docs/en/build-with-claude/context-windows).

## Write your own summarization prompt

Without `instructions`, the API uses its own summarization prompt. A non-blank `instructions` string (up to 16,384 characters) replaces that prompt entirely. For example:

```json
{
  "compaction": {
    "type": "summarize",
    "instructions": "Summarize this recipe app design conversation. Preserve every entity and field name agreed so far, and the user's latest open request. Do not call tools; respond with the summary text only."
  }
}
```

The summarizer reads the whole conversation, earlier thinking included, with or without `instructions`. In your `instructions`, say what the summary must retain and tell the model not to call tools. The summarization call runs under the same safeguards as any other request.

On Claude Opus 5.6 and Claude Sonnet 5.6, the default prompt tells Claude to leave out values that your system prompt or system messages say not to reveal. It also says to keep the rule that protects each value, and it lets the summary include what the user shared. Give the same instructions in your own prompt. A summary can still include confidential values, so don’t show it to end users.

## Handle a missing summary or an error

A summary is produced only when the summarization call ends normally with text and no tool call. Otherwise, the response is still a 200 with empty `content`, so check `stop_reason` before you look for the block. The call is still billed and reported in `usage.iterations`, with zero usage when no call could be made. The `stop_reason` is the one the summarization call ended with. In every case you can continue without a summary and compact later.

| `stop_reason` | Cause | What to do |
| ----- | ----- | ----- |
| `"max_tokens"` | The summary was cut off. | Resend with a larger `max_tokens`. |
| `"model_context_window_exceeded"` | There was no room for the summarization prompt. | Resend with shorter `instructions` or fewer messages. |
| `"tool_use"` | The model called a tool instead of writing the summary. | Resend with `instructions` that tell the model not to call tools. |
| `"refusal"` | The request was declined. | Continue without a summary. |
| `"end_turn"` | The call returned no text. | Continue without a summary. |

The summarization call is subject to the same safeguards as your other requests. After a `"refusal"`, [`stop_details`](https://platform.claude.com/docs/en/build-with-claude/handling-stop-reasons#refusal) identifies the policy category behind it.

### Errors

A compaction request, or a request that carries a block, can also fail outright. Most 400 errors have a message that says what to remove or resend. Some also carry an `error.details.error_code` that starts with `compaction_`. Parameter errors, such as a field that can’t be combined with `compaction`, carry the message only.

| Error | Cause | What to do |
| ----- | ----- | ----- |
| 529 `overloaded_error`, `error.details.error_code` `compaction_unavailable` | A transient server problem while producing a block, or while reading one you sent back. | Retry the request. |
| 400 `compaction_block_misplaced` | Summarized messages remain in front of the block. | Remove them, so the block comes first in `messages`. |
| 400 `compaction_signature_invalid` or `compaction_content_mismatch` | The block’s `signature` or `content` was changed after the API returned it. | Send the block exactly as returned, including its `signature`. |
| 400 | The request carries more than one `compaction` block. | Send exactly one, the newest. |
| 400 | The last `assistant` turn ends in a tool call with no result yet. | Send that turn’s tool results, then compact. |
| 400 `compaction_nothing_to_summarize` | `messages` has no `user` or `assistant` content, for example an empty list. | Send at least one `user` or `assistant` message. |
| 400 with a message that a thinking block is `bound to a different conversation` | On a [model with preserved thinking](https://platform.claude.com/docs/en/build-with-claude/preserved-thinking/prefix-checks#outcomes), a thinking block in the compaction request failed the [prefix check](https://platform.claude.com/docs/en/build-with-claude/preserved-thinking/prefix-checks#prefix-check). | [Handle the error in code](https://platform.claude.com/docs/en/build-with-claude/preserved-thinking/fix-bound-to-a-different-conversation#handle-the-error-in-code), then compact. |
| 400 on the compaction request, with a message that says the `compaction` parameter `requires anthropic-beta: compact-2026-09-04` | The compaction request left out the beta header. | Add the beta header; see [Request a summary](https://platform.claude.com/docs/en/build-with-claude/compaction-on-demand#request-a-summary). |
| 400 on a later request that carries the block: a validation error that says `compaction` is not one of the expected content block types. The message doesn’t mention the header. | That request left out the beta header. | Add the beta header to every request that carries the block; see [Request a summary](https://platform.claude.com/docs/en/build-with-claude/compaction-on-demand#request-a-summary). |
| 400 validation error, such as `messages.0.content.0.compaction.citations: Extra inputs are not permitted` | A block was sent back with fields the API didn’t return, such as `citations: null`. | Send the block exactly as returned; see [Continue from the summary](https://platform.claude.com/docs/en/build-with-claude/compaction-on-demand#continue-from-the-summary). |

## Count compaction usage

The summarization call is billed and rate-limited like any other request, and `usage.iterations` reports it as the `compaction` entry. The top-level `input_tokens` and `output_tokens` are zero because no reply was generated. To count what a conversation consumed, sum across `usage.iterations`, not the top-level fields. Sending a block back on later requests adds no compaction cost.

You have a working loop that compacts a conversation and handles a missing summary. Two pages change how it runs, and you can combine them: [Compaction that keeps recent turns](https://platform.claude.com/docs/en/build-with-claude/compaction-keep-recent-turns) keeps the last turns word for word, and [Compaction in the background](https://platform.claude.com/docs/en/build-with-claude/compaction-background) lets the conversation continue while the summary is written. [Compaction and preserved thinking](https://platform.claude.com/docs/en/build-with-claude/compaction-thinking-blocks) applies if you send thinking blocks back and do either.

## Limits and interactions with other features

* **Threshold compaction and context editing.** You can’t send `compaction` and `context_management` on the same request. Threshold compaction (`compact_20260112`) can’t run on a request that carries a signed block.
* **Message threads.** Compaction on demand is not available with message threads (see [Features that threads don’t support](https://platform.claude.com/docs/en/build-with-claude/message-threads#unsupported)). On the Claude API, Claude Platform on AWS, and Claude in Microsoft Foundry, a thread accepts one form of threshold compaction (see [Message threads](https://platform.claude.com/docs/en/build-with-claude/compaction-threshold#message-threads) on Compaction at a token threshold).
* **Prompt caching.** `cache_control` on the block places a breakpoint after the summary.
* **Mid-conversation system messages and tool changes.** `role: "system"` messages inside the summarized range are summarized too, so their text instructions stop applying once the block replaces them. A [per-message effort](https://platform.claude.com/docs/en/build-with-claude/effort-per-message) level they set isn’t carried over either: until a later message sets a level, turns run at the request’s top-level `output_config.effort`, or the model’s default if you don’t set one. If an instruction or effort level still matters, state it again in a `role: "system"` message. Send that message right after your next new `user` turn, and leave it in your history from then on. For [tool changes](https://platform.claude.com/docs/en/build-with-claude/mid-conversation-system-messages#mid-conversation-tool-changes), and for where that message goes when you keep turns after the block, see [Change the system prompt or tools](https://platform.claude.com/docs/en/build-with-claude/compaction-thinking-blocks#change-the-system-prompt-or-tools).
* **Task budgets.** Don’t send the `remaining` value of a [task budget](https://platform.claude.com/docs/en/build-with-claude/task-budgets) (`output_config.task_budget.remaining`) with `compaction` or on requests that carry the block. Doing so returns a 400 error.
* **Token counting.** The [token counting](https://platform.claude.com/docs/en/build-with-claude/token-counting) endpoint ignores the `compaction` parameter.
* **Async tools.** With [async tools](https://platform.claude.com/docs/en/agents-and-tools/tool-use/async-tools), a `tool_result` block can have `status: "running"`. A request that sets `compaction` returns a 400 error if its `messages` contain such a block. Even after the tool has finished, this applies for as long as the block stays in `messages`. A token counting request that sets `compaction` gets the same error, though that endpoint otherwise ignores the parameter.
* **Content the summary can’t carry.** Images, documents, `container_upload` blocks, and fetched URLs inside the summarized messages are gone once the block replaces them. Restate or re-upload anything a later turn still needs.

## Availability

On-demand compaction is in beta on select models.

### API support

#### Claude API

| API | Status | Models |
| ----- | ----- | ----- |
| [Messages API](https://platform.claude.com/docs/en/build-with-claude/working-with-messages) | Beta | [Claude Fable 5.2](https://platform.claude.com/docs/en/models/fable-5-2/overview), [Claude Mythos 5.2](https://platform.claude.com/docs/en/models/mythos-5-2/overview), [Claude Fable 5.1](https://platform.claude.com/docs/en/models/fable-5-1/overview), [Claude Mythos 5.1](https://platform.claude.com/docs/en/models/mythos-5-1/overview), [Claude Fable 5](https://platform.claude.com/docs/en/models/fable-5/overview), [Claude Mythos 5](https://platform.claude.com/docs/en/models/mythos-5/overview), Claude Mythos Preview, [Claude Opus 5.6](https://platform.claude.com/docs/en/models/opus-5-6/overview), [Claude Opus 5.5](https://platform.claude.com/docs/en/models/opus-5-5/overview), [Claude Opus 5](https://platform.claude.com/docs/en/models/opus-5/overview), [Claude Opus 4.8](https://platform.claude.com/docs/en/models/opus-4-8/overview), [Claude Opus 4.7](https://platform.claude.com/docs/en/models/opus-4-7/overview), [Claude Opus 4.6](https://platform.claude.com/docs/en/models/opus-4-6/overview), [Claude Sonnet 5.6](https://platform.claude.com/docs/en/models/sonnet-5-6/overview), [Claude Sonnet 5.5](https://platform.claude.com/docs/en/models/sonnet-5-5/overview), [Claude Sonnet 5](https://platform.claude.com/docs/en/models/sonnet-5/overview), [Claude Sonnet 4.6](https://platform.claude.com/docs/en/models/sonnet-4-6/overview), [Claude Haiku 5.5](https://platform.claude.com/docs/en/models/haiku-5-5/overview) |

#### [Amazon Bedrock](https://platform.claude.com/docs/en/build-with-claude/claude-in-amazon-bedrock)

| API | Status | Models |
| ----- | ----- | ----- |
| [Messages API](https://platform.claude.com/docs/en/build-with-claude/working-with-messages) | Beta | Claude Fable 5.1, Claude Mythos 5.1, Claude Fable 5, Claude Mythos 5, Claude Opus 5.5, Claude Opus 5, Claude Opus 4.8, Claude Opus 4.7, Claude Sonnet 5.5, Claude Sonnet 5, Claude Haiku 5.5 |

#### [Amazon Bedrock (bedrock-runtime)](https://platform.claude.com/docs/en/build-with-claude/claude-on-amazon-bedrock-legacy)

| API | Status | Models |
| ----- | ----- | ----- |
| [Messages API](https://platform.claude.com/docs/en/build-with-claude/working-with-messages) | Beta<sup>1</sup> | Claude Fable 5.2, Claude Mythos 5.2, Claude Fable 5.1, Claude Mythos 5.1, Claude Fable 5, Claude Opus 5.6, Claude Opus 5.5, Claude Opus 5, Claude Opus 4.8, Claude Opus 4.7, Claude Opus 4.6, Claude Sonnet 5.6, Claude Sonnet 5.5, Claude Sonnet 5, Claude Sonnet 4.6, Claude Haiku 5.5 |

1. Available through the InvokeModel API. Send the beta in the request body, as the `bedrock-runtime` page’s [Send a beta through InvokeModel](https://platform.claude.com/docs/en/build-with-claude/claude-on-amazon-bedrock-legacy#send-a-beta-through-invoke-model) section shows.

#### [Claude Platform on AWS](https://platform.claude.com/docs/en/build-with-claude/claude-platform-on-aws)

| API | Status | Models |
| ----- | ----- | ----- |
| [Messages API](https://platform.claude.com/docs/en/build-with-claude/working-with-messages) | Beta | Claude Fable 5.2, Claude Fable 5.1, Claude Fable 5, Claude Opus 5.6, Claude Opus 5.5, Claude Opus 5, Claude Opus 4.8, Claude Opus 4.7, Claude Opus 4.6, Claude Sonnet 5.6, Claude Sonnet 5.5, Claude Sonnet 5, Claude Sonnet 4.6, Claude Haiku 5.5 |

#### [Claude Models on Google Cloud (Anthropic managed)](https://platform.claude.com/docs/en/build-with-claude/claude-models-on-google-cloud/anthropic-managed), [Claude Models on Google Cloud (Google managed)](https://platform.claude.com/docs/en/build-with-claude/claude-models-on-google-cloud/google-managed), [Microsoft Foundry (hosted on Anthropic)](https://platform.claude.com/docs/en/build-with-claude/claude-in-microsoft-foundry)

| API | Status | Models |
| ----- | ----- | ----- |
| [Messages API](https://platform.claude.com/docs/en/build-with-claude/working-with-messages) | Beta | Claude Fable 5.2, Claude Mythos 5.2, Claude Fable 5.1, Claude Mythos 5.1, Claude Fable 5, Claude Mythos 5, Claude Opus 5.6, Claude Opus 5.5, Claude Opus 5, Claude Opus 4.8, Claude Opus 4.7, Claude Opus 4.6, Claude Sonnet 5.6, Claude Sonnet 5.5, Claude Sonnet 5, Claude Sonnet 4.6, Claude Haiku 5.5 |

#### [Microsoft Foundry (hosted on Azure)](https://platform.claude.com/docs/en/build-with-claude/claude-in-microsoft-foundry)

| API | Status | Models |
| ----- | ----- | ----- |
| [Messages API](https://platform.claude.com/docs/en/build-with-claude/working-with-messages) | Beta | Claude Opus 5.5, Claude Opus 5, Claude Opus 4.8, Claude Sonnet 5.6, Claude Sonnet 5.5, Claude Sonnet 5, Claude Haiku 5.5 |

### Required beta headers

[Beta headers overview](https://platform.claude.com/docs/en/api/beta-headers)

Beta headers allow you to access experimental features and new model capabilities before they become part of the standard API.

* `compact-2026-09-04`