---
title: Compaction overview
url: https://platform.claude.com/docs/en/build-with-claude/compaction
description: Learn what compaction does, how compaction on demand and compaction at a token threshold differ, and which page covers your task.
---

Compaction replaces the older turns of a conversation with a summary that Claude writes on the server, so you need no summarization code of your own. It keeps a long conversation or agent task inside the context window, and it keeps the active context small, because response quality degrades as a conversation grows.

If you want to skip this overview, start with [Compaction on demand](https://platform.claude.com/docs/en/build-with-claude/compaction-on-demand) to add compaction to your application. Although both it and [Compaction at a token threshold](https://platform.claude.com/docs/en/build-with-claude/compaction-threshold) are in beta, Compaction on demand covers more common use cases. To clear old tool results or old thinking blocks by rule instead of summarizing them, see [Context editing](https://platform.claude.com/docs/en/build-with-claude/context-editing).

## Choose how to compact

Use on-demand compaction wherever it is available.

|  | [Compaction on demand](https://platform.claude.com/docs/en/build-with-claude/compaction-on-demand) | [Compaction at a token threshold](https://platform.claude.com/docs/en/build-with-claude/compaction-threshold) | [Your own summarizer](https://platform.claude.com/docs/en/build-with-claude/compaction-thinking-blocks#own-summary) |
| ----- | ----- | ----- | ----- |
| **Who decides when** | You, by sending a request | The API, when input tokens reach the trigger you set | You |
| **Code you write** | A [compaction loop](https://platform.claude.com/docs/en/build-with-claude/compaction-on-demand#compact-in-a-loop) that requests the summary and swaps it in | One parameter on your ordinary requests | The summarization call, its prompt, and the history rewrite |
| **What you send back afterward** | The returned block first in `messages`, in place of the messages it summarizes | The response, appended as usual. The API drops what came before the block | Your summary, as a message of your own |
| **Recent turns stay word for word** | Yes: [Compaction that keeps recent turns](https://platform.claude.com/docs/en/build-with-claude/compaction-keep-recent-turns) | Yes, by [pausing after compaction](https://platform.claude.com/docs/en/build-with-claude/compaction-threshold#pausing-after-compaction) and reinserting them | Yes |
| **Runs in the background** | Yes: [Compaction in the background](https://platform.claude.com/docs/en/build-with-claude/compaction-background) | No: it runs inside the request that reaches the threshold | Yes, in your own code |
| **Kept turns keep their thinking**, on models with [preserved thinking](https://platform.claude.com/docs/en/build-with-claude/preserved-thinking) | Yes, under the conditions in [Compaction and preserved thinking](https://platform.claude.com/docs/en/build-with-claude/compaction-thinking-blocks) | No: strip the thinking from the turns you reinsert, or let the API drop it with `prefix_mismatch_behavior: "drop_block"` (see the [threshold compaction examples](https://platform.claude.com/docs/en/build-with-claude/compaction-threshold#examples)) | No: that thinking [fails the prefix check](https://platform.claude.com/docs/en/build-with-claude/compaction-thinking-blocks#own-summary) |
| **Beta header, parameter, and platforms** | `compact-2026-09-04` and the top-level `compaction` parameter. Platforms: see the [on-demand API support section](https://platform.claude.com/docs/en/build-with-claude/compaction-on-demand#availability-feature-support) | See the [threshold API support section](https://platform.claude.com/docs/en/build-with-claude/compaction-threshold#availability-feature-support) and [Basic usage](https://platform.claude.com/docs/en/build-with-claude/compaction-threshold#basic-usage) | None. It runs in your code |
| **Choose it when** | Your application needs to control when compaction occurs, can’t pause while a summary is written, or must keep recent turns and their thinking | You want the API to manage context inside ordinary requests | You already run your own summarizer and it replaces the whole history with the summary |

## On-demand compaction options

[Compaction on demand](https://platform.claude.com/docs/en/build-with-claude/compaction-on-demand) shows a loop that summarizes the whole conversation while your application waits. The first two pages in this list change how that loop runs, and you can combine them. The third applies if you send thinking blocks back and do either.

* [Compaction that keeps recent turns](https://platform.claude.com/docs/en/build-with-claude/compaction-keep-recent-turns): when the last few turns must reach Claude word for word. The summary covers only the older turns.
* [Compaction in the background](https://platform.claude.com/docs/en/build-with-claude/compaction-background): when the conversation can’t pause for the summary. The request runs while work continues, and you swap the block in when it arrives.
* [Compaction and preserved thinking](https://platform.claude.com/docs/en/build-with-claude/compaction-thinking-blocks): if you send thinking blocks back on a model with preserved thinking and you keep recent turns or compact in the background. Otherwise skip it.
* [Write your own summarization prompt](https://platform.claude.com/docs/en/build-with-claude/compaction-on-demand#write-your-own-summarization-prompt): when the default summary drops something a later turn needs. Your prompt replaces the default one.
* [Compact again](https://platform.claude.com/docs/en/build-with-claude/compaction-on-demand#compact-again): when a conversation that already starts with a compaction block grows long again.

Find these topics on other pages:

* [Request a summary](https://platform.claude.com/docs/en/build-with-claude/compaction-on-demand#request-a-summary) is on Compaction on demand.
* [Continue from the summary](https://platform.claude.com/docs/en/build-with-claude/compaction-on-demand#continue-from-the-summary) is on Compaction on demand. The conditions that keep thinking valid in the turns you keep are on [Compaction and preserved thinking](https://platform.claude.com/docs/en/build-with-claude/compaction-thinking-blocks).
* When no summary comes back: see [Handle a missing summary or an error](https://platform.claude.com/docs/en/build-with-claude/compaction-on-demand#when-no-summary-comes-back) on Compaction on demand.
* How it fits with the rest of the API: see [Limits and interactions with other features](https://platform.claude.com/docs/en/build-with-claude/compaction-on-demand#how-it-fits-with-the-rest-of-the-api) on Compaction on demand.
* Understanding usage: see [Count compaction usage](https://platform.claude.com/docs/en/build-with-claude/compaction-on-demand#understanding-usage) for on-demand compaction, or [Understanding usage](https://platform.claude.com/docs/en/build-with-claude/compaction-threshold#understanding-usage) for threshold compaction.
* Message threads: see [Message threads](https://platform.claude.com/docs/en/build-with-claude/compaction-threshold#message-threads) on Compaction at a token threshold. Compaction on demand is not available with threads.
* Compatibility: each kind has its own beta header, so each page has its own section: [API support for on-demand compaction](https://platform.claude.com/docs/en/build-with-claude/compaction-on-demand#availability-feature-support) and [API support for threshold compaction](https://platform.claude.com/docs/en/build-with-claude/compaction-threshold#availability-feature-support).

Threshold compaction has its own page: [Compaction at a token threshold](https://platform.claude.com/docs/en/build-with-claude/compaction-threshold).