---
title: Compaction that keeps recent turns
url: https://platform.claude.com/docs/en/build-with-claude/compaction-keep-recent-turns
description: Summarize the older turns of a conversation with on-demand compaction and send the most recent turns after the summary, word for word.
featureMetadata:
  status: beta
  betaHeader: compact-2026-09-04
  supportedModels:
    - claude-fable-5-2
    - claude-mythos-5-2
    - claude-fable-5-1
    - claude-mythos-5-1
    - claude-fable-5
    - claude-mythos-5
    - claude-mythos-preview
    - claude-opus-5-6
    - claude-opus-5-5
    - claude-opus-5
    - claude-sonnet-5-6
    - claude-sonnet-5-5
    - claude-sonnet-5
    - claude-haiku-5-5
    - claude-opus-4-8
    - claude-opus-4-7
    - claude-opus-4-6
    - claude-sonnet-4-6
  supportedPlatforms:
    Claude API: beta
    Amazon Bedrock: beta
    Amazon Bedrock (bedrock-runtime):
      availability: beta
      note: Available through the InvokeModel API. Send the beta in the request body, as the `bedrock-runtime` page's [Send a beta through InvokeModel](https://platform.claude.com/docs/en/build-with-claude/claude-on-amazon-bedrock-legacy#send-a-beta-through-invoke-model) section shows.
    Claude Platform on AWS: beta
    Claude Models on Google Cloud (Google managed): beta
    Microsoft Foundry: beta
---

Keep-tail compaction keeps the last few turns of a conversation word for word after the summary. It changes two things in the [compaction loop](https://platform.claude.com/docs/en/build-with-claude/compaction-on-demand#compact-in-a-loop): which messages go into the compaction request, and what you send after the block. Everything in [Continue from the summary](https://platform.claude.com/docs/en/build-with-claude/compaction-on-demand#continue-from-the-summary) applies unchanged.

## Choose which turns to keep

No parameter sets which turns are kept. You pick a cut point in your history: the messages before it go into the compaction request, and the messages from it on are kept.

Kept turns go back to Claude at full length, so the more you keep, the less room the compaction frees.

Put the cut where no tool call is left open, with each tool call and its result on the same side. If the messages you send end in an `assistant` turn whose tool call has no result yet, the API rejects the compaction request.

## Compact the older turns and send the rest after the block

To keep a tail of recent turns word for word, leave those turns out of the compaction request. The API summarizes every message it is sent, so send only the older turns, then put the block in front of the turns you kept.

Send the kept turns exactly as they are in your history, thinking blocks included. Both requests carry the beta header, as in [Request a summary](https://platform.claude.com/docs/en/build-with-claude/compaction-on-demand#request-a-summary).

In the following example, the history holds two turns, and the cut keeps the second. The compaction request carries the first turn:

```json
{
  "model": "claude-opus-5-6",
  "max_tokens": 16000,
  "messages": [
    {
      "role": "user",
      "content": "I am building a recipe app. Help me name the main entities in the data model."
    },
    {
      "role": "assistant",
      "content": "Start with Recipe, Ingredient, and Step. Add a RecipeIngredient entry that holds the quantity and unit for each ingredient in a recipe."
    }
  ],
  "compaction": { "type": "summarize" }
}
```

The next request sends the returned block first, then the kept turn exactly as it was, then the new `user` message. [Continue from the summary](https://platform.claude.com/docs/en/build-with-claude/compaction-on-demand#continue-from-the-summary) shows a request that starts with a block.

The following program is the loop from [Compact in a loop](https://platform.claude.com/docs/en/build-with-claude/compaction-on-demand#compact-in-a-loop), changed to keep the last two turns. The highlighted lines show where it differs from the loop.

<CodeGroup exclude="shell:cURL, shell:CLI">
  <CodeGroupItem language="cURL">
    This workflow needs more logic than a single shell command. Use the Anthropic SDK to run it.
  </CodeGroupItem>

  <CodeGroupItem language="CLI">
    This workflow needs more logic than a single shell command. Use the Anthropic SDK to run it.
  </CodeGroupItem>

  ```python Python
  from anthropic.types.beta import BetaMessageParam

  client = anthropic.Anthropic()

  # Set this near your real input budget. It is low here so a short conversation compacts.
  COMPACT_AT_TOKENS = 2000
  SYSTEM = "You help design a recipe app's data model. Keep answers short."
  KEEP_TURNS = 2

  QUESTIONS = [
      "What are the main entities in the data model?",
      "Which fields should Recipe have?",
      "Which fields should Ingredient have?",
      "Which fields should RecipeIngredient have?",
      "Which fields should Step have?",
      "Which indexes should these tables have?",
      "Which fields should be required?",
      "Which fields should have default values?",
  ]

  history: list[BetaMessageParam] = []
  for turn, question in enumerate(QUESTIONS, start=1):
      history.append({"role": "user", "content": question})
      response = client.beta.messages.create(
          model="claude-opus-5-6",
          max_tokens=8192,
          system=SYSTEM,
          betas=["compact-2026-09-04"],
          messages=history,
      )
      history.append({"role": "assistant", "content": response.content})

      # The next request sends this reply too, so count it.
      conversation_tokens = response.usage.input_tokens + response.usage.output_tokens
      if conversation_tokens > COMPACT_AT_TOKENS and KEEP_TURNS < turn < len(QUESTIONS):
          # A turn is one user message and one assistant reply,
          # so the kept turns start with a user message.
          split = -2 * KEEP_TURNS
          older, recent = history[:split], history[split:]
          summary = client.beta.messages.create(
              model="claude-opus-5-6",
              max_tokens=16000,
              system=SYSTEM,
              betas=["compact-2026-09-04"],
              messages=older,
              compaction={"type": "summarize"},
          )
          if summary.stop_reason == "compaction":
              history = [{"role": "assistant", "content": summary.content}, *recent]
              print(f"Kept {len(recent) // 2} turns after the block")
  ```

  ```typescript TypeScript
  const client = new Anthropic();

  // Set this near your real input budget. It is low here so a short conversation compacts.
  const compactAtTokens = 2000;
  const systemPrompt = "You help design a recipe app's data model. Keep answers short.";
  const keepTurns = 2;

  const questions = [
    "What are the main entities in the data model?",
    "Which fields should Recipe have?",
    "Which fields should Ingredient have?",
    "Which fields should RecipeIngredient have?",
    "Which fields should Step have?",
    "Which indexes should these tables have?",
    "Which fields should be required?",
    "Which fields should have default values?"
  ];

  let history: Anthropic.Beta.Messages.BetaMessageParam[] = [];
  for (const [index, question] of questions.entries()) {
    const turn = index + 1;
    history.push({ role: "user", content: question });
    const response = await client.beta.messages.create({
      model: "claude-opus-5-6",
      max_tokens: 8192,
      system: systemPrompt,
      betas: ["compact-2026-09-04"],
      messages: history
    });
    history.push({ role: "assistant", content: response.content });

    // The next request sends this reply too, so count it.
    const conversationTokens = response.usage.input_tokens + response.usage.output_tokens;
    if (conversationTokens > compactAtTokens && turn > keepTurns && turn < questions.length) {
      // A turn is one user message and one assistant reply, so the kept turns start with a user message.
      const older = history.slice(0, -2 * keepTurns);
      const recent = history.slice(-2 * keepTurns);
      const summary = await client.beta.messages.create({
        model: "claude-opus-5-6",
        max_tokens: 16000,
        system: systemPrompt,
        betas: ["compact-2026-09-04"],
        messages: older,
        compaction: { type: "summarize" }
      });
      if (summary.stop_reason === "compaction") {
        history = [{ role: "assistant", content: summary.content }, ...recent];
        console.log(`Kept ${recent.length / 2} turns after the block`);
      }
    }
  }
  ```

  ```csharp C#
  using Anthropic.Models.Beta;
  using Anthropic.Models.Beta.Messages;
  using Model = Anthropic.Models.Messages.Model;

  AnthropicClient client = new();

  // Set this near your real input budget. It is low here so a short conversation compacts.
  const int CompactAtTokens = 2000;
  const string SystemPrompt = "You help design a recipe app's data model. Keep answers short.";
  const int KeepTurns = 2;

  string[] questions =
  [
      "What are the main entities in the data model?",
      "Which fields should Recipe have?",
      "Which fields should Ingredient have?",
      "Which fields should RecipeIngredient have?",
      "Which fields should Step have?",
      "Which indexes should these tables have?",
      "Which fields should be required?",
      "Which fields should have default values?",
  ];

  List<BetaMessageParam> history = [];
  foreach (var (index, question) in questions.Index())
  {
      var turn = index + 1;
      history.Add(new BetaUserMessageParam { Content = question });
      var response = await client.Beta.Messages.Create(new MessageCreateParams
      {
          Model = Model.ClaudeOpus5_6,
          MaxTokens = 8192,
          System = SystemPrompt,
          Betas = [AnthropicBeta.Compact2026_09_04],
          Messages = history,
      });
      history.Add(new BetaAssistantMessageParam
      {
          Content = response.Content.Select(block => new BetaContentBlockParam(block.Json)).ToList(),
      });

      // The next request sends this reply too, so count it.
      var conversationTokens = response.Usage.InputTokens + response.Usage.OutputTokens;
      if (conversationTokens > CompactAtTokens && turn > KeepTurns && turn < questions.Length)
      {
          // A turn is one user message and one assistant reply, so the kept turns start with a user message.
          var older = history[..^(2 * KeepTurns)];
          var recent = history[^(2 * KeepTurns)..];
          var summary = await client.Beta.Messages.Create(new MessageCreateParams
          {
              Model = Model.ClaudeOpus5_6,
              MaxTokens = 16000,
              System = SystemPrompt,
              Betas = [AnthropicBeta.Compact2026_09_04],
              Messages = older,
              Compaction = new BetaCompactionConfig(), // type defaults to "summarize"
          });
          if (summary.StopReason == BetaStopReason.Compaction)
          {
              history =
              [
                  new BetaAssistantMessageParam
                  {
                      Content = summary.Content.Select(block => new BetaContentBlockParam(block.Json)).ToList(),
                  },
                  .. recent,
              ];
              Console.WriteLine($"Kept {recent.Count / 2} turns after the block");
          }
      }
  }
  ```

  ```go Go
  ctx := context.Background()
  client := anthropic.NewClient()

  // Set this near your real input budget. It is low here so a short conversation compacts.
  const compactAtTokens = 2000
  system := []anthropic.BetaTextBlockParam{{Text: "You help design a recipe app's data model. Keep answers short."}}
  const keepTurns = 2

  questions := []string{
  	"What are the main entities in the data model?",
  	"Which fields should Recipe have?",
  	"Which fields should Ingredient have?",
  	"Which fields should RecipeIngredient have?",
  	"Which fields should Step have?",
  	"Which indexes should these tables have?",
  	"Which fields should be required?",
  	"Which fields should have default values?",
  }

  var history []anthropic.BetaMessageParam
  for i, question := range questions {
  	turn := i + 1
  	history = append(history, anthropic.NewBetaUserMessage(anthropic.NewBetaTextBlock(question)))
  	response, err := client.Beta.Messages.New(ctx, anthropic.BetaMessageNewParams{
  		Model:     anthropic.ModelClaudeOpus5_6,
  		MaxTokens: 8192,
  		System:    system,
  		Betas:     []anthropic.AnthropicBeta{anthropic.AnthropicBetaCompact2026_09_04},
  		Messages:  history,
  	})
  	if err != nil {
  		log.Fatal(err)
  	}
  	history = append(history, response.ToParam())

  	// The next request sends this reply too, so count it.
  	conversationTokens := response.Usage.InputTokens + response.Usage.OutputTokens
  	if conversationTokens > compactAtTokens && turn > keepTurns && turn < len(questions) {
  		// A turn is one user message and one assistant reply, so the kept turns start with a user message.
  		split := len(history) - 2*keepTurns
  		older, recent := history[:split], history[split:]
  		summary, err := client.Beta.Messages.New(ctx, anthropic.BetaMessageNewParams{
  			Model:     anthropic.ModelClaudeOpus5_6,
  			MaxTokens: 16000,
  			System:    system,
  			Betas:     []anthropic.AnthropicBeta{anthropic.AnthropicBetaCompact2026_09_04},
  			Messages:  older,
  			Compaction: anthropic.BetaCompactionConfigUnionParam{
  				OfSummarize: &anthropic.BetaSummarizeCompactionParam{},
  			},
  		})
  		if err != nil {
  			log.Fatal(err)
  		}
  		if summary.StopReason == anthropic.BetaStopReasonCompaction {
  			history = slices.Replace(history, 0, split, summary.ToParam())
  			fmt.Printf("Kept %d turns after the block\n", len(recent)/2)
  		}
  	}
  }
  ```

  ```java Java
  import com.anthropic.models.beta.AnthropicBeta;
  import com.anthropic.models.beta.messages.BetaCompactionConfig;
  import com.anthropic.models.beta.messages.BetaMessageParam;
  import com.anthropic.models.beta.messages.BetaStopReason;
  import com.anthropic.models.beta.messages.MessageCreateParams;

  // Set this near your real input budget. It is low here so a short conversation compacts.
  static final long COMPACT_AT_TOKENS = 2000;
  static final String SYSTEM = "You help design a recipe app's data model. Keep answers short.";
  static final int KEEP_TURNS = 2;

  void main() {
      var client = AnthropicOkHttpClient.fromEnv();

      var questions = List.of(
          "What are the main entities in the data model?",
          "Which fields should Recipe have?",
          "Which fields should Ingredient have?",
          "Which fields should RecipeIngredient have?",
          "Which fields should Step have?",
          "Which indexes should these tables have?",
          "Which fields should be required?",
          "Which fields should have default values?"
      );

      var history = new ArrayList<BetaMessageParam>();
      for (int turn = 1; turn <= questions.size(); turn++) {
          history.add(BetaMessageParam.ofUser(questions.get(turn - 1)));
          var params = MessageCreateParams.builder()
              .model(Model.CLAUDE_OPUS_5_6)
              .maxTokens(8192)
              .system(SYSTEM)
              .addBeta(AnthropicBeta.COMPACT_2026_09_04)
              .messages(history)
              .build();
          var response = client.beta().messages().create(params);
          history.add(response.toParam());

          // The next request sends this reply too, so count it.
          long conversationTokens = response.usage().inputTokens() + response.usage().outputTokens();
          if (conversationTokens > COMPACT_AT_TOKENS && turn > KEEP_TURNS && turn < questions.size()) {
              // A turn is one user message and one assistant reply, so the kept turns start with a user message.
              var older = history.subList(0, history.size() - 2 * KEEP_TURNS);
              var summaryParams = MessageCreateParams.builder()
                  .model(Model.CLAUDE_OPUS_5_6)
                  .maxTokens(16000)
                  .system(SYSTEM)
                  .addBeta(AnthropicBeta.COMPACT_2026_09_04)
                  .messages(older)
                  .compaction(BetaCompactionConfig.builder().build()) // type defaults to "summarize"
                  .build();
              var summary = client.beta().messages().create(summaryParams);
              if (summary.stopReason().map(BetaStopReason.COMPACTION::equals).orElse(false)) {
                  older.clear();
                  history.addFirst(summary.toParam());
                  IO.println("Kept " + (history.size() - 1) / 2 + " turns after the block");
              }
          }
      }
  }
  ```

  ```php PHP
  use Anthropic\Beta\AnthropicBeta;
  use Anthropic\Beta\Messages\BetaCompactionConfig;
  use Anthropic\Beta\Messages\BetaMessageParam;
  use Anthropic\Beta\Messages\BetaMessageParam\Role;
  use Anthropic\Beta\Messages\BetaStopReason;

  $client = new Client();

  // Set this near your real input budget. It is low here so a short conversation compacts.
  const COMPACT_AT_TOKENS = 2000;
  const SYSTEM = "You help design a recipe app's data model. Keep answers short.";
  const KEEP_TURNS = 2;

  $questions = [
      'What are the main entities in the data model?',
      'Which fields should Recipe have?',
      'Which fields should Ingredient have?',
      'Which fields should RecipeIngredient have?',
      'Which fields should Step have?',
      'Which indexes should these tables have?',
      'Which fields should be required?',
      'Which fields should have default values?',
  ];

  $history = [];
  foreach ($questions as $index => $question) {
      $turn = $index + 1;
      $history[] = BetaMessageParam::with(role: Role::USER, content: $question);
      $response = $client->beta->messages->create(
          model: Model::CLAUDE_OPUS_5_6,
          maxTokens: 8192,
          system: SYSTEM,
          betas: [AnthropicBeta::COMPACT_2026_09_04],
          messages: $history,
      );
      $history[] = BetaMessageParam::with(role: Role::ASSISTANT, content: $response->content);

      // The next request sends this reply too, so count it.
      $conversationTokens = $response->usage->inputTokens + $response->usage->outputTokens;
      if ($conversationTokens > COMPACT_AT_TOKENS && $turn > KEEP_TURNS && $turn < count($questions)) {
          // A turn is one user message and one assistant reply, so the kept turns start with a user message.
          $older = array_slice($history, 0, -2 * KEEP_TURNS);
          $recent = array_slice($history, -2 * KEEP_TURNS);
          $summary = $client->beta->messages->create(
              model: Model::CLAUDE_OPUS_5_6,
              maxTokens: 16000,
              system: SYSTEM,
              betas: [AnthropicBeta::COMPACT_2026_09_04],
              messages: $older,
              compaction: new BetaCompactionConfig(), // type defaults to 'summarize'
          );
          if ($summary->stopReason === BetaStopReason::COMPACTION->value) {
              $history = [BetaMessageParam::with(role: Role::ASSISTANT, content: $summary->content), ...$recent];
              printf("Kept %d turns after the block\n", intdiv(count($recent), 2));
          }
      }
  }
  ```

  ```ruby Ruby
  client = Anthropic::Client.new

  # Set this near your real input budget. It is low here so a short conversation compacts.
  COMPACT_AT_TOKENS = 2000
  SYSTEM = "You help design a recipe app's data model. Keep answers short."
  KEEP_TURNS = 2

  questions = [
    "What are the main entities in the data model?",
    "Which fields should Recipe have?",
    "Which fields should Ingredient have?",
    "Which fields should RecipeIngredient have?",
    "Which fields should Step have?",
    "Which indexes should these tables have?",
    "Which fields should be required?",
    "Which fields should have default values?"
  ]

  history = []
  questions.each.with_index(1) do |question, turn|
    history << { role: "user", content: question }
    response = client.beta.messages.create(
      model: Anthropic::Model::CLAUDE_OPUS_5_6,
      max_tokens: 8192,
      system_: SYSTEM,
      betas: [Anthropic::AnthropicBeta::COMPACT_2026_09_04],
      messages: history
    )
    history << { role: "assistant", content: response.content }

    # The next request sends this reply too, so count it.
    conversation_tokens = response.usage.input_tokens + response.usage.output_tokens
    if conversation_tokens > COMPACT_AT_TOKENS && turn > KEEP_TURNS && turn < questions.length
      # A turn is one user message and one assistant reply, so the kept turns start with a user message.
      older, recent = history[...-2 * KEEP_TURNS], history.last(2 * KEEP_TURNS)
      summary = client.beta.messages.create(
        model: Anthropic::Model::CLAUDE_OPUS_5_6,
        max_tokens: 16000,
        system_: SYSTEM,
        betas: [Anthropic::AnthropicBeta::COMPACT_2026_09_04],
        messages: older,
        compaction: { type: "summarize" }
      )
      if summary.stop_reason == :compaction
        history = [{ role: "assistant", content: summary.content }, *recent]
        puts "Kept #{recent.length / 2} turns after the block"
      end
    end
  end
  ```

  ```rust Rust
  use anthropic::{
      Client,
      types::{
          beta::{
              AnthropicBeta,
              messages::{
                  BetaCompactionConfig, BetaMessageParam, BetaStopReason, MessageCreateParams,
              },
          },
          messages::Model,
      },
  };

  #[tokio::main]
  async fn main() -> anthropic::Result<()> {
      let client = Client::from_env()?;

      // Set this near your real input budget. It is low here so a short conversation compacts.
      const COMPACT_AT_TOKENS: i64 = 2000;
      const SYSTEM: &str = "You help design a recipe app's data model. Keep answers short.";
      const KEEP_TURNS: usize = 2;

      let questions = [
          "What are the main entities in the data model?",
          "Which fields should Recipe have?",
          "Which fields should Ingredient have?",
          "Which fields should RecipeIngredient have?",
          "Which fields should Step have?",
          "Which indexes should these tables have?",
          "Which fields should be required?",
          "Which fields should have default values?",
      ];

      let mut params = MessageCreateParams::builder()
          .model(Model::ClaudeOpus5_6)
          .max_tokens(8192)
          .messages([])
          .system(SYSTEM)
          .add_beta(AnthropicBeta::Compact2026_09_04)
          .build();
      for (turn, question) in (1..).zip(questions) {
          params = params.add_message(BetaMessageParam::user(question));
          let response = client.beta().messages().create(&params).await?;
          // The next request sends this reply too, so count it.
          let conversation_tokens = response.usage.input_tokens + response.usage.output_tokens;
          params = params.add_message(response);

          if conversation_tokens > COMPACT_AT_TOKENS && KEEP_TURNS < turn && turn < questions.len() {
              // A turn is one user message and one assistant reply,
              // so the kept turns start with a user message.
              let split = params.messages.len() - 2 * KEEP_TURNS;
              let older = params.messages[..split].to_vec();
              let summary_params = params
                  .clone()
                  .max_tokens(16_000)
                  .messages(older)
                  .compaction(BetaCompactionConfig::summarize());
              let summary = client.beta().messages().create(summary_params).await?;
              if summary.stop_reason == Some(BetaStopReason::Compaction) {
                  params.messages.splice(..split, [summary.into()]);
                  println!("Kept {KEEP_TURNS} turns after the block");
              }
          }
      }
      Ok(())
  }
  ```
</CodeGroup>

* **Picking the cut:** The program keeps the last two turns, where a turn is one `user` message and the reply to it. It splits the history four messages from the end, so the kept turns start with a `user` message.
* **Deciding when to compact:** The size check also requires that the conversation has more turns than the program keeps, so the older part is never empty.
* **The compaction request:** Where the loop sends the whole history, this version sends only the older messages.
* **The swap:** Where the loop replaces the whole history with the returned message, this version’s new history is the returned message followed by the kept turns.

The `stop_reason` check and every request after the swap are unchanged from the loop.

## Keep thinking valid in the kept turns

This section applies if you send thinking blocks back on a model with [preserved thinking](https://platform.claude.com/docs/en/build-with-claude/preserved-thinking). The thinking in the kept turns stays valid only while the [conditions for kept thinking](https://platform.claude.com/docs/en/build-with-claude/compaction-thinking-blocks#conditions-for-kept-thinking-to-stay-valid) hold. One of them limits where the cut can fall.

The program’s cut, between a reply and the next `user` message, meets that condition. So does a cut at the end of a request you already made: compact exactly that request’s `messages`, and keep everything your history has gained since.

## Availability

Keep-tail compaction is in beta on select models.

### API support

#### Claude API

| API | Status | Models |
| ----- | ----- | ----- |
| [Messages API](https://platform.claude.com/docs/en/build-with-claude/working-with-messages) | Beta | [Claude Fable 5.2](https://platform.claude.com/docs/en/models/fable-5-2/overview), [Claude Mythos 5.2](https://platform.claude.com/docs/en/models/mythos-5-2/overview), [Claude Fable 5.1](https://platform.claude.com/docs/en/models/fable-5-1/overview), [Claude Mythos 5.1](https://platform.claude.com/docs/en/models/mythos-5-1/overview), [Claude Fable 5](https://platform.claude.com/docs/en/models/fable-5/overview), [Claude Mythos 5](https://platform.claude.com/docs/en/models/mythos-5/overview), Claude Mythos Preview, [Claude Opus 5.6](https://platform.claude.com/docs/en/models/opus-5-6/overview), [Claude Opus 5.5](https://platform.claude.com/docs/en/models/opus-5-5/overview), [Claude Opus 5](https://platform.claude.com/docs/en/models/opus-5/overview), [Claude Opus 4.8](https://platform.claude.com/docs/en/models/opus-4-8/overview), [Claude Opus 4.7](https://platform.claude.com/docs/en/models/opus-4-7/overview), [Claude Opus 4.6](https://platform.claude.com/docs/en/models/opus-4-6/overview), [Claude Sonnet 5.6](https://platform.claude.com/docs/en/models/sonnet-5-6/overview), [Claude Sonnet 5.5](https://platform.claude.com/docs/en/models/sonnet-5-5/overview), [Claude Sonnet 5](https://platform.claude.com/docs/en/models/sonnet-5/overview), [Claude Sonnet 4.6](https://platform.claude.com/docs/en/models/sonnet-4-6/overview), [Claude Haiku 5.5](https://platform.claude.com/docs/en/models/haiku-5-5/overview) |

#### [Amazon Bedrock](https://platform.claude.com/docs/en/build-with-claude/claude-in-amazon-bedrock)

| API | Status | Models |
| ----- | ----- | ----- |
| [Messages API](https://platform.claude.com/docs/en/build-with-claude/working-with-messages) | Beta | Claude Fable 5.1, Claude Mythos 5.1, Claude Fable 5, Claude Mythos 5, Claude Opus 5.5, Claude Opus 5, Claude Opus 4.8, Claude Opus 4.7, Claude Sonnet 5.5, Claude Sonnet 5, Claude Haiku 5.5 |

#### [Amazon Bedrock (bedrock-runtime)](https://platform.claude.com/docs/en/build-with-claude/claude-on-amazon-bedrock-legacy)

| API | Status | Models |
| ----- | ----- | ----- |
| [Messages API](https://platform.claude.com/docs/en/build-with-claude/working-with-messages) | Beta<sup>1</sup> | Claude Fable 5.2, Claude Mythos 5.2, Claude Fable 5.1, Claude Mythos 5.1, Claude Fable 5, Claude Opus 5.6, Claude Opus 5.5, Claude Opus 5, Claude Opus 4.8, Claude Opus 4.7, Claude Opus 4.6, Claude Sonnet 5.6, Claude Sonnet 5.5, Claude Sonnet 5, Claude Sonnet 4.6, Claude Haiku 5.5 |

1. Available through the InvokeModel API. Send the beta in the request body, as the `bedrock-runtime` page’s [Send a beta through InvokeModel](https://platform.claude.com/docs/en/build-with-claude/claude-on-amazon-bedrock-legacy#send-a-beta-through-invoke-model) section shows.

#### [Claude Platform on AWS](https://platform.claude.com/docs/en/build-with-claude/claude-platform-on-aws)

| API | Status | Models |
| ----- | ----- | ----- |
| [Messages API](https://platform.claude.com/docs/en/build-with-claude/working-with-messages) | Beta | Claude Fable 5.2, Claude Fable 5.1, Claude Fable 5, Claude Opus 5.6, Claude Opus 5.5, Claude Opus 5, Claude Opus 4.8, Claude Opus 4.7, Claude Opus 4.6, Claude Sonnet 5.6, Claude Sonnet 5.5, Claude Sonnet 5, Claude Sonnet 4.6, Claude Haiku 5.5 |

#### [Claude Models on Google Cloud (Google managed)](https://platform.claude.com/docs/en/build-with-claude/claude-models-on-google-cloud/google-managed), [Microsoft Foundry (hosted on Anthropic)](https://platform.claude.com/docs/en/build-with-claude/claude-in-microsoft-foundry)

| API | Status | Models |
| ----- | ----- | ----- |
| [Messages API](https://platform.claude.com/docs/en/build-with-claude/working-with-messages) | Beta | Claude Fable 5.2, Claude Mythos 5.2, Claude Fable 5.1, Claude Mythos 5.1, Claude Fable 5, Claude Mythos 5, Claude Opus 5.6, Claude Opus 5.5, Claude Opus 5, Claude Opus 4.8, Claude Opus 4.7, Claude Opus 4.6, Claude Sonnet 5.6, Claude Sonnet 5.5, Claude Sonnet 5, Claude Sonnet 4.6, Claude Haiku 5.5 |

#### [Microsoft Foundry (hosted on Azure)](https://platform.claude.com/docs/en/build-with-claude/claude-in-microsoft-foundry)

| API | Status | Models |
| ----- | ----- | ----- |
| [Messages API](https://platform.claude.com/docs/en/build-with-claude/working-with-messages) | Beta | Claude Opus 5.5, Claude Opus 5, Claude Opus 4.8, Claude Sonnet 5.6, Claude Sonnet 5.5, Claude Sonnet 5, Claude Haiku 5.5 |

### Required beta headers

[Beta headers overview](https://platform.claude.com/docs/en/api/beta-headers)

Beta headers allow you to access experimental features and new model capabilities before they become part of the standard API.

* `compact-2026-09-04`
