---
title: Files API
url: https://platform.claude.com/docs/en/build-with-claude/files
description: Upload files once, reference them by file_id in Messages requests, and download outputs created by skills or the code execution tool.
featureMetadata:
  status: stable
  zdr:
    eligibility: not-eligible
    note: Files retained until explicitly deleted or they reach their configured expiration.
  supportedModels:
    - claude-fable-5-2
    - claude-mythos-5-2
    - claude-fable-5-1
    - claude-mythos-5-1
    - claude-fable-5
    - claude-mythos-5
    - claude-mythos-preview
    - claude-opus-5-6
    - claude-opus-5-5
    - claude-opus-5
    - claude-sonnet-5-6
    - claude-sonnet-5-5
    - claude-sonnet-5
    - claude-haiku-5-5
    - claude-haiku-4-5-20251001
    - claude-opus-4-8
    - claude-opus-4-7
    - claude-opus-4-6
    - claude-sonnet-4-6
    - claude-opus-4-5-20251101
  supportedPlatforms:
    Claude API: stable
    Claude Platform on AWS: stable
    Claude Models on Google Cloud (Anthropic managed): stable
    Microsoft Foundry (hosted on Anthropic): stable
---

**API support**: Usage differs by product.

* **Messages API**: Refer to an uploaded file by its `file_id` in a `document`, `image` or `container_upload` block.
* **Managed Agents**: Mount files in the session’s sandbox, or refer to a `file_id` in a `user.message` event.

The Files API lets you upload and manage files to use with the Claude API without re-uploading content with each request. This is particularly useful when using the [code execution tool](https://platform.claude.com/docs/en/agents-and-tools/tool-use/code-execution-tool) to provide inputs (for example, datasets and documents) and then download outputs (for example, charts). You can [explore the API reference directly](https://platform.claude.com/docs/en/api/files/upload), in addition to this guide.

## File type support

Referencing a `file_id` in a Messages request is supported on all models that support the given file type. [Images](https://platform.claude.com/docs/en/build-with-claude/vision) are supported on all current Claude models. For [PDFs](https://platform.claude.com/docs/en/build-with-claude/pdf-support) and [other file types with the code execution tool](https://platform.claude.com/docs/en/agents-and-tools/tool-use/code-execution-tool#availability-feature-support), see the linked pages for model support.

## How the Files API works

The Files API provides a create-once, use-many-times approach for working with files:

* **Upload files** to Anthropic’s secure storage and receive a unique `file_id`
* **Download files** that are created by skills or the code execution tool
* **Reference files** in [Messages](https://platform.claude.com/docs/en/api/messages/create) requests using the `file_id` instead of re-uploading content
* **Manage your files** with list, retrieve, and delete operations

<Warning id="workspace-scoped-access" title="Uploaded files are accessible to your entire workspace">
  Files are not scoped to an end user, conversation, or session. Any API key with access to a workspace can access any files uploaded to that workspace. Every service account, and every user whose organization role allows API access, can use the Default Workspace in addition to any workspace you add them to, so keep files that must stay separate in their own workspace and access them only with [keys scoped to that workspace](https://platform.claude.com/docs/en/manage-claude/workspaces#api-keys-and-resource-scoping). Never accept `file_id` values from end users or other untrusted sources: a user-supplied file ID would let one user of your application read content that another user uploaded. Treat file IDs as server-side references, and keep the mapping between your users and their files in your application.
</Warning>

If you are building a multitenant application on the Files API, create a separate [workspace](https://platform.claude.com/docs/en/manage-claude/workspaces) for each tenant. The workspace is the isolation boundary for files, so a workspace for each tenant gives that tenant’s data hard isolation from every other tenant. Each organization can have up to 1,000 workspaces by default. Contact your account team if you need more.

On the following platforms, your cloud provider’s IAM controls access to workspaces:

* **Claude Platform on AWS:** An IAM policy can name a workspace to grant or deny access to it.
* **Claude Models on Google Cloud (Anthropic managed):** An IAM role applies to every workspace in the Google Cloud project. Workspaces in one project don’t limit who can read, use, or manage their resources.

Before you rely on workspaces to separate tenants on these platforms, read [Access on cloud platforms](https://platform.claude.com/docs/en/manage-claude/workspaces#access-on-cloud-platforms).

## How to use the Files API

### Uploading a file

Upload a file to reference in future API calls:

<CodeGroup>
  ```bash cURL
  curl -X POST https://api.anthropic.com/v1/files \
    -H "x-api-key: $ANTHROPIC_API_KEY" \
    -H "anthropic-version: 2026-10-21" \
    -F "file=@/path/to/document.pdf"
  ```

  ```bash CLI
  ant files upload --file /path/to/document.pdf
  ```

  ```python Python
  uploaded = client.files.upload(
      file=("document.pdf", open("/path/to/document.pdf", "rb"), "application/pdf"),
  )
  file_id = uploaded.id
  print(file_id)
  ```

  ```typescript TypeScript
  const uploaded = await client.files.upload({
    file: await toFile(createReadStream("/path/to/document.pdf"), undefined, {
      type: "application/pdf"
    })
  });
  console.log(uploaded.id);
  ```

  ```csharp C#
  var uploaded = await client.Files.Upload(
      new FileUploadParams
      {
          File = new BinaryContent
          {
              Stream = File.OpenRead("/path/to/document.pdf"),
              FileName = "document.pdf",
              ContentType = new("application/pdf")
          }
      });

  var fileId = uploaded.ID;
  Console.WriteLine(fileId);
  ```

  ```go Go
  f, err := os.Open("/path/to/document.pdf")
  if err != nil {
  	log.Fatal(err)
  }
  defer f.Close()

  response, err := client.Files.Upload(context.Background(),
  	anthropic.FileUploadParams{
  		File: anthropic.File(f, "document.pdf", "application/pdf"),
  	})
  if err != nil {
  	log.Fatal(err)
  }

  fileID := response.ID
  fmt.Println(fileID)
  ```

  ```java Java
  FileMetadata file = client.files().upload(
      FileUploadParams.builder()
          .file(MultipartField.<InputStream>builder()
              .value(Files.newInputStream(Path.of("/path/to/document.pdf")))
              .filename("document.pdf")
              .contentType("application/pdf")
              .build())
          .build()
  );

  String fileId = file.id();
  IO.println(fileId);
  ```

  ```php PHP
  $document = fopen('/path/to/document.pdf', 'rb')
      ?: throw new \RuntimeException('Could not open /path/to/document.pdf.');

  $file = $client->files->upload(
      file: FileParam::fromResource($document, contentType: 'application/pdf'),
  );

  $fileId = $file->id;
  echo $fileId;
  ```

  ```ruby Ruby
  file = client.files.upload(
    file: Anthropic::FilePart.new(
      Pathname("/path/to/document.pdf"),
      content_type: "application/pdf"
    )
  )

  file_id = file.id
  puts file_id
  ```

  ```rust Rust
  let upload = Upload::from_path("/path/to/document.pdf")
      .await?
      .content_type("application/pdf");
  let uploaded = client.files().upload(upload).await?;
  let file_id = uploaded.id;
  println!("{file_id}");
  ```
</CodeGroup>

The response from uploading a file includes:

```json Response
{
  "id": "file_011CNha8iCJcU1wXNR6q4V8w",
  "type": "file",
  "filename": "document.pdf",
  "mime_type": "application/pdf",
  "size_bytes": 1024000,
  "created_at": "2025-01-01T00:00:00Z",
  "downloadable": false,
  "expires_at": null
}
```

[`downloadable`](https://platform.claude.com/docs/en/api/files#file_metadata.downloadable) is `false` for files you upload. Only files created by [skills](https://platform.claude.com/docs/en/build-with-claude/skills-guide) or the [code execution tool](https://platform.claude.com/docs/en/agents-and-tools/tool-use/code-execution-tool) can be downloaded. See [Downloading a file](https://platform.claude.com/docs/en/build-with-claude/files#downloading-a-file).

The API reference describes every field of the file object.

(See `file_metadata` on `files` in [the API reference](https://platform.claude.com/docs/en/api/files#file_metadata).)

### Using a file in messages

Once uploaded, reference the file by passing the `id` from the upload response as `file_id`:

<CodeGroup>
  ```bash cURL
  curl -X POST https://api.anthropic.com/v1/messages \
    -H "x-api-key: $ANTHROPIC_API_KEY" \
    -H "anthropic-version: 2026-10-21" \
    -H "content-type: application/json" \
    -d '{
      "model": "claude-opus-5-6",
      "max_tokens": 1024,
      "messages": [
        {
          "role": "user",
          "content": [
            {
              "type": "text",
              "text": "Please summarize this document for me."
            },
            {
              "type": "document",
              "source": {
                "type": "file",
                "file_id": "'"$FILE_ID"'"
              }
            }
          ]
        }
      ]
    }'
  ```

  ```bash CLI
  ant messages create <<YAML
  model: claude-opus-5-6
  max_tokens: 1024
  messages:
    - role: user
      content:
        - type: text
          text: Please summarize this document for me.
        - type: document
          source:
            type: file
            file_id: $FILE_ID
  YAML
  ```

  ```python Python
  response = client.messages.create(
      model="claude-opus-5-6",
      max_tokens=1024,
      messages=[
          {
              "role": "user",
              "content": [
                  {"type": "text", "text": "Please summarize this document for me."},
                  {
                      "type": "document",
                      "source": {
                          "type": "file",
                          "file_id": file_id,
                      },
                  },
              ],
          }
      ],
  )
  print(response)
  ```

  ```typescript TypeScript
  const response = await client.messages.create({
    model: "claude-opus-5-6",
    max_tokens: 1024,
    messages: [
      {
        role: "user",
        content: [
          {
            type: "text",
            text: "Please summarize this document for me."
          },
          {
            type: "document",
            source: {
              type: "file",
              file_id: uploaded.id
            }
          }
        ]
      }
    ]
  });

  console.log(response);
  ```

  ```csharp C#
  var response = await client.Messages.Create(
      new MessageCreateParams
      {
          Model = Model.ClaudeOpus5_6,
          MaxTokens = 1024,
          Messages =
          [
              new UserMessageParam
              {
                  Content = new List<ContentBlockParam>
                  {
                      new TextBlockParam { Text = "Please summarize this document for me." },
                      new DocumentBlockParam
                      {
                          Source = new FileDocumentSource { FileID = fileId }
                      }
                  }
              }
          ]
      });

  Console.WriteLine(response);
  ```

  ```go Go
  msg, err := client.Messages.New(context.Background(),
  	anthropic.MessageNewParams{
  		Model:     anthropic.ModelClaudeOpus5_6,
  		MaxTokens: 1024,
  		Messages: []anthropic.MessageParam{
  			anthropic.NewUserMessage(
  				anthropic.NewTextBlock("Please summarize this document for me."),
  				anthropic.NewDocumentBlock(anthropic.FileDocumentSourceParam{
  					FileID: fileID,
  				}),
  			),
  		},
  	})
  if err != nil {
  	log.Fatal(err)
  }

  fmt.Println(msg)
  ```

  ```java Java
  MessageCreateParams params = MessageCreateParams.builder()
      .model(Model.CLAUDE_OPUS_5_6)
      .maxTokens(1024)
      .addUserMessageOfContentBlockParams(List.of(
          ContentBlockParam.ofText(TextBlockParam.builder()
              .text("Please summarize this document for me.")
              .build()),
          ContentBlockParam.ofDocument(DocumentBlockParam.builder()
              .fileSource(fileId)
              .build())
      ))
      .build();

  Message message = client.messages().create(params);
  IO.println(message);
  ```

  ```php PHP
  $response = $client->messages->create(
      maxTokens: 1024,
      messages: [
          [
              'role' => 'user',
              'content' => [
                  ['type' => 'text', 'text' => 'Please summarize this document for me.'],
                  [
                      'type' => 'document',
                      'source' => [
                          'type' => 'file',
                          'fileID' => $fileId,
                      ],
                  ],
              ],
          ],
      ],
      model: Model::CLAUDE_OPUS_5_6,
  );

  echo $response;
  ```

  ```ruby Ruby
  response = client.messages.create(
    model: Anthropic::Model::CLAUDE_OPUS_5_6,
    max_tokens: 1024,
    messages: [
      {
        role: "user",
        content: [
          { type: "text", text: "Please summarize this document for me." },
          {
            type: "document",
            source: {
              type: "file",
              file_id: file_id
            }
          }
        ]
      }
    ]
  )

  puts response
  ```

  ```rust Rust
  let question = MessageParam::user([
      ContentBlockParam::text("Please summarize this document for me."),
      DocumentBlockParam::from_file_id(&file_id).into(),
  ]);
  let params = MessageCreateParams::builder()
      .model(Model::ClaudeOpus5_6)
      .max_tokens(1024)
      .messages([question])
      .build();
  let response = client.messages().create(params).await?;
  println!("{response:#?}");
  ```
</CodeGroup>

### File types and content blocks

The Files API supports different file types that correspond to different content block types:

| File type | MIME type | Content block type | Use case |
| ----- | ----- | ----- | ----- |
| PDF | `application/pdf` | `document` | Text analysis, document processing |
| Plain text | `text/plain` | `document` | Text analysis, processing |
| Images | `image/jpeg`, `image/png`, `image/gif`, `image/webp` | `image` | Image analysis, visual tasks |
| Datasets, others (see [Upload and analyze your own files](https://platform.claude.com/docs/en/agents-and-tools/tool-use/code-execution-tool#upload-and-analyze-your-own-files)) | Varies | `container_upload` | Data analysis, visualization |

#### Document blocks

For PDFs and text files, use the `document` content block:

```json
{
  "type": "document",
  "source": {
    "type": "file",
    "file_id": "file_011CNha8iCJcU1wXNR6q4V8w"
  },
  "title": "Document Title", // Optional
  "context": "Context about the document", // Optional
  "citations": { "enabled": true } // Optional, enables citations
}
```

#### Image blocks

For images, use the `image` content block:

```json
{
  "type": "image",
  "source": {
    "type": "file",
    "file_id": "file_011CPMxVD3fHLUhvTqtsQA5w"
  }
}
```

#### Container upload blocks

To [send a file to the code execution tool](https://platform.claude.com/docs/en/agents-and-tools/tool-use/code-execution-tool#upload-and-analyze-your-own-files), use the `container_upload` content block:

```json
{
  "type": "container_upload",
  "file_id": "file_011CNha8iCJcU1wXNR6q4V8w"
}
```

### Working with other file formats

For file types that the `document` block doesn’t support (for example, .docx and .xlsx), convert the files to plain text and include the content directly in your message. Files that are already plain text, such as .csv and .md files, can either be read in this way or uploaded through the Files API with an explicit `text/plain` content type. To analyze datasets instead of reading them as text, upload them for the code execution tool using a `container_upload` block (see [Upload and analyze your own files](https://platform.claude.com/docs/en/agents-and-tools/tool-use/code-execution-tool#upload-and-analyze-your-own-files)).

The following examples read a text file and send its contents as plain text:

<CodeGroup>
  ```bash cURL
  # Encode the text of the file as a JSON string so that quotes and line breaks are safe
  TEXT_JSON=$(jq -Rs . document.txt)

  curl https://api.anthropic.com/v1/messages \
    -H "content-type: application/json" \
    -H "x-api-key: $ANTHROPIC_API_KEY" \
    -H "anthropic-version: 2026-10-21" \
    -d @- <<EOF
  {
    "model": "claude-opus-5-6",
    "max_tokens": 1024,
    "messages": [
      {
        "role": "user",
        "content": [
          {"type": "text", "text": "Here's the document content:"},
          {"type": "text", "text": ${TEXT_JSON}},
          {"type": "text", "text": "Please summarize this document."}
        ]
      }
    ]
  }
  EOF
  ```

  ```bash CLI
  # The "@./path" reference inlines the file contents directly into the field.
  ant messages create --model claude-opus-5-6 --max-tokens 1024 <<'YAML'
  messages:
    - role: user
      content:
        - type: text
          text: "Here's the document content:"
        - type: text
          text: "@./document.txt"
        - type: text
          text: "Please summarize this document."
  YAML
  ```

  ```python Python
  client = anthropic.Anthropic()

  # Read the text file
  with open("document.txt") as f:
      text_content = f.read()

  response = client.messages.create(
      model="claude-opus-5-6",
      max_tokens=1024,
      messages=[
          {
              "role": "user",
              "content": [
                  {
                      "type": "text",
                      "text": f"""Here's the document content:

  {text_content}

  Please summarize this document.""",
                  }
              ],
          }
      ],
  )

  for block in response.content:
      if block.type == "text":
          print(block.text)
  ```

  ```typescript TypeScript
  import fs from "node:fs/promises";
  // ...
  const client = new Anthropic();

  // Read the text file
  const textContent = await fs.readFile("document.txt", "utf-8");

  const response = await client.messages.create({
    model: "claude-opus-5-6",
    max_tokens: 1024,
    messages: [
      {
        role: "user",
        content: [
          {
            type: "text",
            text: `Here's the document content:

  ${textContent}

  Please summarize this document.`
          }
        ]
      }
    ]
  });

  const textBlock = response.content.find((block) => block.type === "text");
  console.log(textBlock?.text);
  ```

  ```csharp C#
  AnthropicClient client = new();

  // Read the text file
  string textContent = await File.ReadAllTextAsync("document.txt");

  var parameters = new MessageCreateParams
  {
      Model = Model.ClaudeOpus5_6,
      MaxTokens = 1024,
      Messages = [new UserMessageParam
      {
          Content = $"""
              Here's the document content:

              {textContent}

              Please summarize this document.
              """
      }]
  };

  var message = await client.Messages.Create(parameters);
  foreach (var block in message.Content)
  {
      if (block.TryPickText(out var textBlock))
      {
          Console.WriteLine(textBlock.Text);
      }
  }
  ```

  ```go Go
  client := anthropic.NewClient()

  // Read the text file
  textContent, err := os.ReadFile("document.txt")
  if err != nil {
  	log.Fatal(err)
  }

  response, err := client.Messages.New(context.TODO(), anthropic.MessageNewParams{
  	Model:     anthropic.ModelClaudeOpus5_6,
  	MaxTokens: 1024,
  	Messages: []anthropic.MessageParam{
  		anthropic.NewUserMessage(anthropic.NewTextBlock(
  			fmt.Sprintf("Here's the document content:\n\n%s\n\nPlease summarize this document.", string(textContent)),
  		)),
  	},
  })
  if err != nil {
  	log.Fatal(err)
  }

  for _, block := range response.Content {
  	if textBlock, ok := block.AsAny().(anthropic.TextBlock); ok {
  		fmt.Println(textBlock.Text)
  	}
  }
  ```

  ```java Java
  AnthropicClient client = AnthropicOkHttpClient.fromEnv();

  // Read the text file
  String textContent = Files.readString(Path.of("document.txt"));

  MessageCreateParams params = MessageCreateParams.builder()
      .model(Model.CLAUDE_OPUS_5_6)
      .maxTokens(1024L)
      .addUserMessage(
          """
          Here's the document content:

          %s

          Please summarize this document.""".formatted(textContent)
      )
      .build();

  Message response = client.messages().create(params);
  response.content().stream()
      .flatMap(block -> block.text().stream())
      .forEach(textBlock -> IO.println(textBlock.text()));
  ```

  ```php PHP
  $client = new Client();

  // Read the text file
  $textContent = file_get_contents('document.txt')
      ?: throw new \RuntimeException('Could not read document.txt.');

  $message = $client->messages->create(
      maxTokens: 1024,
      messages: [
          [
              'role' => 'user',
              'content' => [
                  [
                      'type' => 'text',
                      'text' => <<<TEXT
                          Here's the document content:

                          {$textContent}

                          Please summarize this document.
                          TEXT
                  ]
              ]
          ]
      ],
      model: Model::CLAUDE_OPUS_5_6,
  );

  foreach ($message->content as $block) {
      if ($block instanceof \Anthropic\Messages\TextBlock) {
          echo $block->text, PHP_EOL;
      }
  }
  ```

  ```ruby Ruby
  client = Anthropic::Client.new

  # Read the text file
  text_content = File.read("document.txt")

  message = client.messages.create(
    model: Anthropic::Model::CLAUDE_OPUS_5_6,
    max_tokens: 1024,
    messages: [
      {
        role: "user",
        content: [
          {
            type: "text",
            text: <<~TEXT.chomp
              Here's the document content:

              #{text_content}

              Please summarize this document.
            TEXT
          }
        ]
      }
    ]
  )

  message.content.each do |block|
    puts block.text if block.is_a?(Anthropic::Models::TextBlock)
  end
  ```

  ```rust Rust
  #[tokio::main]
  async fn main() -> anthropic::Result<()> {
      // ...
      let client = Client::from_env()?;

      // Read the text file
      let text_content = tokio::fs::read_to_string("document.txt").await?;

      let question = MessageParam::user(format!(
          "\
  Here's the document content:

  {text_content}

  Please summarize this document."
      ));
      let params = MessageCreateParams::builder()
          .model(Model::ClaudeOpus5_6)
          .max_tokens(1024)
          .messages([question])
          .build();
      let response = client.messages().create(params).await?;
      println!("{}", response.text());
      Ok(())
  }
  ```
</CodeGroup>

<Note>
  For .docx files containing images, convert them to PDF format first, then use [PDF support](https://platform.claude.com/docs/en/build-with-claude/pdf-support) to take advantage of the built-in image parsing. This allows using citations from the PDF document.
</Note>

### Managing files

#### List files

Retrieve a list of your uploaded files. The endpoint is paginated: each request returns up to [`limit`](https://platform.claude.com/docs/en/api/files/list#list.limit) files (20 by default, and at most 1,000), and the response’s [`next_page`](https://platform.claude.com/docs/en/api/files/list#list.response.next_page) cursor fetches the next page when passed back as the [`page`](https://platform.claude.com/docs/en/api/files/list#list.page) parameter. Files are ordered newest first. See the [List Files API reference](https://platform.claude.com/docs/en/api/files/list). The SDK returns the first page and provides [auto-pagination](https://platform.claude.com/docs/en/api/overview#pagination) helpers.

<CodeGroup>
  ```bash cURL
  curl https://api.anthropic.com/v1/files \
    -H "x-api-key: $ANTHROPIC_API_KEY" \
    -H "anthropic-version: 2026-10-21"
  ```

  ```bash CLI
  # List commands auto-paginate, so --max-items limits the total
  ant files list --max-items 10
  ```

  ```python Python
  client = anthropic.Anthropic()
  files = client.files.list()
  print(files)
  ```

  ```typescript TypeScript
  const client = new Anthropic();
  const files = await client.files.list();
  console.log(files);
  ```

  ```csharp C#
  AnthropicClient client = new();

  var files = await client.Files.List();
  Console.WriteLine(files);
  ```

  ```go Go
  client := anthropic.NewClient()

  files, err := client.Files.List(context.TODO(), anthropic.FileListParams{})
  if err != nil {
  	log.Fatal(err)
  }
  fmt.Println(files)
  ```

  ```java Java
  import com.anthropic.models.files.FileListPage;

  void main() {
      AnthropicClient client = AnthropicOkHttpClient.fromEnv();

      FileListPage files = client.files().list();
      IO.println(files);
  }
  ```

  ```php PHP
  $client = new Client();

  $files = $client->files->list();
  echo $files;
  ```

  ```ruby Ruby
  client = Anthropic::Client.new

  files = client.files.list
  puts files
  ```

  ```rust Rust
  let client = Client::from_env()?;

  let files = client.files().list(FileListParams::new()).await?;
  println!("{files:#?}");
  ```
</CodeGroup>

To check a known set of files in one request instead of paging, pass up to 100 file IDs as `ids[]` query parameters. An `ids[]` request differs from a paged list in three ways:

* You can’t combine `ids[]` with `page` or `limit`.
* The response is always a single page (`next_page` is `null`).
* If an ID doesn’t resolve to a file in your workspace, the API leaves that ID out of `data` without returning an error. To find the IDs that the API left out, compare the returned IDs against the requested IDs.

#### Get file metadata

Retrieve information about a specific file:

<CodeGroup>
  ```bash cURL
  curl "https://api.anthropic.com/v1/files/$FILE_ID" \
    -H "x-api-key: $ANTHROPIC_API_KEY" \
    -H "anthropic-version: 2026-10-21"
  ```

  ```bash CLI
  ant files retrieve-metadata --file-id "$FILE_ID"
  ```

  ```python Python
  file = client.files.retrieve_metadata(file_id)
  print(file)
  ```

  ```typescript TypeScript
  const file = await client.files.retrieveMetadata(uploaded.id);
  console.log(file);
  ```

  ```csharp C#
  var file = await client.Files.RetrieveMetadata(fileId);
  Console.WriteLine(file);
  ```

  ```go Go
  metadata, err := client.Files.GetMetadata(context.TODO(), fileID, anthropic.FileGetMetadataParams{})
  if err != nil {
  	log.Fatal(err)
  }

  fmt.Println(metadata)
  ```

  ```java Java
  FileMetadata metadata = client.files().retrieveMetadata(fileId);

  IO.println(metadata);
  ```

  ```php PHP
  $file = $client->files->retrieveMetadata($fileId);
  echo $file;
  ```

  ```ruby Ruby
  file = client.files.retrieve_metadata(file_id)
  puts file
  ```

  ```rust Rust
  let file = client.files().retrieve_metadata(&file_id).await?;
  println!("{file:#?}");
  ```
</CodeGroup>

#### Delete a file

Delete a file from your workspace:

<CodeGroup>
  ```bash cURL
  curl -X DELETE "https://api.anthropic.com/v1/files/$FILE_ID" \
    -H "x-api-key: $ANTHROPIC_API_KEY" \
    -H "anthropic-version: 2026-10-21"
  ```

  ```bash CLI
  ant files delete --file-id "$FILE_ID"
  ```

  ```python Python
  client.files.delete(file_id)
  ```

  ```typescript TypeScript
  await client.files.delete(uploaded.id);
  ```

  ```csharp C#
  await client.Files.Delete(fileId);
  ```

  ```go Go
  _, err = client.Files.Delete(context.TODO(), fileID, anthropic.FileDeleteParams{})
  if err != nil {
  	log.Fatal(err)
  }
  ```

  ```java Java
  client.files().delete(fileId);
  ```

  ```php PHP
  $client->files->delete($fileId);
  ```

  ```ruby Ruby
  client.files.delete(file_id)
  ```

  ```rust Rust
  client.files().delete(&file_id).await?;
  ```
</CodeGroup>

### Downloading a file

Download files that [skills](https://platform.claude.com/docs/en/build-with-claude/skills-guide) or the [code execution tool](https://platform.claude.com/docs/en/agents-and-tools/tool-use/code-execution-tool) created. Files you upload cannot be downloaded. The `file_id` of a generated file appears in the [`bash_code_execution_tool_result` content block](https://platform.claude.com/docs/en/agents-and-tools/tool-use/code-execution-tool#retrieve-generated-files) of the Messages response that created the file. Use that `file_id` in the download request:

<CodeGroup>
  ```bash cURL
  curl -X GET "https://api.anthropic.com/v1/files/$FILE_ID/content" \
    -H "x-api-key: $ANTHROPIC_API_KEY" \
    -H "anthropic-version: 2026-10-21" \
    -o downloaded_file.txt
  ```

  ```bash CLI
  ant files download --file-id "$FILE_ID" --output downloaded_file.txt
  ```

  ```python Python
  file_content = client.files.download(file_id)

  file_content.write_to_file("downloaded_file.txt")
  ```

  ```typescript TypeScript
  const content = await client.files.download(fileId);

  await writeFile("downloaded_file.txt", content.body!);
  ```

  ```csharp C#
  using var fileContent = await client.Files.Download(fileId);
  await using var source = await fileContent.ReadAsStream();
  await using var destination = File.Create("downloaded_file.txt");
  await source.CopyToAsync(destination);
  ```

  ```go Go
  func downloadFile(client anthropic.Client, fileID string) error {
  	resp, err := client.Files.Download(context.TODO(), fileID, anthropic.FileDownloadParams{})
  	if err != nil {
  		return err
  	}
  	defer resp.Body.Close()

  	out, err := os.Create("downloaded_file.txt")
  	if err != nil {
  		return err
  	}
  	defer out.Close()

  	_, err = io.Copy(out, resp.Body)
  	return err
  }
  ```

  ```java Java
  try (HttpResponse response = client.files().download(fileId)) {
      try (InputStream body = response.body()) {
          Files.copy(body, Path.of("downloaded_file.txt"),
              StandardCopyOption.REPLACE_EXISTING);
      }
  }
  ```

  ```php PHP
  $fileContent = $client->files->download($fileId);

  file_put_contents('downloaded_file.txt', $fileContent);
  ```

  ```ruby Ruby
  file_content = client.files.download(file_id)

  IO.copy_stream(file_content, "downloaded_file.txt")
  ```

  ```rust Rust
  let file_content = client.files().download(&file_id).await?;

  file_content.save_to("downloaded_file.txt").await?;
  ```
</CodeGroup>

<Note>
  A file is downloadable only when its metadata shows `"downloadable": true`, which is the case for files created by skills or the code execution tool. Downloading a file you uploaded returns a 400 error.
</Note>

On the Claude API, supported image, video, and audio files that Claude produces with the code execution tool, including files created by skills, carry signed C2PA Content Credentials when you download them. See [Content Credentials on generated files](https://platform.claude.com/docs/en/agents-and-tools/tool-use/code-execution-tool#content-credentials-on-generated-files) for what the credential contains and how to verify it.

## File storage and limits

### Storage limits

* **Maximum file size:** 500 MB for each file
* **Total storage:** 1 TB for each organization

### File lifecycle

* Files are scoped to the workspace they were uploaded in. Any request in the same workspace can reference them; never accept file IDs from untrusted sources (see the [workspace access warning](https://platform.claude.com/docs/en/build-with-claude/files#workspace-scoped-access)).
* Files cannot be modified or renamed after upload. To change a file’s content, upload a new file and delete the old one.
* Files persist until you delete them with the `DELETE /v1/files/{file_id}` endpoint or they reach their `expires_at`.
* Deleted files cannot be recovered.
* Files are inaccessible through the API shortly after deletion, but they may persist in active Messages API calls and associated tool uses.
* Files that users delete will be deleted in accordance with Anthropic’s [data retention policy](https://privacy.claude.com/en/articles/7996866-how-long-do-you-store-my-organization-s-data).

### File expiration

To have a file expire automatically, include an [`expires_in_seconds`](https://platform.claude.com/docs/en/api/files/upload#upload.expires_in_seconds) form field when you upload it. The value is an integer number of seconds between 3,600 (1 hour) and 7,776,000 (90 days). The resulting [`expires_at`](https://platform.claude.com/docs/en/api/files#file_metadata.expires_at) timestamp (RFC 3339) appears on every file response and is `null` for files uploaded without an expiration. Expiration is set once at upload and cannot be changed.

When a file reaches its `expires_at`:

* Downloading its content (`GET /v1/files/{file_id}/content`) returns a 404 error.
* A Messages request that references the file fails before inference.
* Its metadata (`GET /v1/files/{file_id}`) remains readable for up to 30 days, with `expires_at` in the past.
* It continues to appear in list responses during that window; compare `expires_at` to the current time to filter expired files.

Deleting an expired file with `DELETE /v1/files/{file_id}` removes its metadata immediately instead of waiting for the 30-day window to elapse.

<Note>
  Expiration is a lifecycle feature, not a guaranteed-deletion control. After `expires_at`, file content is no longer retrievable through the API and is released from your storage quota; the underlying content may be retained for a limited period thereafter for safety review before permanent deletion, and file metadata remains visible for up to 30 days after expiration. To delete a file before its scheduled expiration, use `DELETE /v1/files/{file_id}`.
</Note>

### Audit logging

Where you audit Files API requests depends on how you make them.

When your organization’s [Compliance API](https://platform.claude.com/docs/en/manage-claude/compliance-api) is on, its [Activity Feed](https://platform.claude.com/docs/en/manage-claude/compliance-activity-feed) records these operations from the Claude Console, a [CLI sign-in](https://platform.claude.com/docs/en/manage-claude/authentication#sign-in-with-the-cli), or a [Developer API key](https://platform.claude.com/docs/en/manage-claude/api-keys):

| Operation | Request | Activity type |
| ----- | ----- | ----- |
| Upload | `POST /v1/files` | `platform_file_uploaded` |
| Content download | `GET /v1/files/{file_id}/content` | `platform_file_content_downloaded` |
| Deletion | `DELETE /v1/files/{file_id}` | `platform_file_deleted` |

The Activity Feed doesn’t record listing files or retrieving file metadata. It also doesn’t record operations that occur while the Compliance API is off, and you can’t recover those records later. Before you rely on this audit trail, turn the Compliance API on. [Set up the Compliance API](https://platform.claude.com/docs/en/manage-claude/compliance-api-access) says who can do that.

On the following platforms, turn on the cloud provider’s logs to audit Files API requests:

* **[Claude Platform on AWS](https://platform.claude.com/docs/en/build-with-claude/claude-platform-on-aws#monitoring-and-logging):** AWS CloudTrail data events.
* **[Claude Models on Google Cloud (Anthropic managed)](https://platform.claude.com/docs/en/build-with-claude/claude-models-on-google-cloud/anthropic-managed#monitoring-and-logging):** Data Access logs in Cloud Audit Logs. These logs can miss actions in the Claude Console. For those, turn on the Compliance API and use its Activity Feed.

## Migrate from `files-api-2025-04-14`

The Files API is out of beta and needs no beta header. Migrating off `files-api-2025-04-14` is optional: requests that send it keep working and keep returning the beta response shapes, so an existing integration keeps working until you change it. Removing the header switches those requests to the shapes documented on this page:

|  | With `files-api-2025-04-14` | Without the header |
| ----- | ----- | ----- |
| List response | `{ data, has_more, first_id, last_id }` | `{ data, next_page }`; pass `next_page` back as the `page` query parameter |
| List cursors | `before_id`, `after_id` | `page`, or up to 100 `ids[]` (`before_id` and `after_id` return a 400 error) |
| `expires_at` on file objects | Not returned | Always present; `null` when the file has no expiration |
| `Content-Type` on the uploaded file part | Required | Optional; the type is detected when omitted |

To migrate:

1. **Remove the beta header.** Drop `anthropic-beta: files-api-2025-04-14` from your requests. With the SDK, call `client.files` (csharp, go: `client.Files`; java, rust: `client.files()`; php: `$client->files`) instead of `client.beta.files` (csharp, go: `client.Beta.Files`; java, rust: `client.beta().files()`; php: `$client->beta->files`); keeping `client.beta.files` (csharp, go: `client.Beta.Files`; java, rust: `client.beta().files()`; php: `$client->beta->files`) works only on the [SDK releases that no longer send the header](https://platform.claude.com/docs/en/build-with-claude/files#sdk-beta-namespace). Earlier releases send it from `client.beta.files` (csharp, go: `client.Beta.Files`; java, rust: `client.beta().files()`; php: `$client->beta->files`) even when you pass no beta names.
2. **Update pagination.** Replace `after_id`/`before_id` loops with the `page`/`next_page` cursor, or use the SDK auto-pagination helpers shown in [Managing files](https://platform.claude.com/docs/en/build-with-claude/files#managing-files).
3. **Read `expires_at`.** The field appears only without the header; `null` means the file has no expiration (see [File expiration](https://platform.claude.com/docs/en/build-with-claude/files#file-expiration)).

### SDK beta namespace

The SDK offers the Files API in two namespaces. This page uses the stable namespace, and Files features that are in beta use the beta namespace.

Starting with your SDK’s release in the following table, the beta namespace differs from the one in earlier releases in two ways:

* It no longer sends `files-api-2025-04-14`.
* It returns the same shapes as the stable namespace but under `Beta`-prefixed type names.

The table also gives each SDK’s namespace names and where the beta namespace takes betas:

| SDK | Stable namespace | Beta namespace | Beta namespace changed in | Betas go in |
| ----- | ----- | ----- | ----- | ----- |
| Python | `client.files` | `client.beta.files` | 1.2.0 | `betas` |
| TypeScript | `client.files` | `client.beta.files` | 0.122.0 | `betas` |
| C# | `client.Files` | `client.Beta.Files` | 12.44.0 | `Betas` |
| Go | `client.Files` | `client.Beta.Files` | 1.68.0 | `Betas` |
| Java | `client.files()` | `client.beta().files()` | 2.59.0 | `.addBeta()` |
| PHP | `$client->files` | `$client->beta->files` (classes in `Anthropic\Beta`) | 0.45.0 | `betas` |
| Ruby | `client.files` | `client.beta.files` | 1.67.0 | `betas` |
| Rust | `client.files()` | `client.beta().files()` | 0.1.0, the first release | `.add_beta()` |

For a Files feature that’s in beta, use the beta namespace and pass the feature’s beta as the table shows. For example, under a Managed Agents beta header, `scope_id` limits a file list to the files of one session. To use `scope_id`, see [Listing and downloading session files](https://platform.claude.com/docs/en/managed-agents/files#listing-and-downloading-session-files).

In releases before your SDK’s release in the table, the beta namespace’s types match the shapes that `files-api-2025-04-14` returns. If you depend on those types, stay on such a release until you migrate off them.

Requests that carry `anthropic-beta: managed-agents-2026-04-01` without `files-api-2025-04-14` receive the shapes on this page with one compatibility affordance on `GET /v1/files`: `before_id` and `after_id` are still accepted (not combinable with `page` or `ids[]`), and the list response includes `has_more`, `first_id`, and `last_id` alongside `next_page`. Later Managed Agents beta versions receive the plain shape.

## Error handling

Common errors when using the Files API include:

* **File not found (404):** The specified `file_id` doesn’t exist or you don’t have access to it.
* **Invalid file type (400):** The file type doesn’t match the content block type (for example, using an image file in a document block).
* **Not downloadable (400):** Files you upload have `"downloadable": false` and cannot be downloaded. Only files created by skills or the code execution tool can be downloaded.
* **Exceeds context window size (400):** The file is larger than the context window size (for example, using a 500 MB plain text file in a `/v1/messages` request).
* **Invalid file name (400):** The file name doesn’t meet the length requirements (1–255 characters) or contains forbidden characters (`<`, `>`, `:`, `"`, `|`, `?`, `*`, `\`, `/`, or Unicode characters 0–31).
* **File too large (413):** The file exceeds the 500 MB limit.
* **Storage limit exceeded (400):** Your organization has reached the 1 TB storage limit.

```json Output
{
  "type": "error",
  "error": {
    "type": "not_found_error",
    "message": "File `file_011CNha8iCJcU1wXNR6q4V8w` not found."
  },
  "request_id": "req_011CQFYcrRp7mCHLDsAYT8Qt"
}
```

## Usage and billing

Files API operations are free:

* Uploading files
* Downloading files
* Listing files
* Getting file metadata
* Deleting files

File content used in Messages requests is priced as input tokens.

### Rate limits

File-related API calls are limited to approximately 500 requests per minute. To request a higher limit, [contact sales](mailto:sales@anthropic.com).

## Next steps

<CardGroup cols={3}>
  <Card title="PDF support" icon="file" href="https://platform.claude.com/docs/en/build-with-claude/pdf-support">
    Process PDFs with Claude. Extract text, analyze charts, and understand visual content from your documents.
  </Card>

  <Card title="Code execution tool" icon="terminal" href="https://platform.claude.com/docs/en/agents-and-tools/tool-use/code-execution-tool">
    Run Python and Bash code in a sandboxed container to analyze data, generate files, and iterate on solutions.
  </Card>

  <Card title="Vision" icon="image" href="https://platform.claude.com/docs/en/build-with-claude/vision">
    Process and analyze visual input and generate text and code from images.
  </Card>
</CardGroup>

## Availability

The Files API is available on every model.

### API support

* **[Messages API](https://platform.claude.com/docs/en/build-with-claude/working-with-messages)**: Refer to an uploaded file by its `file_id` in a `document`, `image` or `container_upload` block.
* **[Managed Agents](https://platform.claude.com/docs/en/managed-agents/overview)**: Mount uploaded files in the session’s sandbox as session resources (read-only, under `/mnt/session/uploads`), or refer to a `file_id` in an `image` or `document` block of a `user.message` event. Files the agent writes to `/mnt/session/outputs/` can be downloaded with the Files API.

#### Claude API, [Claude Platform on AWS](https://platform.claude.com/docs/en/build-with-claude/claude-platform-on-aws), [Claude Models on Google Cloud (Anthropic managed)](https://platform.claude.com/docs/en/build-with-claude/claude-models-on-google-cloud/anthropic-managed)

| API | Status | Models |
| ----- | ----- | ----- |
| [Messages API](https://platform.claude.com/docs/en/build-with-claude/working-with-messages) | Available | [All models](https://platform.claude.com/docs/en/models/overview) |
| [Managed Agents](https://platform.claude.com/docs/en/managed-agents/overview) | Available | All models |

#### [Microsoft Foundry (hosted on Anthropic)](https://platform.claude.com/docs/en/build-with-claude/claude-in-microsoft-foundry)

| API | Status | Models |
| ----- | ----- | ----- |
| [Messages API](https://platform.claude.com/docs/en/build-with-claude/working-with-messages) | Available | All models |

### Data handling

[Data handling overview](https://platform.claude.com/docs/en/manage-claude/api-and-data-retention#feature-eligibility)

| Item | Zero data retention | HIPAA |
| ----- | ----- | ----- |
| Status | Not eligible | Not eligible |
| Details | Files retained until explicitly deleted or they reach their configured expiration. [Learn more](https://platform.claude.com/docs/en/build-with-claude/files#data-retention) | — |

Applicable endpoints:

* `/v1/files`