---
title: Coordinates and bounding boxes
url: https://platform.claude.com/docs/en/build-with-claude/vision-coordinates
description: How Claude resizes images, and how to work with the pixel coordinates it returns for bounding boxes, points, and UI elements.
---

Claude can locate and label regions of an image (for example, returning bounding boxes for tables, form fields, chart elements, or UI components). This guide covers how Claude resizes images before processing them and how to work with the pixel coordinates it returns, so that boxes and points line up with your original image.

You’ll need this for OCR pipelines, form extraction, chart parsing, UI element location, and any task where you act on a specific region of an image. For sending images, supported formats, and per-model resolution limits, see [Vision](https://platform.claude.com/docs/en/build-with-claude/vision).

<Note>
  **Claude works best with absolute pixel coordinates.** Ask for them explicitly in your prompt. For example: *“Return the bounding box of each table as `[x1, y1, x2, y2]` (top-left and bottom-right corners) in pixel coordinates.”* Claude does not work well when you ask for normalized coordinates, for example: *“Return bounding box coordinates between `0` and `1000`.”* Always ask for pixel coordinates and normalize in your own code if you need to. To get coordinates as machine-readable JSON instead of prose, define a schema with [structured outputs](https://platform.claude.com/docs/en/build-with-claude/structured-outputs), for example an object with an `[x1, y1, x2, y2]` array for each detected element.
</Note>

Coordinates follow the standard image convention: the origin `(0, 0)` is the top-left corner of the image, with x increasing to the right and y increasing downward. The coordinates Claude returns are pixel positions in the image Claude processes: your image after Claude resizes it to fit the model’s native resolution (see [How Claude resizes and pads images](https://platform.claude.com/docs/en/build-with-claude/vision-coordinates#how-claude-resizes-and-pads-images)). To get coordinates you can use directly, either pre-resize your image so the coordinates map one-to-one onto the image you have (see [Resize your image before uploading](https://platform.claude.com/docs/en/build-with-claude/vision-coordinates#resize-your-image-before-uploading)), or rescale the coordinates Claude returns (see [Rescale coordinates when you cannot pre-resize](https://platform.claude.com/docs/en/build-with-claude/vision-coordinates#rescale-coordinates-when-you-cannot-pre-resize)).

<Note>
  Claude’s spatial reasoning has limits (see [Limitations](https://platform.claude.com/docs/en/build-with-claude/vision#limitations)). Coordinate accuracy is best when you state the expected coordinate format in your prompt and spot-check results visually before processing at scale. Small elements lose precision when an image is downscaled: for fine targets, crop the region of interest and send the crop (offset returned coordinates by the crop origin), or use a high-resolution-tier model. For [PDF support](https://platform.claude.com/docs/en/build-with-claude/pdf-support), pages are rasterized to images server-side at dimensions you don’t control, so the returned coordinates can’t be reliably mapped back onto the page. To work with coordinates on PDF content, rasterize the pages to images yourself and use the pre-resize approach.
</Note>

## How Claude resizes and pads images

Claude finds the largest aspect-preserving size that satisfies both of the model’s image limits:

1. **Edge limit:** neither side exceeds the maximum edge length (1,568 px on the standard tier, 2,576 px on the high-resolution tier).
2. **Visual token limit:** the image’s token cost `⌈width / 28⌉ × ⌈height / 28⌉` does not exceed the model’s visual token budget (1,568 tokens on the standard tier, 4,784 on the high-resolution tier).

See [Resolution and token cost](https://platform.claude.com/docs/en/build-with-claude/vision#evaluate-image-size) for which models are in which tier.

For nearly all photos and screenshots, the visual token limit is what determines the final size. The edge limit takes over only for elongated images such as panoramas or tall phone screenshots. Compute the size with the [reference implementation](https://platform.claude.com/docs/en/build-with-claude/vision-coordinates#resize-your-image-before-uploading) rather than scaling to the edge length by hand: a 1920×1080 screenshot resizes to 1456×819, not 1568×882, and assuming the edge limit puts every coordinate noticeably off target.

The token limit can also trigger a resize when neither side exceeds the edge limit. Overlooking this is the most common cause of misaligned coordinates. For example, an A4 page scanned at 130 DPI is 1075×1520 pixels: both sides are under 1,568 px, but it costs `39 × 55 = 2145` visual tokens, so Claude resizes it to 924×1307.

<Note>
  This example assumes a model on the standard resolution tier. A high-resolution-tier model doesn’t resize the same scan: 2,145 tokens is within its 4,784-token budget, so the coordinates it returns map directly onto the 1075×1520 original. Model tiers are listed in [Resolution and token cost](https://platform.claude.com/docs/en/build-with-claude/vision#evaluate-image-size).
</Note>

Claude then pads every image, resized or not, up to the next multiple of 28 pixels on the bottom and right edges (924×1307 becomes 924×1316 in the example). The padding contains no content: Claude perceives the padded image, but the page content only ever occupies the un-padded resized region. **Always normalize or rescale by the resized dimensions, not the padded dimensions**; dividing by the padded dimensions scales every coordinate by a small amount.

## Resize your image before uploading

The most reliable approach is to resize your image yourself before uploading, so the image you have is exactly the image Claude processes and the coordinates Claude returns need no conversion.

First check which resolution tier your model is on (see [Resolution and token cost](https://platform.claude.com/docs/en/build-with-claude/vision#evaluate-image-size)) and pass the matching edge and token limits. The following reference implementation computes the exact size Claude resizes an image to:

<CodeGroup exclude="shell">
  <CodeGroupItem language="cURL">
    Compute this size in code.
  </CodeGroupItem>

  <CodeGroupItem language="CLI">
    Compute this size in code.
  </CodeGroupItem>

  ```python Python
  import math


  def count_image_tokens(width: int, height: int) -> int:
      """Visual tokens consumed by an image: one token for each 28x28 pixel patch."""
      return math.ceil(width / 28) * math.ceil(height / 28)


  def resized_size(
      width: int,
      height: int,
      max_edge: int = 1568,
      max_tokens: int = 1568,
  ) -> tuple[int, int]:
      """The size Claude resizes an image to before padding.

      Defaults are for the standard resolution tier. For high-resolution-tier
      models, use max_edge=2576 and max_tokens=4784. Returns (width, height).
      Images that already fit within the limits are returned unchanged.
      """

      def fits(w: int, h: int) -> bool:
          return (
              math.ceil(w / 28) * 28 <= max_edge
              and math.ceil(h / 28) * 28 <= max_edge
              and count_image_tokens(w, h) <= max_tokens
          )

      if fits(width, height):
          return (width, height)
      if height > width:
          resized_h, resized_w = resized_size(height, width, max_edge, max_tokens)
          return (resized_w, resized_h)

      # Binary search along the long edge for the largest aspect-preserving
      # size that fits.
      aspect_ratio = width / height
      lo, hi = 1, width  # lo always fits; hi never fits
      while lo + 1 < hi:
          mid = (lo + hi) // 2
          if fits(mid, max(round(mid / aspect_ratio), 1)):
              lo = mid
          else:
              hi = mid
      return (lo, max(round(lo / aspect_ratio), 1))


  # The A4 example from "How Claude resizes and pads images":
  print(resized_size(1075, 1520))  # (924, 1307)

  # To apply the resize, use your image library, for example Pillow:
  # image.resize(resized_size(*image.size))
  ```

  ```typescript TypeScript
  /** Visual tokens consumed by an image: one token for each 28x28 pixel patch. */
  function countImageTokens(width: number, height: number): number {
    return Math.ceil(width / 28) * Math.ceil(height / 28);
  }

  /**
   * Round half to even (banker's rounding), matching Python's round(). The
   * live API resolves exact .5 ties toward the even neighbor, so Math.round
   * (which rounds halves up) would compute a different size for some images.
   */
  function roundTiesToEven(value: number): number {
    const floor = Math.floor(value);
    if (value - floor !== 0.5) {
      return Math.round(value);
    }
    return floor % 2 === 0 ? floor : floor + 1;
  }

  /**
   * The size Claude resizes an image to before padding.
   *
   * Defaults are for the standard resolution tier. For high-resolution-tier
   * models, use maxEdge = 2576 and maxTokens = 4784. Returns [width, height].
   * Images that already fit within the limits are returned unchanged.
   */
  function resizedSize(
    width: number,
    height: number,
    maxEdge = 1568,
    maxTokens = 1568
  ): [number, number] {
    const fits = (w: number, h: number): boolean =>
      Math.ceil(w / 28) * 28 <= maxEdge &&
      Math.ceil(h / 28) * 28 <= maxEdge &&
      countImageTokens(w, h) <= maxTokens;

    if (fits(width, height)) {
      return [width, height];
    }
    if (height > width) {
      const [resizedH, resizedW] = resizedSize(height, width, maxEdge, maxTokens);
      return [resizedW, resizedH];
    }

    // Binary search along the long edge for the largest aspect-preserving
    // size that fits.
    const aspectRatio = width / height;
    let lo = 1; // lo always fits
    let hi = width; // hi never fits
    while (lo + 1 < hi) {
      const mid = Math.floor((lo + hi) / 2);
      if (fits(mid, Math.max(roundTiesToEven(mid / aspectRatio), 1))) {
        lo = mid;
      } else {
        hi = mid;
      }
    }
    return [lo, Math.max(roundTiesToEven(lo / aspectRatio), 1)];
  }

  // The A4 example from "How Claude resizes and pads images":
  console.log(resizedSize(1075, 1520)); // [ 924, 1307 ]

  // To apply the resize, use your image library, for example sharp:
  // await sharp(input).resize(width, height).toBuffer()
  ```

  ```csharp C#
  // Visual tokens consumed by an image: one token for each 28x28 pixel patch.
  static int CountImageTokens(int width, int height)
  {
      return (width + 27) / 28 * ((height + 27) / 28); // ceil(w/28) * ceil(h/28)
  }

  // The size Claude resizes an image to before padding. Defaults are for the
  // standard resolution tier; for high-resolution-tier models, pass
  // maxEdge: 2576, maxTokens: 4784. Images that already fit within the limits
  // are returned unchanged.
  static (int Width, int Height) ResizedSize(
      int width, int height, int maxEdge = 1568, int maxTokens = 1568)
  {
      bool Fits(int w, int h) =>
          (w + 27) / 28 * 28 <= maxEdge
          && (h + 27) / 28 * 28 <= maxEdge
          && CountImageTokens(w, h) <= maxTokens;

      if (Fits(width, height))
      {
          return (width, height);
      }
      if (height > width)
      {
          (int resizedH, int resizedW) = ResizedSize(height, width, maxEdge, maxTokens);
          return (resizedW, resizedH);
      }

      // Binary search along the long edge for the largest aspect-preserving
      // size that fits. The short edge rounds half to even, matching the live
      // API at exact .5 ties (MidpointRounding.ToEven, Math.Round's default).
      double aspectRatio = (double)width / height;
      int lo = 1; // lo always fits
      int hi = width; // hi never fits
      while (lo + 1 < hi)
      {
          int mid = (lo + hi) / 2;
          if (Fits(mid, ShortEdge(mid)))
          {
              lo = mid;
          }
          else
          {
              hi = mid;
          }
      }
      return (lo, ShortEdge(lo));

      int ShortEdge(int longEdge) =>
          Math.Max((int)Math.Round(longEdge / aspectRatio, MidpointRounding.ToEven), 1);
  }

  // The A4 example from "How Claude resizes and pads images":
  Console.WriteLine(ResizedSize(1075, 1520)); // (924, 1307)
  ```

  ```go Go
  // countImageTokens is the visual tokens consumed by an image: one token for each
  // 28x28 pixel patch.
  func countImageTokens(width, height int) int {
  	return ((width + 27) / 28) * ((height + 27) / 28) // ceil(w/28) * ceil(h/28)
  }

  // resizedSize is the size Claude resizes an image to before padding, as
  // (width, height). Pass maxEdge 1568 and maxTokens 1568 for the standard
  // resolution tier, or 2576 and 4784 for the high-resolution tier. Images
  // that already fit within the limits are returned unchanged.
  // The A4 example from "How Claude resizes and pads images":
  // resizedSize(1075, 1520, 1568, 1568) returns (924, 1307).
  func resizedSize(width, height, maxEdge, maxTokens int) (int, int) {
  	fits := func(w, h int) bool {
  		return ((w+27)/28)*28 <= maxEdge &&
  			((h+27)/28)*28 <= maxEdge &&
  			countImageTokens(w, h) <= maxTokens
  	}

  	if fits(width, height) {
  		return width, height
  	}
  	if height > width {
  		resizedH, resizedW := resizedSize(height, width, maxEdge, maxTokens)
  		return resizedW, resizedH
  	}

  	// Binary search along the long edge for the largest aspect-preserving
  	// size that fits. The short edge rounds half to even (math.RoundToEven),
  	// matching the live API at exact .5 ties; math.Round would round them up.
  	aspectRatio := float64(width) / float64(height)
  	lo, hi := 1, width // lo always fits; hi never fits
  	for lo+1 < hi {
  		mid := (lo + hi) / 2
  		short := max(int(math.RoundToEven(float64(mid)/aspectRatio)), 1)
  		if fits(mid, short) {
  			lo = mid
  		} else {
  			hi = mid
  		}
  	}
  	return lo, max(int(math.RoundToEven(float64(lo)/aspectRatio)), 1)
  }
  ```

  ```java Java
  /** A resized image size, as returned by resizedSize. */
  record Size(int width, int height) {}

  /** Visual tokens consumed by an image: one token for each 28x28 pixel patch. */
  static int countImageTokens(int width, int height) {
      return Math.ceilDiv(width, 28) * Math.ceilDiv(height, 28);
  }

  /**
   * The size Claude resizes an image to before padding.
   *
   * <p>Pass maxEdge 1568 and maxTokens 1568 for the standard resolution tier,
   * or 2576 and 4784 for the high-resolution tier. Images that already fit
   * within the limits are returned unchanged.
   *
   * <p>The A4 example from "How Claude resizes and pads images":
   * resizedSize(1075, 1520, 1568, 1568) returns new Size(924, 1307).
   */
  static Size resizedSize(int width, int height, int maxEdge, int maxTokens) {
      if (fits(width, height, maxEdge, maxTokens)) {
          return new Size(width, height);
      }
      if (height > width) {
          Size rotated = resizedSize(height, width, maxEdge, maxTokens);
          return new Size(rotated.height(), rotated.width());
      }

      // Binary search along the long edge for the largest aspect-preserving
      // size that fits. The short edge rounds half to even (Math.rint),
      // matching the live API at exact .5 ties; Math.round would round them up.
      double aspectRatio = (double) width / height;
      int lo = 1; // lo always fits
      int hi = width; // hi never fits
      while (lo + 1 < hi) {
          int mid = (lo + hi) / 2;
          if (fits(mid, shortEdge(mid, aspectRatio), maxEdge, maxTokens)) {
              lo = mid;
          } else {
              hi = mid;
          }
      }
      return new Size(lo, shortEdge(lo, aspectRatio));
  }

  private static boolean fits(int width, int height, int maxEdge, int maxTokens) {
      return Math.ceilDiv(width, 28) * 28 <= maxEdge
          && Math.ceilDiv(height, 28) * 28 <= maxEdge
          && countImageTokens(width, height) <= maxTokens;
  }

  private static int shortEdge(int longEdge, double aspectRatio) {
      return Math.max((int) Math.rint(longEdge / aspectRatio), 1);
  }
  ```

  ```php PHP
  // Visual tokens consumed by an image: one token for each 28x28 pixel patch.
  function countImageTokens(int $width, int $height): int
  {
      return intdiv($width + 27, 28) * intdiv($height + 27, 28);
  }

  /**
   * The size Claude resizes an image to before padding, as [width, height].
   *
   * Defaults are for the standard resolution tier. For high-resolution-tier
   * models, pass maxEdge: 2576, maxTokens: 4784. Images that already fit
   * within the limits are returned unchanged.
   */
  function resizedSize(int $width, int $height, int $maxEdge = 1568, int $maxTokens = 1568): array
  {
      $fits = fn (int $w, int $h): bool =>
          intdiv($w + 27, 28) * 28 <= $maxEdge
          && intdiv($h + 27, 28) * 28 <= $maxEdge
          && countImageTokens($w, $h) <= $maxTokens;

      if ($fits($width, $height)) {
          return [$width, $height];
      }
      if ($height > $width) {
          [$resizedH, $resizedW] = resizedSize($height, $width, $maxEdge, $maxTokens);
          return [$resizedW, $resizedH];
      }

      // Binary search along the long edge for the largest aspect-preserving
      // size that fits. The short edge rounds half to even
      // (PHP_ROUND_HALF_EVEN), matching the live API at exact .5 ties.
      $aspectRatio = $width / $height;
      $lo = 1; // lo always fits
      $hi = $width; // hi never fits
      while ($lo + 1 < $hi) {
          $mid = intdiv($lo + $hi, 2);
          $short = max((int) round($mid / $aspectRatio, 0, PHP_ROUND_HALF_EVEN), 1);
          if ($fits($mid, $short)) {
              $lo = $mid;
          } else {
              $hi = $mid;
          }
      }

      return [$lo, max((int) round($lo / $aspectRatio, 0, PHP_ROUND_HALF_EVEN), 1)];
  }

  // The A4 example from "How Claude resizes and pads images":
  [$resizedWidth, $resizedHeight] = resizedSize(1075, 1520);
  echo "({$resizedWidth}, {$resizedHeight})\n"; // (924, 1307)
  ```

  ```ruby Ruby
  # Visual tokens consumed by an image: one token for each 28x28 pixel patch.
  def count_image_tokens(width, height)
    width.ceildiv(28) * height.ceildiv(28)
  end

  # The size Claude resizes an image to before padding, as [width, height].
  #
  # Defaults are for the standard resolution tier. For high-resolution-tier
  # models, pass max_edge: 2576, max_tokens: 4784. Images that already fit
  # within the limits are returned unchanged.
  def resized_size(width, height, max_edge = 1568, max_tokens = 1568)
    fits = lambda do |w, h|
      w.ceildiv(28) * 28 <= max_edge &&
        h.ceildiv(28) * 28 <= max_edge &&
        count_image_tokens(w, h) <= max_tokens
    end

    return [width, height] if fits.call(width, height)

    if height > width
      resized_h, resized_w = resized_size(height, width, max_edge, max_tokens)
      return [resized_w, resized_h]
    end

    # Binary search along the long edge for the largest aspect-preserving
    # size that fits. The short edge rounds half to even (round(half: :even)),
    # matching the live API at exact .5 ties.
    aspect_ratio = width.fdiv(height)
    lo = 1      # lo always fits
    hi = width  # hi never fits
    while lo + 1 < hi
      mid = (lo + hi) / 2
      short = [(mid / aspect_ratio).round(half: :even), 1].max
      if fits.call(mid, short)
        lo = mid
      else
        hi = mid
      end
    end

    [lo, [(lo / aspect_ratio).round(half: :even), 1].max]
  end

  # The A4 example from "How Claude resizes and pads images":
  p resized_size(1075, 1520) # => [924, 1307]
  ```

  ```rust Rust
  /// Visual tokens consumed by an image: one token for each 28x28 pixel patch.
  fn count_image_tokens(width: u32, height: u32) -> u32 {
      width.div_ceil(28) * height.div_ceil(28)
  }

  /// The size Claude resizes an image to before padding, as (width, height).
  ///
  /// Pass max_edge 1568 and max_tokens 1568 for the standard resolution tier, or 2576 and 4784 for
  /// the high-resolution tier. Images that already fit within the limits are returned unchanged.
  ///
  /// The A4 example from "How Claude resizes and pads images":
  /// resized_size(1075, 1520, 1568, 1568) returns (924, 1307).
  fn resized_size(width: u32, height: u32, max_edge: u32, max_tokens: u32) -> (u32, u32) {
      let fits = |width: u32, height: u32| {
          width.max(height).next_multiple_of(28) <= max_edge
              && count_image_tokens(width, height) <= max_tokens
      };

      if fits(width, height) {
          return (width, height);
      }
      if height > width {
          let (resized_height, resized_width) = resized_size(height, width, max_edge, max_tokens);
          return (resized_width, resized_height);
      }

      // The short edge rounds half to even, matching the live API at exact 0.5 ties.
      let aspect_ratio = f64::from(width) / f64::from(height);
      let short_edge = |long: u32| (f64::from(long) / aspect_ratio).round_ties_even().max(1.0) as u32;

      // Binary search along the long edge for the largest aspect-preserving size that fits.
      let (mut lo, mut hi) = (1, width); // lo always fits; hi never fits
      while lo + 1 < hi {
          let mid = (lo + hi) / 2;
          if fits(mid, short_edge(mid)) {
              lo = mid;
          } else {
              hi = mid;
          }
      }
      (lo, short_edge(lo))
  }
  ```
</CodeGroup>

1. Resize the image to the dimensions returned by the resize helper. If the image already fits within the model’s limits, the helper returns its dimensions unchanged and no resize is needed.
2. [Send the resized image](https://platform.claude.com/docs/en/build-with-claude/vision#send-images-to-claude) to the API. Don’t pad it yourself. Claude handles padding, and padding doesn’t shift the coordinate origin.
3. In your prompt, ask explicitly for pixel coordinates. For example: *“Return the click point for the Submit button as `[x, y]` in pixel coordinates.”*
4. Use the returned coordinates directly against the image you sent. If you need normalized coordinates, divide by the dimensions of the image you sent, not by the original image’s dimensions and not by the padded dimensions.

<Note>
  The [Token counting](https://platform.claude.com/docs/en/build-with-claude/token-counting) endpoint estimates an image’s token cost from its dimensions without fully processing it, so a successful count doesn’t mean the image is within the Messages API’s [request limits](https://platform.claude.com/docs/en/build-with-claude/vision#request-limits). An image can count successfully and still be rejected when you send it.
</Note>

## Turn resizing into an error with `transformations`

Pre-resizing only protects your coordinates while your pipeline keeps producing the right sizes. A new image source or a switch to a model on a different resolution tier can quietly reintroduce server-side resizing. To turn that silent drift into a visible error, set the optional `transformations` field on an image content block in a [Messages](https://platform.claude.com/docs/en/api/messages) request:

```json
{
  "type": "image",
  "source": { "type": "base64", "media_type": "image/png", "data": "..." },
  "transformations": { "oversized_image": "error" }
}
```

A request whose marked image (any block that sets `"oversized_image": "error"`) would be resized is rejected with a 400 `invalid_request_error` naming the image’s dimensions and the largest dimensions that fit. Whether an image triggers the rejection depends on the [limits of every model the request names](https://platform.claude.com/docs/en/build-with-claude/vision-coordinates#how-claude-resizes-and-pads-images): the following 1920×1080 example is rejected by a standard-tier model but fits within the high-resolution tier:

```text wrap
messages.0.content.0: image dimensions 1920x1080 exceed the maximum image size of a model named on this request and would be downsized to 1456x819; scale the image to at most 1456x819 or set the image's oversized_image setting to "downsize"
```

Rescale to the reported target and resend: the target is the largest size, at your image’s aspect ratio, that every model named on the request accepts. How marked images interact with the [server-side fallback beta](https://platform.claude.com/docs/en/build-with-claude/refusals-and-fallback/server-side-fallback/requests#other-features) is described with that feature; in every mode, a marked image is never served resized.

Each image has its own setting. `"oversized_image": "downsize"` (the default when the field is omitted) keeps automatic resizing as described on this page. Each image block is checked only against its own setting, so one request can mix images whose dimensions matter (a screenshot you’ll click) with images where resizing is harmless (a logo). What the setting does and does not change:

* [Padding](https://platform.claude.com/docs/en/build-with-claude/vision-coordinates#how-claude-resizes-and-pads-images) (which never discards content), format conversion, and orientation correction proceed as usual.
* The hard limits (8,000 px on the longest side, and the stricter per-image limit on [many-image requests](https://platform.claude.com/docs/en/build-with-claude/vision#request-limits)) are separate rejections; this setting never lets an image past them.
* Images supplied by URL or file ID are checked once their bytes have been fetched; those rejections carry the same message without the leading position, so they don’t identify which image failed; only embedded base64 images are named by position in the error.
* [PDF pages](https://platform.claude.com/docs/en/build-with-claude/pdf-support) are rasterized server-side at dimensions you don’t control; the `document` block does not accept the field (an image block nested inside a document’s content accepts it like any other).
* A marked image whose dimensions cannot be determined is rejected rather than passed through: that rejection reports that the image’s source dimensions could not be determined, not the resize message quoted earlier. No image that sets `"error"` reaches the model resized.

The [Token counting](https://platform.claude.com/docs/en/build-with-claude/token-counting) endpoint honors `transformations` too, rejecting an embedded image exactly as the Messages API would, so you can check whether an embedded image fits without being resized, before running inference. Counting rejects images supplied by URL or file ID rather than fetching them, so a marked image from those sources is checked only at Messages time.

## Rescale coordinates when you cannot pre-resize

If you cannot pre-resize (for example, when the image comes from an upstream system you can’t modify), use the resize helper from [Resize your image before uploading](https://platform.claude.com/docs/en/build-with-claude/vision-coordinates#resize-your-image-before-uploading) to recover the dimensions of the image Claude processed, then map the coordinates Claude returns into normalized coordinates or back onto your original image. Unless an image opts into an [oversized-image error](https://platform.claude.com/docs/en/build-with-claude/vision-coordinates#oversized-image-error) instead, Claude resizes oversized images rather than rejecting them, up to the API’s [request limits](https://platform.claude.com/docs/en/build-with-claude/vision#request-limits). Beyond those limits the request fails with a validation error instead. Pass the tier limits that match the model you called: the wrong tier’s limits recover the wrong resized dimensions and silently shift every coordinate. This approach requires knowing the pixel dimensions of the image you uploaded, so it does not apply to PDF uploads.

Screenshots and zoom images that you return to the [computer use](https://platform.claude.com/docs/en/agents-and-tools/tool-use/computer-use-tool#handle-coordinate-scaling-for-higher-resolutions) and [browser use](https://platform.claude.com/docs/en/agents-and-tools/tool-use/browser-use-tool#targets-and-coordinates) toolsets are an exception to automatic resizing. The API rejects a `tool_result` image that exceeds the model’s limits with a validation error instead of resizing it. Resize those images in your application before returning them, then scale the coordinates Claude returns back to your screen’s dimensions.

<CodeGroup exclude="shell">
  <CodeGroupItem language="cURL">
    Convert the coordinates in code.
  </CodeGroupItem>

  <CodeGroupItem language="CLI">
    Convert the coordinates in code.
  </CodeGroupItem>

  ```python Python
  # This helper calls resized_size from the resize example on this page.
  def to_relative_coordinates(
      x: float,
      y: float,
      original_width: int,
      original_height: int,
      max_edge: int = 1568,
      max_tokens: int = 1568,
  ) -> tuple[float, float]:
      """Map a pixel coordinate returned by Claude to relative coordinates in [0, 1].

      Pass the dimensions of the image you uploaded. For high-resolution-tier
      models, use max_edge=2576 and max_tokens=4784.
      """
      resized_w, resized_h = resized_size(
          original_width, original_height, max_edge, max_tokens
      )
      return (x / resized_w, y / resized_h)


  # A table corner Claude returns at (462, 653.5) on the resized A4 page maps
  # back onto the 1075x1520 original like this:
  rel_x, rel_y = to_relative_coordinates(462, 653.5, 1075, 1520)
  print((rel_x * 1075, rel_y * 1520))  # (537.5, 760.0)
  ```

  ```typescript TypeScript
  // This helper calls resizedSize from the resize example on this page.
  /**
   * Map a pixel coordinate returned by Claude to relative coordinates in [0, 1].
   *
   * Pass the dimensions of the image you uploaded. For high-resolution-tier
   * models, use maxEdge = 2576 and maxTokens = 4784.
   */
  function toRelativeCoordinates(
    x: number,
    y: number,
    originalWidth: number,
    originalHeight: number,
    maxEdge = 1568,
    maxTokens = 1568
  ): [number, number] {
    const [resizedW, resizedH] = resizedSize(originalWidth, originalHeight, maxEdge, maxTokens);
    return [x / resizedW, y / resizedH];
  }

  // A table corner Claude returns at (462, 653.5) on the resized A4 page maps
  // back onto the 1075x1520 original like this:
  const [relX, relY] = toRelativeCoordinates(462, 653.5, 1075, 1520);
  console.log([relX * 1075, relY * 1520]); // [ 537.5, 760 ]
  ```

  ```csharp C#
  // This helper calls ResizedSize from the resize example on this page.
  // Map a pixel coordinate returned by Claude to relative coordinates in
  // [0, 1]. Pass the dimensions of the image you uploaded, and the same tier
  // limits used for ResizedSize.
  static (double X, double Y) ToRelativeCoordinates(
      double x, double y, int originalWidth, int originalHeight,
      int maxEdge = 1568, int maxTokens = 1568)
  {
      (int resizedW, int resizedH) =
          ResizedSize(originalWidth, originalHeight, maxEdge, maxTokens);
      return (x / resizedW, y / resizedH);
  }

  // A table corner Claude returns at (462, 653.5) on the resized A4 page maps
  // back onto the 1075x1520 original like this:
  (double relX, double relY) = ToRelativeCoordinates(462, 653.5, 1075, 1520);
  Console.WriteLine((relX * 1075, relY * 1520)); // (537.5, 760)
  ```

  ```go Go
  // This helper calls resizedSize from the resize example on this page.

  // toRelativeCoordinates maps a pixel coordinate returned by Claude to
  // relative coordinates in [0, 1]. Pass the dimensions of the image you
  // uploaded, and the same tier limits used for resizedSize.
  func toRelativeCoordinates(
  	x, y float64,
  	originalWidth, originalHeight, maxEdge, maxTokens int,
  ) (float64, float64) {
  	resizedW, resizedH := resizedSize(originalWidth, originalHeight, maxEdge, maxTokens)
  	return x / float64(resizedW), y / float64(resizedH)
  }

  // To map back to your original image's pixel space, multiply by the original
  // dimensions: a table corner returned at (462, 653.5) on the resized A4 page
  // is (relX*1075, relY*1520) = (537.5, 760) on the 1075x1520 original.
  ```

  ```java Java
  // This helper calls resizedSize from the resize example on this page.
  /** A coordinate scaled into the [0, 1] range on both axes. */
  record RelativeCoordinate(double x, double y) {}

  /**
   * Map a pixel coordinate returned by Claude to relative coordinates in
   * [0, 1]. Pass the dimensions of the image you uploaded, and the same tier
   * limits used for resizedSize.
   */
  static RelativeCoordinate toRelativeCoordinates(
          double x, double y, int originalWidth, int originalHeight, int maxEdge, int maxTokens) {
      Size resized = resizedSize(originalWidth, originalHeight, maxEdge, maxTokens);
      return new RelativeCoordinate(x / resized.width(), y / resized.height());
  }

  // To map back to your original image's pixel space, multiply by the original
  // dimensions: a table corner returned at (462, 653.5) on the resized A4 page
  // is (relative.x() * 1075, relative.y() * 1520) = (537.5, 760) on the
  // 1075x1520 original.
  ```

  ```php PHP
  // This helper calls resizedSize() from the resize example on this page.
  /**
   * Map a pixel coordinate returned by Claude to relative coordinates in
   * [0, 1], as [x, y]. Pass the dimensions of the image you uploaded, and the
   * same tier limits used for resizedSize.
   */
  function toRelativeCoordinates(
      float $x,
      float $y,
      int $originalWidth,
      int $originalHeight,
      int $maxEdge = 1568,
      int $maxTokens = 1568,
  ): array {
      [$resizedW, $resizedH] = resizedSize($originalWidth, $originalHeight, $maxEdge, $maxTokens);

      return [$x / $resizedW, $y / $resizedH];
  }

  // A table corner Claude returns at (462, 653.5) on the resized A4 page maps
  // back onto the 1075x1520 original like this:
  [$relX, $relY] = toRelativeCoordinates(462, 653.5, 1075, 1520);
  echo '(' . $relX * 1075 . ', ' . $relY * 1520 . ")\n"; // (537.5, 760)
  ```

  ```ruby Ruby
  # This helper calls resized_size from the resize example on this page.
  # Map a pixel coordinate returned by Claude to relative coordinates in
  # [0, 1], as [x, y]. Pass the dimensions of the image you uploaded, and the
  # same tier limits used for resized_size.
  def to_relative_coordinates(
    x, y, original_width, original_height, max_edge = 1568, max_tokens = 1568
  )
    resized_w, resized_h = resized_size(original_width, original_height, max_edge, max_tokens)
    [x.fdiv(resized_w), y.fdiv(resized_h)]
  end

  # A table corner Claude returns at (462, 653.5) on the resized A4 page maps
  # back onto the 1075x1520 original like this:
  rel_x, rel_y = to_relative_coordinates(462, 653.5, 1075, 1520)
  p [rel_x * 1075, rel_y * 1520] # => [537.5, 760.0]
  ```

  ```rust Rust
  // This helper calls resized_size from the resize example on this page.

  /// Map a pixel coordinate returned by Claude to relative coordinates in [0, 1].
  ///
  /// Pass the dimensions of the image you uploaded, and the same tier limits used for resized_size.
  fn to_relative_coordinates(
      x: f64,
      y: f64,
      original_width: u32,
      original_height: u32,
      max_edge: u32,
      max_tokens: u32,
  ) -> (f64, f64) {
      let (width, height) = resized_size(original_width, original_height, max_edge, max_tokens);
      (x / f64::from(width), y / f64::from(height))
  }

  fn main() {
      // A table corner Claude returns at (462, 653.5) on the resized A4 page maps
      // back onto the 1075x1520 original like this:
      let (rel_x, rel_y) = to_relative_coordinates(462.0, 653.5, 1075, 1520, 1568, 1568);
      let original_point = (rel_x * 1075.0, rel_y * 1520.0);
      println!("{original_point:?}"); // (537.5, 760.0)
  }
  ```
</CodeGroup>

Padding is applied only to the bottom and right edges, so the origin doesn’t shift and a per-axis linear rescale is sufficient. Clamp returned coordinates to the resized dimensions before rescaling, so a point slightly outside the image can’t map outside your original.

The relative coordinates multiply against whatever surface you act on: the original image, a full-resolution scan, or a screen. When you act on a screen and screenshot pixels differ from logical coordinates (HiDPI displays), also divide by the display scale factor. The [Computer use tool’s scaling guidance](https://platform.claude.com/docs/en/agents-and-tools/tool-use/computer-use-tool#handle-coordinate-scaling-for-higher-resolutions) covers that pattern.

## Next steps

<CardGroup cols={2}>
  <Card title="Agent Skills" icon="stack" href="https://platform.claude.com/docs/en/agents-and-tools/agent-skills/overview">
    Agent Skills are modular capabilities that extend Claude’s functionality. Each Skill packages instructions, metadata, and optional resources (scripts, templates) that Claude uses automatically when relevant.
  </Card>

  <Card title="Computer use tool" icon="computer" href="https://platform.claude.com/docs/en/agents-and-tools/tool-use/computer-use-tool">
    Give Claude screenshot, mouse, and keyboard control of a desktop environment with the computer use tool.
  </Card>

  <Card title="PDF support" icon="file" href="https://platform.claude.com/docs/en/build-with-claude/pdf-support">
    Process PDFs with Claude. Extract text, analyze charts, and understand visual content from your documents.
  </Card>

  <Card title="Token counting" icon="calculator" href="https://platform.claude.com/docs/en/build-with-claude/token-counting">
    Count the tokens in a message before you send it to Claude. Use token counts to manage rate limits and costs, make model routing decisions, and fit prompts to a target length.
  </Card>
</CardGroup>