---
title: Claude in Amazon Bedrock (bedrock-mantle)
url: https://platform.claude.com/docs/en/build-with-claude/claude-in-amazon-bedrock
description: Call Claude through the Messages API on Amazon Bedrock's bedrock-mantle endpoint, with AWS-native authentication, billing, and security boundaries.
---

This guide walks you through setting up and making API calls to Claude in Amazon Bedrock. Claude in Amazon Bedrock runs on AWS-managed infrastructure with zero operator access: Anthropic personnel have no access to the inference infrastructure. You can build sensitive applications entirely inside the AWS security boundary, with the same Messages API shape you use with the Claude API.

<Note>
  This page covers Claude in Amazon Bedrock, which serves Claude through the Messages API at `/anthropic/v1/messages` on the `bedrock-mantle` endpoint. That endpoint runs on AWS-managed infrastructure. The `InvokeModel` and `Converse` APIs, on the `bedrock-runtime` endpoint, are documented at [Claude on Amazon Bedrock (`bedrock-runtime`)](https://platform.claude.com/docs/en/build-with-claude/claude-on-amazon-bedrock-legacy). For an Anthropic-operated alternative on AWS with AWS Marketplace billing, see [Claude Platform on AWS](https://platform.claude.com/docs/en/build-with-claude/claude-platform-on-aws).
</Note>

To run agents on Amazon Bedrock, see [Claude Managed Agents for Amazon Bedrock](https://platform.claude.com/docs/en/managed-agents/amazon-bedrock).

## Access

Amazon Bedrock sets access criteria for each Claude model individually. Claude Fable 5.1, Claude Fable 5, Claude Opus 4.8, Claude Sonnet 5, Claude Opus 4.7, and Claude Haiku 4.5 are open to all Amazon Bedrock customers. For any other model’s criteria, check [Amazon Bedrock model access](https://console.aws.amazon.com/bedrock/home#/modelaccess) in the AWS console. For region availability, see [Regions](https://platform.claude.com/docs/en/build-with-claude/claude-in-amazon-bedrock#regions).

## Prerequisites

Before you start, ensure you have:

* An AWS account with [Amazon Bedrock model access](https://console.aws.amazon.com/bedrock/home#/modelaccess) enabled for the Claude models you intend to use
* The [AWS CLI](https://docs.aws.amazon.com/cli/latest/userguide/getting-started-install.html) installed and configured (optional, for credential management)

## Authentication

Claude in Amazon Bedrock supports three authentication paths. Choose the one that best fits your security requirements.

### Bedrock service role (recommended)

Use a Bedrock service role with AWS-managed keys for the most secure, long-lived access:

<Steps>
  <Step title="Admin: provision the service role">
    An AWS administrator provisions a Bedrock service role and grants developers `iam:PassRole` permission on the service role ARN.
  </Step>

  <Step title="Developer: pass the role">
    When you call the API, Bedrock assumes the service role on your behalf. See the [Amazon Bedrock documentation](https://docs.aws.amazon.com/bedrock/latest/userguide/bedrock-mantle.html) for how to associate the role with your requests.
  </Step>
</Steps>

### IAM assumed roles

For identity-federated access with a 12-hour maximum session:

<Steps>
  <Step title="Admin: configure the IAM role">
    Create an IAM role scoped to your Claude models. The trust policy names your identity provider (SAML, OIDC, or AWS Identity Center). The permissions policy grants `bedrock-mantle:CreateInference` only on the allowed model ARNs.
  </Step>

  <Step title="Developer: authenticate and assume">
    Authenticate through your corporate identity provider, then assume the IAM role. AWS STS issues temporary credentials that you use to sign requests.
  </Step>
</Steps>

### Bearer tokens

A bearer token lets you call the endpoint without signing requests with AWS credentials. AWS calls this token an Amazon Bedrock API key. AWS recommends signing with temporary AWS credentials whenever possible, so bearer tokens are the least preferred of the three authentication paths. Use a bearer token when your software can’t sign requests.

Bearer tokens come in two types:

| Aspect | Short-term | Long-term |
| ----- | ----- | ----- |
| **Lifetime** | Up to 12 hours, or until the AWS session that generated it ends, whichever comes first | Until its expiration date. If it has none, it never expires. |
| **Permissions** | Those of the IAM identity that generated it | Those of the IAM user that it belongs to |
| **Notes** | Works only in the AWS region where you generate it | Recommended by AWS only for exploration |

For either type, the IAM identity whose permissions the token carries needs the `bedrock-mantle:CallWithBearerToken` and `bedrock-mantle:CreateInference` permissions.

To use a bearer token:

<Steps>
  <Step title="Generate the token">
    Generate either type in the Amazon Bedrock console. You can also generate a short-term token with one of AWS’s token generator libraries. For instructions, see [API keys](https://docs.aws.amazon.com/bedrock/latest/userguide/api-keys.html) in the Amazon Bedrock User Guide.
  </Step>

  <Step title="Send the token">
    How you send the token depends on how you call the endpoint:

    * **With the SDK:** Set the `AWS_BEARER_TOKEN_BEDROCK` environment variable. For how the client finds credentials, see [Making your first request](https://platform.claude.com/docs/en/build-with-claude/claude-in-amazon-bedrock#making-your-first-request).
    * **With direct HTTP requests:** Instead of signing each request, pass the token in the `x-api-key` header or as `Authorization: Bearer <token>`. Leave out the request-signing parts, such as the `x-amz-security-token` header and cURL’s `--aws-sigv4` and `-u` options.
  </Step>
</Steps>

#### Block long-term bearer tokens

An administrator can stop IAM users from calling Amazon Bedrock with long-term tokens. A token works on both Amazon Bedrock endpoints, and each endpoint has its own IAM action and condition key:

| Endpoint | Action to deny | Condition key |
| ----- | ----- | ----- |
| `bedrock-mantle` | `bedrock-mantle:CallWithBearerToken` | `bedrock-mantle:bearerTokenType` |
| `bedrock-runtime` | `bedrock:CallWithBearerToken` | `bedrock:bearerTokenType` |

Write a policy with one Deny statement for each endpoint. In each statement, set `Resource` to `*`, and use `StringEquals` to require that the condition key equals `LONG_TERM`.

Where you attach the policy determines which tokens it blocks:

* **One IAM user:** It blocks that user’s tokens. The Amazon Bedrock console creates a new IAM user for each long-term token, so this misses tokens generated there later.
* **A member account in AWS Organizations:** As a service control policy (SCP), it blocks the tokens of every IAM user in the account, including new users.

The policy blocks using long-term tokens, not generating them. For a sample of this policy and for policies that control generation, see [Control permissions for generating and using Amazon Bedrock API keys](https://docs.aws.amazon.com/bedrock/latest/userguide/api-keys-permissions.html) in the Amazon Bedrock User Guide.

## Install an SDK

The [client SDK](https://platform.claude.com/docs/en/cli-sdks-libraries/overview) supports Claude in Amazon Bedrock through a Bedrock-specific package or module.

<Tabs>
  <Tab title="Python">
    ```bash
    pip install -U "anthropic[bedrock]"
    ```
  </Tab>

  <Tab title="TypeScript">
    ```bash
    npm install @anthropic-ai/bedrock-sdk
    ```
  </Tab>

  <Tab title="C#">
    ```bash
    dotnet add package Anthropic.Bedrock
    ```
  </Tab>

  <Tab title="Go">
    ```bash
    go get github.com/anthropics/anthropic-sdk-go/v2/bedrock
    ```
  </Tab>

  <Tab title="Java">
    <Tabs>
      <Tab title="Gradle">
        ```kotlin
        implementation("com.anthropic:anthropic-java:3.27.0")
        implementation("com.anthropic:anthropic-java-bedrock:3.27.0")
        ```
      </Tab>

      <Tab title="Maven">
        ```xml
        <dependency>
            <groupId>com.anthropic</groupId>
            <artifactId>anthropic-java</artifactId>
            <version>3.27.0</version>
        </dependency>
        <dependency>
            <groupId>com.anthropic</groupId>
            <artifactId>anthropic-java-bedrock</artifactId>
            <version>3.27.0</version>
        </dependency>
        ```
      </Tab>
    </Tabs>
  </Tab>

  <Tab title="PHP">
    ```bash
    composer require anthropic-ai/sdk aws/aws-sdk-php
    ```
  </Tab>

  <Tab title="Ruby">
    ```bash
    bundle add anthropic
    bundle add aws-sdk-core
    ```
  </Tab>

  <Tab title="Rust">
    ```bash
    cargo add anthropic --features bedrock
    cargo add tokio --features macros,rt-multi-thread
    ```
  </Tab>
</Tabs>

## Making your first request

The endpoint follows the pattern `https://bedrock-mantle.{region}.api.aws/anthropic/v1/messages`. It uses standard SSE streaming and the same request body shape as the Claude API.

Pass the region when you create the client, or set the `AWS_REGION` environment variable. If you do neither, every SDK except Java tries `AWS_DEFAULT_REGION`. The Java SDK reads the environment only when you call `BedrockMantleBackend.fromEnv()`, which uses the [default AWS Region provider chain](https://docs.aws.amazon.com/sdk-for-java/latest/developer-guide/region-selection.html). That chain also checks your AWS config file and EC2 instance metadata.

For credentials, the client uses what you pass when you create it. Otherwise, the `AWS_BEARER_TOKEN_BEDROCK` environment variable takes priority over the client’s AWS credential chain, which includes the `AWS_ACCESS_KEY_ID`, `AWS_SECRET_ACCESS_KEY`, and `AWS_SESSION_TOKEN` environment variables.

<Tabs>
  <Tab title="cURL">
    ```bash
    curl https://bedrock-mantle.us-east-1.api.aws/anthropic/v1/messages \
      --aws-sigv4 "aws:amz:us-east-1:bedrock-mantle" \
      -u "$AWS_ACCESS_KEY_ID:$AWS_SECRET_ACCESS_KEY" \
      -H "x-amz-security-token: $AWS_SESSION_TOKEN" \
      -H "content-type: application/json" \
      -H "anthropic-version: 2026-10-21" \
      -d '{
        "model": "anthropic.claude-opus-5-5",
        "max_tokens": 1024,
        "messages": [
          {"role": "user", "content": "Hello, Claude"}
        ]
      }'
    ```
  </Tab>

  <Tab title="CLI">
    The `ant` CLI doesn’t sign requests for the `bedrock-mantle` endpoint. Use cURL or the SDK. To call the `bedrock-runtime` endpoint from the CLI, see [Making requests](https://platform.claude.com/docs/en/build-with-claude/claude-on-amazon-bedrock-legacy#making-requests) on that endpoint’s page.
  </Tab>

  <Tab title="Python">
    ```python
    from anthropic import AnthropicBedrockMantle

    client = AnthropicBedrockMantle(aws_region="us-east-1")

    message = client.messages.create(
        model="anthropic.claude-opus-5-5",
        max_tokens=1024,
        messages=[{"role": "user", "content": "Hello, Claude"}],
    )

    print(next(block.text for block in message.content if block.type == "text"))
    ```
  </Tab>

  <Tab title="TypeScript">
    ```typescript
    import { AnthropicBedrockMantle } from "@anthropic-ai/bedrock-sdk";

    const client = new AnthropicBedrockMantle({
      awsRegion: "us-east-1"
    });

    const message = await client.messages.create({
      model: "anthropic.claude-opus-5-5",
      max_tokens: 1024,
      messages: [{ role: "user", content: "Hello, Claude" }]
    });

    const textBlock = message.content.find((block) => block.type === "text");
    if (textBlock) {
      console.log(textBlock.text);
    }
    ```
  </Tab>

  <Tab title="C#">
    ```csharp
    using Anthropic.Bedrock;
    using Anthropic.Models.Messages;

    var client = new AnthropicBedrockMantleClient(new() { AwsRegion = "us-east-1" });

    var message = await client.Messages.Create(new()
    {
        Model = "anthropic.claude-opus-5-5",
        MaxTokens = 1024,
        Messages = [new UserMessageParam { Content = "Hello, Claude" }],
    });

    foreach (var item in message.Content)
    {
        if (item.Value is TextBlock block)
        {
            Console.WriteLine(block.Text);
            break;
        }
    }
    ```
  </Tab>

  <Tab title="Go">
    ```go
    import (
    	"context"
    	"fmt"

    	"github.com/anthropics/anthropic-sdk-go/v2"
    	"github.com/anthropics/anthropic-sdk-go/v2/bedrock"
    )

    func main() {
    	client, err := bedrock.NewMantleClient(
    		context.Background(),
    		bedrock.MantleClientConfig{AWSRegion: "us-east-1"},
    	)
    	if err != nil {
    		panic(err)
    	}

    	message, err := client.Messages.New(context.Background(), anthropic.MessageNewParams{
    		Model:     "anthropic.claude-opus-5-5",
    		MaxTokens: 1024,
    		Messages: []anthropic.MessageParam{
    			anthropic.NewUserMessage(anthropic.NewTextBlock("Hello, Claude")),
    		},
    	})
    	if err != nil {
    		panic(err)
    	}

    	for _, block := range message.Content {
    		if textBlock, ok := block.AsAny().(anthropic.TextBlock); ok {
    			fmt.Println(textBlock.Text)
    			break
    		}
    	}
    }
    ```
  </Tab>

  <Tab title="Java">
    ```java
    import com.anthropic.bedrock.backends.BedrockMantleBackend;
    import com.anthropic.client.AnthropicClient;
    import com.anthropic.client.okhttp.AnthropicOkHttpClient;
    import com.anthropic.models.messages.ContentBlock;
    import com.anthropic.models.messages.Message;
    import com.anthropic.models.messages.MessageCreateParams;

    void main() {
        AnthropicClient client = AnthropicOkHttpClient.builder()
            .backend(BedrockMantleBackend.fromEnv())
            .build();

        Message message = client.messages().create(
            MessageCreateParams.builder()
                .model("anthropic.claude-opus-5-5")
                .maxTokens(1024)
                .addUserMessage("Hello, Claude")
                .build()
        );

        message.content().stream()
            .filter(ContentBlock::isText)
            .findFirst()
            .ifPresent(block -> IO.println(block.asText().text()));
    }
    ```
  </Tab>

  <Tab title="PHP">
    ```php
    use Anthropic\Bedrock\MantleClient;

    $client = new MantleClient(awsRegion: 'us-east-1');

    $message = $client->messages->create(
        model: 'anthropic.claude-opus-5-5',
        maxTokens: 1024,
        messages: [
            ['role' => 'user', 'content' => 'Hello, Claude'],
        ],
    );

    echo array_find($message->content, fn ($block) => $block->type === 'text')->text;
    ```
  </Tab>

  <Tab title="Ruby">
    ```ruby
    require "anthropic"

    client = Anthropic::BedrockMantleClient.new(aws_region: "us-east-1")

    message = client.messages.create(
      model: "anthropic.claude-opus-5-5",
      max_tokens: 1024,
      messages: [{role: "user", content: "Hello, Claude"}]
    )

    text_block = message.content.grep(Anthropic::Models::TextBlock).first
    puts text_block.text if text_block
    ```
  </Tab>

  <Tab title="Rust">
    ```rust
    use anthropic::{
        platforms::bedrock_mantle,
        types::messages::{MessageCreateParams, MessageParam},
    };

    let client = bedrock_mantle::ClientBuilder::from_env()
        .region("us-east-1")
        .build()?;

    let question = MessageParam::user("Hello, Claude");
    let params = MessageCreateParams::new("anthropic.claude-opus-5-5", [question], 1024);
    let message = client.messages().create(params).await?;
    println!("{}", message.text());
    ```
  </Tab>
</Tabs>

<Tip>
  With the SDK, you can also create the standard client with `Anthropic` (go: `anthropic.NewClient()`; java: `AnthropicOkHttpClient.builder()`; csharp: `AnthropicClient`; php: `Anthropic\Client`; ruby: `Anthropic::Client`; rust: `Client::builder()`): set `base_url` (typescript: `baseURL`; go: `option.WithBaseURL()`; java: `.baseUrl()`; csharp: `BaseUrl`; php: `baseUrl`; rust: `.base_url()`) to `https://bedrock-mantle.{region}.api.aws/anthropic` and pass your bearer token as `api_key` (typescript, php: `apiKey`; go: `option.WithAPIKey()`; java: `.apiKey()`; csharp: `ApiKey`; rust: `.api_key()`). This path supports bearer-token authentication only. To sign with SigV4, the SDK requires `AnthropicBedrockMantle` (csharp: `AnthropicBedrockMantleClient`; go: `bedrock.NewMantleClient()`; java: `BedrockMantleBackend`; php: `MantleClient`; ruby: `Anthropic::BedrockMantleClient`; rust: `bedrock_mantle::Client`).
</Tip>

## Supported models

Model IDs in Claude in Amazon Bedrock carry an `anthropic.` provider prefix. For model capabilities and behaviors, see [Models overview](https://platform.claude.com/docs/en/models/overview).

| Model | Model ID | Access |
| :---- | :---- | :---- |
| Claude Fable 5.1 | `anthropic.claude-fable-5-1` | Open |
| Claude Mythos 5.1 ([limited availability](https://support.claude.com/articles/14604842)) | `anthropic.claude-mythos-5-1` | Active (verification required) |
| Claude Fable 5 | `anthropic.claude-fable-5` | Open |
| Claude Mythos 5 ([limited availability](https://support.claude.com/articles/14604842)) | `anthropic.claude-mythos-5` | Active (verification required) |
| Claude Opus 5.5 | `anthropic.claude-opus-5-5` | [See Access](https://platform.claude.com/docs/en/build-with-claude/claude-in-amazon-bedrock#access) |
| Claude Opus 5 | `anthropic.claude-opus-5` | [See Access](https://platform.claude.com/docs/en/build-with-claude/claude-in-amazon-bedrock#access) |
| Claude Opus 4.8 | `anthropic.claude-opus-4-8` | Open |
| Claude Opus 4.7 | `anthropic.claude-opus-4-7` | Open |
| Claude Sonnet 5.5 | `anthropic.claude-sonnet-5-5` | [See Access](https://platform.claude.com/docs/en/build-with-claude/claude-in-amazon-bedrock#access) |
| Claude Sonnet 5 | `anthropic.claude-sonnet-5` | Open |
| Claude Haiku 5.5 | `anthropic.claude-haiku-5-5` | [See Access](https://platform.claude.com/docs/en/build-with-claude/claude-in-amazon-bedrock#access) |
| Claude Haiku 4.5 | `anthropic.claude-haiku-4-5` | Open |

If the table doesn’t list your model, check the [models on the `bedrock-runtime` endpoint](https://platform.claude.com/docs/en/build-with-claude/claude-on-amazon-bedrock-legacy#api-model-ids). For example, Amazon Bedrock serves Claude Fable 5.2 and Claude Mythos 5.2 on that endpoint only. To see which endpoint serves each model, see [Endpoint availability by models](https://docs.aws.amazon.com/bedrock/latest/userguide/models-endpoint-availability.html) in the AWS documentation.

Use the latest version of Claude Code with Claude in Amazon Bedrock; run `claude update` to upgrade.

Let Claude Code migrate your code to a newer model

```text
/claude-api migrate this project to the latest Claude Opus model
```

## Feature support

To check a feature that isn’t listed here, find it in [Features overview](https://platform.claude.com/docs/en/build-with-claude/overview) and read the Availability section on its page. That section calls this endpoint Amazon Bedrock.

### Supported feature highlights

* [Messages API](https://platform.claude.com/docs/en/api/messages/create) (`/anthropic/v1/messages`)
* [Prompt caching](https://platform.claude.com/docs/en/build-with-claude/prompt-caching)
* [Thinking](https://platform.claude.com/docs/en/build-with-claude/thinking)
* [Tool use](https://platform.claude.com/docs/en/agents-and-tools/tool-use/overview), including the [Bash tool](https://platform.claude.com/docs/en/agents-and-tools/tool-use/bash-tool), [Browser use tool](https://platform.claude.com/docs/en/agents-and-tools/tool-use/browser-use-tool), [Computer use tool](https://platform.claude.com/docs/en/agents-and-tools/tool-use/computer-use-tool), [Memory tool](https://platform.claude.com/docs/en/agents-and-tools/tool-use/memory-tool), and [Text editor tool](https://platform.claude.com/docs/en/agents-and-tools/tool-use/text-editor-tool)
* [Citations](https://platform.claude.com/docs/en/build-with-claude/citations)
* [Structured outputs](https://platform.claude.com/docs/en/build-with-claude/structured-outputs)
* [Resumable Messages](https://platform.claude.com/docs/en/build-with-claude/resumption), in beta

### Claude Managed Agents

Claude Managed Agents is available on Amazon Bedrock, with its own client and setup. For those and for its permission policy defaults, see [Claude Managed Agents for Amazon Bedrock](https://platform.claude.com/docs/en/managed-agents/amazon-bedrock).

The table under [Regions](https://platform.claude.com/docs/en/build-with-claude/claude-in-amazon-bedrock#regions) covers the Messages API. The same section lists the AWS regions where Claude Managed Agents is available.

### Features not supported

On `bedrock-mantle`, these features are not available:

* Input sources (URL sources for images and documents, Files API)
* Server-side tools (code execution, web search, web fetch, advisor)
* Agent infrastructure ([Agent Skills](https://platform.claude.com/docs/en/agents-and-tools/agent-skills/overview), [MCP connector](https://platform.claude.com/docs/en/agents-and-tools/mcp-connector), programmatic tool calling)
* API endpoints (Message Batches, Models, Admin, Compliance, Usage and Cost)
* Server-side fallback (the [`fallbacks` parameter](https://platform.claude.com/docs/en/build-with-claude/refusals-and-fallback/server-side-fallback); use the [client-side fallback](https://platform.claude.com/docs/en/build-with-claude/refusals-and-fallback/client-side-fallback) pattern instead)

This list doesn’t cover Claude Managed Agents, which has its own endpoint. For what is not available there, see [what differs for Claude Managed Agents on Amazon Bedrock](https://platform.claude.com/docs/en/managed-agents/amazon-bedrock#what-differs-from-the-other-guides).

## Regions

Claude in Amazon Bedrock is available in the following AWS regions. Amazon Bedrock offers two endpoint types:

* **Global:** dynamic routing across all available regions for maximum availability. No pricing premium.
* **Regional:** the endpoint resolves to the single AWS region you specify, for data-residency requirements. Regional endpoints carry a 10 percent pricing premium over global endpoints. To route across multiple regions within a geography, use an [inference profile](https://docs.aws.amazon.com/bedrock/latest/userguide/cross-region-inference.html) (US, EU, JP, or AU). Regions marked **In-region only** in the table support direct single-region routing without an inference profile.

The global endpoint is available for Claude Fable 5.1, Claude Fable 5, Claude Opus 5.5, Claude Opus 5, Claude Opus 4.8, Claude Opus 4.7, Claude Sonnet 5.5, Claude Sonnet 5, Claude Haiku 5.5, and Claude Haiku 4.5.

| AWS region | Location | Endpoint types |
| ----- | ----- | ----- |
| `af-south-1` | Africa (Cape Town) | Global |
| `ap-northeast-1` | Asia Pacific (Tokyo) | Global, JP, In-region only |
| `ap-northeast-2` | Asia Pacific (Seoul) | Global |
| `ap-northeast-3` | Asia Pacific (Osaka) | Global, JP |
| `ap-south-1` | Asia Pacific (Mumbai) | Global |
| `ap-south-2` | Asia Pacific (Hyderabad) | Global |
| `ap-southeast-1` | Asia Pacific (Singapore) | Global |
| `ap-southeast-2` | Asia Pacific (Sydney) | Global, AU |
| `ap-southeast-3` | Asia Pacific (Jakarta) | Global |
| `ap-southeast-4` | Asia Pacific (Melbourne) | Global, AU, In-region only |
| `ca-central-1` | Canada (Central) | Global, US |
| `ca-west-1` | Canada West (Calgary) | Global |
| `eu-central-1` | Europe (Frankfurt) | Global, EU |
| `eu-central-2` | Europe (Zurich) | Global, EU |
| `eu-north-1` | Europe (Stockholm) | Global, EU, In-region only |
| `eu-south-1` | Europe (Milan) | Global, EU |
| `eu-south-2` | Europe (Spain) | Global, EU |
| `eu-west-1` | Europe (Ireland) | Global, EU, In-region only |
| `eu-west-2` | Europe (London) | Global, EU |
| `eu-west-3` | Europe (Paris) | Global, EU |
| `il-central-1` | Israel (Tel Aviv) | Global |
| `me-central-1` | Middle East (UAE) | Global |
| `sa-east-1` | South America (São Paulo) | Global |
| `us-east-1` | US East (N. Virginia) | Global, US, In-region only |
| `us-east-2` | US East (Ohio) | Global, US, In-region only |
| `us-west-1` | US West (N. California) | Global, US |
| `us-west-2` | US West (Oregon) | Global, US, In-region only |

Claude Managed Agents is available in these AWS regions:

* `ap-northeast-1`
* `ap-northeast-2`
* `ap-south-1`
* `ap-southeast-1`
* `ap-southeast-2`
* `ca-central-1`
* `eu-central-1`
* `eu-north-1`
* `eu-west-1`
* `eu-west-2`
* `sa-east-1`
* `us-east-1`
* `us-east-2`
* `us-west-2`

## Quotas

Default quota is 2 million input tokens per minute (TPM). You can request up to 5 million input TPM and 500,000 output TPM without additional Anthropic approval. AWS enforces requests-per-minute (RPM) limits on the Bedrock side; contact AWS Support for RPM adjustments.

## Data retention

Amazon Bedrock governs data handling for Claude in Amazon Bedrock. For details, see [Data protection in Amazon Bedrock](https://docs.aws.amazon.com/bedrock/latest/userguide/data-protection.html).

## Monitoring and logging

Claude in Amazon Bedrock emits logs to both CloudWatch and CloudTrail. Anthropic recommends retaining activity logs on at least a 30-day rolling basis to understand usage patterns and investigate potential issues.

## Support

For support, contact AWS Support or your AWS account team. Include your AWS account ID and the `request-id` from any failed API responses.