---
title: Claude in Microsoft Foundry
url: https://platform.claude.com/docs/en/build-with-claude/claude-in-microsoft-foundry
description: Access Claude models through Microsoft Foundry with Azure-native endpoints and authentication.
---

This guide shows you how to set up Claude in Microsoft Foundry and make API calls to it. You can use one of Anthropic’s client SDKs or direct HTTP requests. When you access Claude in Microsoft Foundry, you pay for Claude usage through the Azure Marketplace. [API model IDs and deployments](https://platform.claude.com/docs/en/build-with-claude/claude-in-microsoft-foundry#api-model-ids-and-deployments) lists the available models. Features such as the [1M-token context window](https://platform.claude.com/docs/en/build-with-claude/context-windows) are also available. You manage costs through your Azure subscription.

Claude is available in Global Standard and US Data Zone Standard deployment types in Foundry resources, billed in Claude Consumption Units through the Azure Marketplace. Visit [Claude in Microsoft Foundry pricing](https://platform.claude.com/docs/en/about-claude/pricing#claude-in-microsoft-foundry-pricing) for details.

## Hosting options

Claude models in Microsoft Foundry are available in two hosting options. You choose the hosting option when you configure the deployment.

|  | Hosted on Azure | Hosted on Anthropic |
| ----- | ----- | ----- |
| Where inference runs | Anthropic-operated service running on Azure infrastructure | Anthropic-operated service running on Anthropic infrastructure |
| Model availability | [Some Opus, Sonnet, and Haiku models](https://platform.claude.com/docs/en/build-with-claude/claude-in-microsoft-foundry#api-model-ids-and-deployments) | [All Claude models available on Microsoft Foundry](https://platform.claude.com/docs/en/build-with-claude/claude-in-microsoft-foundry#api-model-ids-and-deployments) |
| Deployment types | Global Standard, US Data Zone Standard | Global Standard |
| Recommended for | Most workloads | Workloads that need [models hosted only on Anthropic](https://platform.claude.com/docs/en/build-with-claude/claude-in-microsoft-foundry#api-model-ids-and-deployments) or [features available only when hosted on Anthropic](https://platform.claude.com/docs/en/build-with-claude/claude-in-microsoft-foundry#additional-features-not-supported-when-hosted-on-azure) |

For deployments hosted on Azure, Anthropic processes prompts and completions on Azure infrastructure and stores retained content there. Retained content includes content flagged by Anthropic’s safety systems for Anthropic to review. Operational data that contains no prompts or completions is stored on Anthropic’s systems outside Azure. Examples include safety classifier scores, identifiers, and usage and billing data.

<Note>
  Anthropic acts as an independent processor for Microsoft. Customers using Claude through Microsoft Foundry are subject to Anthropic’s [data use terms](https://www.anthropic.com/legal). Anthropic provides its safety and data commitments.
</Note>

If you have data retention or HIPAA requirements, see [Data handling on Claude in Microsoft Foundry](https://platform.claude.com/docs/en/manage-claude/microsoft-foundry-data-handling) before you send data.

## Prerequisites

Before you start, ensure you have:

* An active Azure subscription
* Access to the [Foundry portal](https://ai.azure.com/)
* An Azure role-based access control (RBAC) role, such as **Foundry User** or **Cognitive Services User**, for the Foundry resource that you create in [Provisioning](https://platform.claude.com/docs/en/build-with-claude/claude-in-microsoft-foundry#provisioning)
* Optional: the [Azure CLI](https://learn.microsoft.com/en-us/cli/azure/install-azure-cli) to get [Microsoft Entra ID](https://platform.claude.com/docs/en/build-with-claude/claude-in-microsoft-foundry#microsoft-entra-authentication) tokens with `az account get-access-token`

## Install an SDK

Anthropic’s [client SDKs](https://platform.claude.com/docs/en/cli-sdks-libraries/overview) support Foundry through a platform-specific package or client class. The examples on this page also show requests with cURL and the `ant` CLI. To set up the CLI, see [CLI quickstart](https://platform.claude.com/docs/en/cli-sdks-libraries/cli/quickstart).

<Tabs>
  <Tab title="Python">
    ```bash
    pip install -U "anthropic"

    # For Entra ID authentication, also install the Azure Identity library
    pip install azure-identity
    ```
  </Tab>

  <Tab title="TypeScript">
    ```bash
    npm install @anthropic-ai/foundry-sdk

    # For Entra ID authentication, also install the Azure Identity library
    npm install @azure/identity
    ```
  </Tab>

  <Tab title="C#">
    ```bash
    dotnet add package Anthropic.Foundry
    ```
  </Tab>

  <Tab title="Go">
    ```bash
    go get github.com/anthropics/anthropic-sdk-go/v2/foundry

    # For Entra ID authentication, also install the Azure Identity library
    go get github.com/Azure/azure-sdk-for-go/sdk/azidentity
    ```
  </Tab>

  <Tab title="Java">
    <Tabs>
      <Tab title="Gradle">
        ```kotlin
        implementation("com.anthropic:anthropic-java:3.27.0")
        implementation("com.anthropic:anthropic-java-foundry:3.27.0")
        ```
      </Tab>

      <Tab title="Maven">
        ```xml
        <dependency>
            <groupId>com.anthropic</groupId>
            <artifactId>anthropic-java</artifactId>
            <version>3.27.0</version>
        </dependency>
        <dependency>
            <groupId>com.anthropic</groupId>
            <artifactId>anthropic-java-foundry</artifactId>
            <version>3.27.0</version>
        </dependency>
        ```
      </Tab>
    </Tabs>

    For Entra ID authentication, also add the Azure Identity library (`com.azure:azure-identity`) to your build, at the latest version on [Maven Central](https://central.sonatype.com/artifact/com.azure/azure-identity).
  </Tab>

  <Tab title="PHP">
    ```bash
    composer require "anthropic-ai/sdk" "guzzlehttp/guzzle:^7"
    ```
  </Tab>

  <Tab title="Ruby">
    ```bash
    bundle add anthropic
    ```

    For Entra ID authentication, you pass the client a token provider. The provider in [Microsoft Entra authentication](https://platform.claude.com/docs/en/build-with-claude/claude-in-microsoft-foundry#microsoft-entra-authentication) gets its tokens from the [Azure CLI](https://learn.microsoft.com/en-us/cli/azure/install-azure-cli), so install the Azure CLI to use that provider.
  </Tab>

  <Tab title="Rust">
    ```bash
    cargo add anthropic --features foundry
    cargo add tokio --features macros,rt-multi-thread

    # For Entra ID authentication, also install the Azure Identity library and anyhow
    cargo add anyhow azure_core azure_identity
    ```
  </Tab>
</Tabs>

## Provisioning

Foundry uses a two-level hierarchy: **resources** contain your security and billing configuration, whereas **deployments** are the model instances you call through the API. You’ll first create a Foundry resource, then create one or more Claude deployments within it.

### Provisioning Foundry resources

To provision your resource:

1. Navigate to the [Foundry portal](https://ai.azure.com/).
2. Create or select a Foundry resource in an [Azure region where your model is available](https://learn.microsoft.com/en-us/azure/foundry/foundry-models/how-to/use-foundry-models-claude). You can follow Microsoft’s [instructions for creating a Foundry resource](https://learn.microsoft.com/en-us/azure/ai-services/multi-service-resource?pivots=azportal) or [create a Foundry project](https://learn.microsoft.com/en-us/azure/foundry/how-to/create-projects), which creates a resource for you.
3. Note your resource name, which is `{resource}` in API endpoints such as `https://{resource}.services.ai.azure.com/anthropic/v1/*`.

To restrict network access, you can [add your resource to a private network](https://learn.microsoft.com/en-us/azure/foundry/how-to/configure-private-link) (Azure Virtual Network).

### Creating Foundry deployments

After creating your resource, deploy a Claude model to make it available for API calls.

Before you deploy Claude Opus 5.6, check its [data retention requirement](https://platform.claude.com/docs/en/build-with-claude/claude-in-microsoft-foundry#models-that-require-data-retention). That model is [hosted on Anthropic](https://platform.claude.com/docs/en/build-with-claude/claude-in-microsoft-foundry#hosting-options) only. If you need Azure hosting or a US Data Zone deployment, choose a [model hosted on Azure](https://platform.claude.com/docs/en/build-with-claude/claude-in-microsoft-foundry#api-model-ids-and-deployments).

To deploy a model in the new Foundry portal (the **New Foundry** toggle is on), follow these steps:

1. Sign in to the Foundry portal. From the portal homepage, select **Discover** in the upper-right navigation, then **Models** in the left pane to open the model catalog.

2. Search for and select a Claude model (for example, `claude-opus-5-6`). Each model appears once in the catalog regardless of how many hosting options it supports.

3. On the model card, select **Deploy**, then **Custom settings** to open the deployment settings pane. If you select **Default settings** instead, the deployment is automatically configured as Hosted on Azure for models available in both hosting options.

4. On your first Claude deployment, review the Azure Marketplace terms, select an industry, and select **Agree and Proceed** to accept the terms and subscribe to the Azure Marketplace offer.

5. Configure the deployment:

   * **Deployment name:** Defaults to the model ID, but you can customize it (for example, `my-claude-deployment`). The deployment name cannot be changed after creation.
   * **Model version:** This setting determines the [hosting option](https://platform.claude.com/docs/en/build-with-claude/claude-in-microsoft-foundry#hosting-options). Expand **Model version settings**, open the **Model version** dropdown menu, and select the version labeled with the hosting option that you want.
   * **Region scope:** Select **Global**, or **Data Zone** if the deployment is hosted on Azure. **Data Zone** creates a US Data Zone Standard deployment, which keeps inference within the United States. For pricing, see [Inference geography](https://platform.claude.com/docs/en/about-claude/pricing#foundry-inference-geography).

6. Select **Deploy** and wait for provisioning to complete.

7. Once deployed, select **Build** in the upper-right navigation, then **Models** in the left pane, and open your deployment. The **Details** tab shows the **Target URI** (your endpoint URL) and **Key** (your API key).

If the **New Foundry** toggle is off, you are in the classic portal layout. There, open **Model catalog** in the left pane to find and deploy a model, and open **Models + endpoints** (under **My assets**) to view your deployments and their endpoint details.

<Note>
  The deployment name you choose becomes the value you pass in the `model` parameter of your API requests. You can create multiple deployments of the same model with different names to manage separate configurations or rate limits.
</Note>

## Authentication

Claude in Microsoft Foundry supports two authentication methods: API keys and Entra ID tokens. Both methods use endpoints in the format `https://{resource}.services.ai.azure.com/anthropic/v1/*`. For [Claude Mythos models](https://platform.claude.com/docs/en/build-with-claude/claude-in-microsoft-foundry#api-model-ids-and-deployments), use [Entra ID tokens](https://platform.claude.com/docs/en/build-with-claude/claude-in-microsoft-foundry#microsoft-entra-authentication).

### API key authentication

After provisioning your Foundry Claude resource, you can obtain an API key from the Foundry portal:

1. In the Foundry portal, select **Build** in the upper-right navigation, then **Models** in the left pane.
2. Open your Claude deployment and select the **Details** tab.
3. Copy the **Key** value (and note the **Target URI** for your endpoint).
4. Use either the `api-key` or `x-api-key` header in your requests, or provide it to the SDK.

The SDK’s Foundry client requires an API key and either a resource name or base URL, and automatically reads them from the following environment variables if they are defined:

* `ANTHROPIC_FOUNDRY_API_KEY` - Your API key
* `ANTHROPIC_FOUNDRY_RESOURCE` - Your resource name (for example, `example-resource`)
* `ANTHROPIC_FOUNDRY_BASE_URL` - Alternative to resource name in every SDK except C#: the full base URL (for example, `https://example-resource.services.ai.azure.com/anthropic/`)

<Note>
  The `resource` and `base_url` parameters are mutually exclusive. Provide either the resource name (which the SDK uses to construct the URL as `https://{resource}.services.ai.azure.com/anthropic/`) or the full base URL directly.
</Note>

The following example authenticates with an API key. Replace any `{resource}` or `example-resource` with your resource name. If you chose a custom deployment name, use it in place of the model ID.

<CodeGroup>
  ```bash cURL
  curl https://{resource}.services.ai.azure.com/anthropic/v1/messages \
    -H "content-type: application/json" \
    -H "api-key: YOUR_AZURE_API_KEY" \
    -H "anthropic-version: 2026-10-21" \
    -d '{
      "model": "claude-opus-5-6",
      "max_tokens": 1024,
      "messages": [
        {"role": "user", "content": "Hello!"}
      ]
    }'
  ```

  ```bash CLI
  # ant reads ANTHROPIC_API_KEY
  export ANTHROPIC_API_KEY="YOUR_AZURE_API_KEY"

  ant messages create \
    --base-url https://example-resource.services.ai.azure.com/anthropic \
    --model claude-opus-5-6 \
    --max-tokens 1024 \
    --message '{role: user, content: "Hello!"}'
  ```

  ```python Python
  import os
  from anthropic import AnthropicFoundry

  client = AnthropicFoundry(
      api_key=os.environ.get("ANTHROPIC_FOUNDRY_API_KEY"),
      resource="example-resource",  # your resource name
  )

  message = client.messages.create(
      model="claude-opus-5-6",
      max_tokens=1024,
      messages=[{"role": "user", "content": "Hello!"}],
  )
  print(message.content)
  ```

  ```typescript TypeScript
  import AnthropicFoundry from "@anthropic-ai/foundry-sdk";

  const client = new AnthropicFoundry({
    apiKey: process.env.ANTHROPIC_FOUNDRY_API_KEY,
    resource: "example-resource" // your resource name
  });

  const message = await client.messages.create({
    model: "claude-opus-5-6",
    max_tokens: 1024,
    messages: [{ role: "user", content: "Hello!" }]
  });
  console.log(message.content);
  ```

  ```csharp C#
  using Anthropic.Foundry;
  using Anthropic.Models.Messages;

  // The C# client always builds the base URL from the resource name.
  // It does not read ANTHROPIC_FOUNDRY_BASE_URL.
  var client = new AnthropicFoundryClient(
      new AnthropicFoundryApiKeyCredentials(
          Environment.GetEnvironmentVariable("ANTHROPIC_FOUNDRY_API_KEY")!,
          "example-resource"
      )
  );

  var response = await client.Messages.Create(new MessageCreateParams
  {
      Model = "claude-opus-5-6",
      MaxTokens = 1024,
      Messages = [new UserMessageParam { Content = "Hello!" }],
  });

  Console.WriteLine(
      string.Join("", response.Content
          .Select(block => block.Value)
          .OfType<TextBlock>()
          .Select(textBlock => textBlock.Text)));
  ```

  ```go Go
  package main

  import (
  	"context"
  	"fmt"
  	"os"

  	"github.com/anthropics/anthropic-sdk-go/v2"
  	"github.com/anthropics/anthropic-sdk-go/v2/foundry"
  )

  func main() {
  	client, err := foundry.NewClient(foundry.ClientConfig{
  		APIKey:   os.Getenv("ANTHROPIC_FOUNDRY_API_KEY"),
  		Resource: "example-resource", // your resource name
  	})
  	if err != nil {
  		panic(err)
  	}

  	message, err := client.Messages.New(context.Background(), anthropic.MessageNewParams{
  		Model:     "claude-opus-5-6",
  		MaxTokens: 1024,
  		Messages: []anthropic.MessageParam{
  			anthropic.NewUserMessage(anthropic.NewTextBlock("Hello!")),
  		},
  	})
  	if err != nil {
  		panic(err)
  	}
  	fmt.Println(message.Content)
  }
  ```

  ```java Java
  import com.anthropic.client.AnthropicClient;
  import com.anthropic.client.okhttp.AnthropicOkHttpClient;
  import com.anthropic.foundry.backends.FoundryBackend;
  import com.anthropic.models.messages.MessageCreateParams;

  void main() {
      // Requires env vars: ANTHROPIC_FOUNDRY_API_KEY, ANTHROPIC_FOUNDRY_RESOURCE
      AnthropicClient client = AnthropicOkHttpClient.builder()
          .backend(FoundryBackend.fromEnv())
          .build();

      MessageCreateParams params = MessageCreateParams.builder()
          .model("claude-opus-5-6")
          .maxTokens(1024)
          .addUserMessage("Hello!")
          .build();

      client.messages().create(params).content().stream()
          .flatMap(block -> block.text().stream())
          .forEach(textBlock -> IO.println(textBlock.text()));
  }
  ```

  ```php PHP
  use Anthropic\Foundry;

  $client = Foundry\Client::withCredentials(
      apiKey: getenv('ANTHROPIC_FOUNDRY_API_KEY'),
      baseUrl: 'https://example-resource.services.ai.azure.com/anthropic',
  );

  $message = $client->messages->create(
      maxTokens: 1024,
      messages: [
          ['role' => 'user', 'content' => 'Hello!']
      ],
      model: 'claude-opus-5-6',
  );
  echo array_find($message->content, fn ($block) => $block->type === 'text')->text;
  ```

  ```ruby Ruby
  require "anthropic"

  client = Anthropic::FoundryClient.new(
    api_key: ENV.fetch("ANTHROPIC_FOUNDRY_API_KEY"),
    resource: "example-resource" # your resource name
  )

  message = client.messages.create(
    model: "claude-opus-5-6",
    max_tokens: 1024,
    messages: [{role: "user", content: "Hello!"}]
  )

  message.content.grep(Anthropic::Models::TextBlock).each { |block| puts block.text }
  ```

  ```rust Rust
  use anthropic::{
      platforms::foundry,
      types::messages::{MessageCreateParams, MessageParam},
  };

  // Reads the API key from ANTHROPIC_FOUNDRY_API_KEY
  let client = foundry::ClientBuilder::from_env()
      .resource("example-resource") // your resource name
      .build()?;

  let question = MessageParam::user("Hello!");
  let params = MessageCreateParams::new("claude-opus-5-6", [question], 1024);
  let message = client.messages().create(params).await?;
  println!("{}", message.text());
  ```
</CodeGroup>

<Warning>
  Keep your API keys secure. Never commit them to version control or share them publicly. Anyone with access to your API key can make requests to Claude through your Foundry resource.
</Warning>

### Microsoft Entra authentication

Entra ID authentication lets you manage access with Azure RBAC and integrate with your organization’s identity management. To use Entra ID tokens:

1. Enable [Microsoft Entra ID authentication](https://learn.microsoft.com/en-us/azure/ai-foundry/model-inference/how-to/configure-entra-id) for your Foundry resource.
2. Obtain an access token from Entra ID.
3. Use the token in the `Authorization: Bearer {TOKEN}` header.

The following example authenticates with an Entra ID token. Replace any `{resource}` or `example-resource` with your resource name. If you chose a custom deployment name, use it in place of the model ID.

<CodeGroup>
  ```bash cURL
  # Make a request with a Microsoft Entra ID token. Replace {resource} with your resource name
  curl https://{resource}.services.ai.azure.com/anthropic/v1/messages \
    -H "content-type: application/json" \
    -H "Authorization: Bearer $(az account get-access-token --resource https://ai.azure.com --query accessToken -o tsv)" \
    -H "anthropic-version: 2026-10-21" \
    -d '{
      "model": "claude-opus-5-6",
      "max_tokens": 1024,
      "messages": [
        {"role": "user", "content": "Hello!"}
      ]
    }'
  ```

  ```bash CLI
  # Make a request with a Microsoft Entra ID token. Replace {resource} with your resource name
  # env -u unsets ANTHROPIC_API_KEY, which the CLI would send instead of the token
  env -u ANTHROPIC_API_KEY \
    ANTHROPIC_AUTH_TOKEN="$(az account get-access-token --resource https://ai.azure.com --query accessToken -o tsv)" \
    ant messages create \
      --base-url https://{resource}.services.ai.azure.com/anthropic \
      --model claude-opus-5-6 \
      --max-tokens 1024 \
      --message '{role: user, content: "Hello!"}'
  ```

  ```python Python
  from anthropic import AnthropicFoundry
  from azure.identity import DefaultAzureCredential, get_bearer_token_provider

  # Get Microsoft Entra ID token using token provider pattern
  token_provider = get_bearer_token_provider(
      DefaultAzureCredential(), "https://ai.azure.com/.default"
  )

  # Create client with Entra ID authentication
  client = AnthropicFoundry(
      resource="example-resource",  # your resource name
      azure_ad_token_provider=token_provider,  # Use token provider for Entra ID auth
  )

  # Make request
  message = client.messages.create(
      model="claude-opus-5-6",
      max_tokens=1024,
      messages=[{"role": "user", "content": "Hello!"}],
  )
  print(message.content)
  ```

  ```typescript TypeScript
  import AnthropicFoundry from "@anthropic-ai/foundry-sdk";
  import { DefaultAzureCredential, getBearerTokenProvider } from "@azure/identity";

  // Get Entra ID token using token provider pattern
  const credential = new DefaultAzureCredential();
  const tokenProvider = getBearerTokenProvider(credential, "https://ai.azure.com/.default");

  // Create client with Entra ID authentication
  const client = new AnthropicFoundry({
    resource: "example-resource", // your resource name
    azureADTokenProvider: tokenProvider // Use token provider for Entra ID auth
  });

  // Make request
  const message = await client.messages.create({
    model: "claude-opus-5-6",
    max_tokens: 1024,
    messages: [{ role: "user", content: "Hello!" }]
  });
  console.log(message.content);
  ```

  ```csharp C#
  using Anthropic.Foundry;
  using Anthropic.Models.Messages;
  using Azure.Identity;

  var client = new AnthropicFoundryClient(
      new AnthropicFoundryIdentityTokenCredentials(
          new DefaultAzureCredential(),
          "example-resource"
      )
  );

  var response = await client.Messages.Create(new MessageCreateParams
  {
      Model = "claude-opus-5-6",
      MaxTokens = 1024,
      Messages = [new UserMessageParam { Content = "Hello!" }],
  });

  Console.WriteLine(
      string.Join("", response.Content
          .Select(block => block.Value)
          .OfType<TextBlock>()
          .Select(textBlock => textBlock.Text)));
  ```

  ```go Go
  package main

  import (
  	"context"
  	"fmt"

  	"github.com/Azure/azure-sdk-for-go/sdk/azcore/policy"
  	"github.com/Azure/azure-sdk-for-go/sdk/azidentity"
  	"github.com/anthropics/anthropic-sdk-go/v2"
  	"github.com/anthropics/anthropic-sdk-go/v2/foundry"
  )

  func main() {
  	credential, err := azidentity.NewDefaultAzureCredential(nil)
  	if err != nil {
  		panic(err)
  	}

  	tokenProvider := func(ctx context.Context) (string, error) {
  		token, err := credential.GetToken(ctx, policy.TokenRequestOptions{
  			Scopes: []string{foundry.EntraIDScope},
  		})
  		return token.Token, err
  	}

  	client, err := foundry.NewClient(foundry.ClientConfig{
  		Resource:             "example-resource", // your resource name
  		AzureADTokenProvider: tokenProvider,
  	})
  	if err != nil {
  		panic(err)
  	}

  	message, err := client.Messages.New(context.Background(), anthropic.MessageNewParams{
  		Model:     "claude-opus-5-6",
  		MaxTokens: 1024,
  		Messages: []anthropic.MessageParam{
  			anthropic.NewUserMessage(anthropic.NewTextBlock("Hello!")),
  		},
  	})
  	if err != nil {
  		panic(err)
  	}
  	fmt.Println(message.Content)
  }
  ```

  ```java Java
  import com.anthropic.client.AnthropicClient;
  import com.anthropic.client.okhttp.AnthropicOkHttpClient;
  import com.anthropic.foundry.backends.FoundryBackend;
  import com.anthropic.models.messages.MessageCreateParams;
  import com.azure.identity.AuthenticationUtil;
  import com.azure.identity.DefaultAzureCredentialBuilder;
  import java.util.function.Supplier;

  void main() {
      Supplier<String> bearerTokenSupplier = AuthenticationUtil.getBearerTokenSupplier(
          new DefaultAzureCredentialBuilder().build(),
          "https://ai.azure.com/.default"
      );

      AnthropicClient client = AnthropicOkHttpClient.builder()
          .backend(FoundryBackend.builder()
              .bearerTokenSupplier(bearerTokenSupplier)
              .resource("example-resource")
              .build())
          .build();

      MessageCreateParams params = MessageCreateParams.builder()
          .model("claude-opus-5-6")
          .maxTokens(1024)
          .addUserMessage("Hello!")
          .build();

      client.messages().create(params).content().stream()
          .flatMap(block -> block.text().stream())
          .forEach(textBlock -> IO.println(textBlock.text()));
  }
  ```

  ```php PHP
  use Anthropic\Foundry;

  // Obtain an Entra ID access token, for example using the Azure CLI:
  //   az account get-access-token --resource https://ai.azure.com \
  //     --query accessToken -o tsv
  $token = getenv('AZURE_ACCESS_TOKEN');

  $client = Foundry\Client::withCredentials(
      authToken: $token,
      baseUrl: 'https://example-resource.services.ai.azure.com/anthropic',
  );

  $message = $client->messages->create(
      maxTokens: 1024,
      messages: [
          ['role' => 'user', 'content' => 'Hello!']
      ],
      model: 'claude-opus-5-6',
  );
  echo array_find($message->content, fn ($block) => $block->type === 'text')->text;
  ```

  ```ruby Ruby
  require "anthropic"

  # Get a Microsoft Entra ID token from the Azure CLI. The client calls this
  # lambda for every request and retry, so in production, cache the token
  # until it is close to expiry.
  token_provider = lambda do
    `az account get-access-token --resource https://ai.azure.com --query accessToken -o tsv`
  end

  client = Anthropic::FoundryClient.new(
    resource: "example-resource", # your resource name
    azure_ad_token_provider: token_provider
  )

  message = client.messages.create(
    model: "claude-opus-5-6",
    max_tokens: 1024,
    messages: [{role: "user", content: "Hello!"}]
  )

  message.content.grep(Anthropic::Models::TextBlock).each { |block| puts block.text }
  ```

  ```rust Rust
  #[tokio::main]
  async fn main() -> anyhow::Result<()> {
      use anthropic::{
          platforms::foundry::{self, Auth, ENTRA_ID_SCOPE},
          types::messages::{MessageCreateParams, MessageParam},
      };
      use azure_core::credentials::TokenCredential;
      use azure_identity::DeveloperToolsCredential;

      // Get a Microsoft Entra ID token from the Azure CLI. The client calls this
      // provider for every request and retry, so in production, use a credential
      // that caches tokens, such as ManagedIdentityCredential.
      let credential = DeveloperToolsCredential::new(None)?;
      let token_provider = Auth::token_provider(|| async move {
          let result = credential.get_token(&[ENTRA_ID_SCOPE], None).await;
          result.map(|access| access.token.secret().to_owned())
      });

      let client = foundry::Client::builder()
          .resource("example-resource") // your resource name
          .auth(token_provider)
          .build()?;

      let question = MessageParam::user("Hello!");
      let params = MessageCreateParams::new("claude-opus-5-6", [question], 1024);
      let message = client.messages().create(params).await?;
      println!("{}", message.text());
      Ok(())
  }
  ```
</CodeGroup>

## Correlation request IDs

Foundry includes request identifiers in HTTP response headers for debugging and tracing. When contacting support, provide both the `request-id` and `apim-request-id` (Azure API Management) values to help teams quickly locate and investigate your request across both Anthropic and Azure systems.

## Feature support

Claude in Microsoft Foundry supports most Claude features. [Features overview](https://platform.claude.com/docs/en/build-with-claude/overview) lists Claude’s features, and the **Availability** section of a feature’s page shows whether Foundry supports it and with which hosting option.

### Context window

On Microsoft Foundry, all [available models](https://platform.claude.com/docs/en/build-with-claude/claude-in-microsoft-foundry#api-model-ids-and-deployments) have a [1M-token context window](https://platform.claude.com/docs/en/build-with-claude/context-windows) except the models in the following list. These models have a 200k-token context window:

* Claude Opus 4.5 (deprecated)
* Claude Haiku 4.5

### Claude features not supported for Claude in Microsoft Foundry

* Admin API
* Advisor tool
* Claude Managed Agents
* Compliance API
* Models API
* Message Batches API
* Server-side fallback (the [`fallbacks` parameter](https://platform.claude.com/docs/en/build-with-claude/refusals-and-fallback/server-side-fallback); use the [client-side fallback](https://platform.claude.com/docs/en/build-with-claude/refusals-and-fallback/client-side-fallback) pattern instead)
* [Signing in with Claude](https://platform.claude.com/docs/en/manage-claude/oauth-apps/sign-in-with-claude) (create your app in an organization on the first-party Claude API instead)
* User profile endpoints (`/v1/user_profiles`; [create profiles on the Claude API](https://platform.claude.com/docs/en/manage-claude/user-profiles#before-you-begin) instead)

### Additional features not supported when hosted on Azure

The following features are available for deployments hosted on Anthropic but are not supported for deployments hosted on Azure:

* [Code execution](https://platform.claude.com/docs/en/agents-and-tools/tool-use/code-execution-tool)
* [Web search](https://platform.claude.com/docs/en/agents-and-tools/tool-use/web-search-tool) and [web fetch](https://platform.claude.com/docs/en/agents-and-tools/tool-use/web-fetch-tool) tool versions later than `web_search_20250305` and `web_fetch_20250910`. Deployments hosted on Azure support only these basic versions, so dynamic filtering, response inclusion, and cache bypass are not available.
* [Agent Skills](https://platform.claude.com/docs/en/agents-and-tools/agent-skills/overview)
* [Programmatic tool calling](https://platform.claude.com/docs/en/agents-and-tools/tool-use/programmatic-tool-calling)
* [Files API](https://platform.claude.com/docs/en/build-with-claude/files)

Requests that use these features against a deployment hosted on Azure return a `400 Bad Request` error by design. Claude Code detects deployments hosted on Azure and automatically adapts its feature set.

Deployments hosted on Azure also replace [images from MCP tools](https://platform.claude.com/docs/en/agents-and-tools/mcp-connector#mcp-tool-images) with text, without an error.

## Legacy zero data retention and HIPAA readiness

You can request two data handling arrangements:

* **[Legacy zero data retention (Legacy ZDR)](https://platform.claude.com/docs/en/manage-claude/microsoft-foundry-data-handling#legacy-zero-data-retention):** Available to eligible customers, on request and subject to Anthropic’s approval.
* **[HIPAA readiness](https://platform.claude.com/docs/en/manage-claude/microsoft-foundry-data-handling#hipaa-readiness):** Use this arrangement if your organization handles protected health information (PHI). Claude in Microsoft Foundry is an eligible service if you meet the requirements.

For the requirements and whom to ask, see [Data handling on Claude in Microsoft Foundry](https://platform.claude.com/docs/en/manage-claude/microsoft-foundry-data-handling).

### Models that require data retention

[Covered Models](https://platform.claude.com/docs/en/manage-claude/api-and-data-retention#model-specific-data-retention-requirements), including Claude Opus 5.6, require 30-day data retention unless you qualify to use them with zero data retention. If you need zero data retention, ask your account team whether you qualify.

To use these models from an Azure subscription that has Legacy ZDR, see [Legacy zero data retention on Foundry](https://platform.claude.com/docs/en/manage-claude/microsoft-foundry-data-handling#legacy-zero-data-retention).

## API responses

API responses from Claude in Microsoft Foundry follow the standard [Claude API response format](https://platform.claude.com/docs/en/api/messages/create), including the `usage` object.

For details on response headers specific to Foundry, see [Correlation request IDs](https://platform.claude.com/docs/en/build-with-claude/claude-in-microsoft-foundry#correlation-request-ids).

## API model IDs and deployments

The following Claude models are available through Foundry:

| Model | Default deployment name | Hosted on Azure | Hosted on Anthropic |
| :---- | :---- | :---: | :---: |
| Claude Fable 5.2 | `claude-fable-5-2` |  | ✓ |
| Claude Mythos 5.2 ([limited availability](https://support.claude.com/articles/14604842)) | `claude-mythos-5-2` |  | ✓ |
| Claude Fable 5.1 | `claude-fable-5-1` |  | ✓ |
| Claude Mythos 5.1 ([limited availability](https://support.claude.com/articles/14604842)) | `claude-mythos-5-1` |  | ✓ |
| Claude Fable 5 | `claude-fable-5` |  | ✓ |
| Claude Mythos 5 ([limited availability](https://support.claude.com/articles/14604842)) | `claude-mythos-5` |  | ✓ |
| Claude Opus 5.6 | `claude-opus-5-6` |  | ✓ |
| Claude Opus 5.5 | `claude-opus-5-5` | ✓ | ✓ |
| Claude Opus 5 | `claude-opus-5` | ✓ | ✓ |
| Claude Opus 4.8 | `claude-opus-4-8` | ✓ | ✓ |
| Claude Opus 4.7 | `claude-opus-4-7` |  | ✓ |
| Claude Opus 4.6 | `claude-opus-4-6` |  | ✓ |
| Claude Opus 4.5 ([deprecated](https://platform.claude.com/docs/en/about-claude/model-deprecations)) | `claude-opus-4-5` |  | ✓ |
| Claude Sonnet 5.6 | `claude-sonnet-5-6` | ✓ | ✓ |
| Claude Sonnet 5.5 | `claude-sonnet-5-5` | ✓ | ✓ |
| Claude Sonnet 5 | `claude-sonnet-5` | ✓ | ✓ |
| Claude Sonnet 4.6 | `claude-sonnet-4-6` |  | ✓ |
| Claude Haiku 5.5 | `claude-haiku-5-5` | ✓ | ✓ |
| Claude Haiku 4.5 | `claude-haiku-4-5` | ✓ | ✓ |

[Model deprecations](https://platform.claude.com/docs/en/about-claude/model-deprecations) defines lifecycle terms such as Deprecated and Retired. Its dates apply to Microsoft Foundry. Where Foundry has its own date for a model, [Deprecation history](https://platform.claude.com/docs/en/about-claude/model-deprecations#deprecation-history) gives that date.

By default, deployment names match the model IDs shown in the preceding table. However, you can create custom deployments with different names in the Foundry portal to manage different configurations, versions, or rate limits. Use the deployment name (not necessarily the model ID) in your API requests.

<Info>
  [Claude Mythos Preview](https://anthropic.com/glasswing) is a research preview available to invited customers on Microsoft Foundry.
</Info>

Let Claude Code migrate your code to a newer model

```text
/claude-api migrate this project to the latest Claude Opus model
```

## Billing

Claude in Microsoft Foundry bills through the [Azure Marketplace](https://azuremarketplace.microsoft.com/). Usage is denominated in Claude Consumption Units (CCUs), metered hourly, and invoiced monthly in arrears on your Azure bill. CCUs are not prepaid credits. There is no CCU balance or commitment.

For the CCU price, conversion mechanics, and per-model token rates, see [Claude in Microsoft Foundry pricing](https://platform.claude.com/docs/en/about-claude/pricing#claude-in-microsoft-foundry-pricing).

## Migrating between hosting options

To move an existing deployment from one hosting option to the other:

1. Create a new deployment of the model’s other hosting version (Hosted on Azure or Hosted on Anthropic). This can be in the same Foundry resource, or a new one.
2. Update your application to pass the new deployment name in the `model` parameter.
3. Delete the old deployment once traffic has moved.

If the new deployment is in the same Foundry resource, your endpoint URL and authentication are unchanged. If you created a new resource, update your application’s endpoint and credentials to point to it.

## Monitoring and logging

Azure provides monitoring and logging for your Claude usage through standard Azure patterns:

* **Azure Monitor:** Track API usage, latency, and error rates
* **Azure Log Analytics:** Query and analyze request/response logs
* **Cost Management:** Monitor and forecast costs associated with Claude usage

Anthropic recommends logging your activity on at least a 30-day rolling basis to understand usage patterns and investigate any potential issues.

<Note>
  Azure’s logging services are configured within your Azure subscription. Enabling logging does not provide Microsoft or Anthropic access to your content beyond what’s necessary for billing and service operation.
</Note>

## Troubleshooting

### Authentication errors

**Error:** `401 Unauthorized` or `Invalid API key`

* **Solution:** Verify your API key is correct. You can find it in the Foundry portal on your deployment’s **Details** tab (under **Build** > **Models**).
* **Solution:** If using Microsoft Entra ID, ensure your access token is valid and hasn’t expired. Tokens typically expire after 1 hour.

**Error:** `403 Forbidden`

**Cause:** Your Azure account might lack the necessary permissions.

* **Solution:** Ensure you have the appropriate Azure RBAC role assigned (for example, **Foundry User** or **Cognitive Services User**).

### Rate limiting

**Error:** `429 Too Many Requests`

* **Solution:** You’ve exceeded your rate limit. Implement exponential backoff and retry logic in your application.
* **Solution:** Consider requesting rate limit increases through the Azure portal or Azure support.

#### Rate limit headers

Foundry does not include Anthropic’s standard rate limit headers (`anthropic-ratelimit-tokens-limit`, `anthropic-ratelimit-tokens-remaining`, `anthropic-ratelimit-tokens-reset`, `anthropic-ratelimit-input-tokens-limit`, `anthropic-ratelimit-input-tokens-remaining`, `anthropic-ratelimit-input-tokens-reset`, `anthropic-ratelimit-output-tokens-limit`, `anthropic-ratelimit-output-tokens-remaining`, and `anthropic-ratelimit-output-tokens-reset`) in responses. Manage rate limiting through Azure’s monitoring tools instead.

### Model and deployment errors

**Error:** `Model not found` or `Deployment not found`

* **Solution:** Check that you’ve [deployed the model](https://platform.claude.com/docs/en/build-with-claude/claude-in-microsoft-foundry#creating-foundry-deployments) and that `model` (csharp, go: `Model`) is your deployment name. The default name is the model ID (for example, `claude-opus-5-6`).
* **Solution:** Check that the model or deployment is available in your Azure region.

**Error:** `Invalid model parameter`

* **Solution:** Set `model` (csharp, go: `Model`) to your deployment name. In the Foundry portal, check that the deployment exists and is configured correctly.

## Next steps

<CardGroup cols={2}>
  <Card title="Features overview" icon="stack" href="https://platform.claude.com/docs/en/build-with-claude/overview">
    Explore Claude’s advanced features and capabilities.
  </Card>

  <Card title="Pricing" icon="chart" href="https://platform.claude.com/docs/en/about-claude/pricing#claude-in-microsoft-foundry-pricing">
    Learn about Anthropic’s pricing structure for models and features.
  </Card>

  <Card title="Model deprecations" icon="arrow-clockwise" href="https://platform.claude.com/docs/en/about-claude/model-deprecations">
    As safer and more capable models launch, Anthropic regularly retires older ones. See all API deprecations, along with recommended replacements.
  </Card>
</CardGroup>

## Additional resources

<CardGroup cols={2}>
  <Card title="Foundry model catalog" icon="grid" href="https://ai.azure.com/catalog/publishers/anthropic">
    Browse Anthropic models in the Foundry catalog.
  </Card>

  <Card title="Microsoft Foundry pricing" icon="calculator" href="https://azure.microsoft.com/en-us/pricing/details/ai-foundry/#pricing">
    View Microsoft’s pricing details for Microsoft Foundry.
  </Card>

  <Card title="Model pricing" icon="table" href="https://platform.claude.com/docs/en/about-claude/pricing#model-pricing">
    View Anthropic’s per-model pricing details.
  </Card>

  <Card title="Azure portal" icon="cloud" href="https://portal.azure.com/">
    Manage your Azure resources.
  </Card>
</CardGroup>