---
title: Claude on Amazon Bedrock (bedrock-runtime)
url: https://platform.claude.com/docs/en/build-with-claude/claude-on-amazon-bedrock-legacy
description: Use Claude models on Amazon Bedrock's bedrock-runtime endpoint, through the InvokeModel and Converse APIs.
---

This page covers Amazon Bedrock’s `bedrock-runtime` endpoint: the `InvokeModel` and `Converse` APIs, with AWS event-stream encoding. For models available on the `bedrock-mantle` endpoint, see [Claude in Amazon Bedrock](https://platform.claude.com/docs/en/build-with-claude/claude-in-amazon-bedrock), which uses the Messages API at `/anthropic/v1/messages` with SSE streaming. For an Anthropic-operated alternative with AWS Marketplace billing and typically same-day feature access, see [Claude Platform on AWS](https://platform.claude.com/docs/en/build-with-claude/claude-platform-on-aws). Existing Bedrock users can follow the [migration guide](https://platform.claude.com/docs/en/build-with-claude/claude-platform-on-aws#migrating-from-amazon-bedrock).

<Warning>
  The latest version of the SDK sends API version `2026-10-21` by default, including through Amazon Bedrock. The models numbered 4.6 or lower in the model table on this page don’t support `2026-10-21` on Bedrock, and requests to them that send it can return a 400 error. If you call them through the SDK, keep the SDK on the version you use today, and pin that version where you install it so a later install doesn’t upgrade it. If you call `InvokeModel` through an AWS SDK such as Boto3, you set `anthropic_version` in the request body yourself. The Anthropic SDK’s new default doesn’t apply to those requests.

  To install an SDK for these models, use the commands in [Install an SDK for accessing Bedrock](https://platform.claude.com/docs/en/build-with-claude/claude-on-amazon-bedrock-legacy#install-an-sdk-for-accessing-bedrock), which install the last major version before API version `2026-10-21`.
</Warning>

Calling Claude through Bedrock slightly differs from how you would call Claude on the Claude API directly. This guide walks you through completing an API call to Claude on Bedrock using one of Anthropic’s [client SDKs](https://platform.claude.com/docs/en/cli-sdks-libraries/overview).

Note that this guide assumes you have already signed up for an [AWS account](https://portal.aws.amazon.com/billing/signup) and configured programmatic access.

## Install and configure the AWS CLI

1. [Install a version of the AWS CLI](https://docs.aws.amazon.com/cli/latest/userguide/cli-chap-welcome.html) at or newer than version `2.13.23`.
2. Configure your AWS credentials using the AWS configure command (see [Configure the AWS CLI](https://docs.aws.amazon.com/cli/latest/userguide/cli-chap-configure.html)) or find your credentials by navigating to **Command line or programmatic access** within your AWS dashboard and following the directions in the modal window.
3. Verify that your credentials are working:

```bash AWS CLI
aws sts get-caller-identity
```

## Install an SDK for accessing Bedrock

Anthropic’s [client SDKs](https://platform.claude.com/docs/en/cli-sdks-libraries/overview) support Bedrock. You can also use an AWS SDK such as `boto3` directly.

<Tabs>
  <Tab title="Python">
    ```bash
    pip install -U "anthropic[bedrock]<2"
    ```
  </Tab>

  <Tab title="TypeScript">
    ```bash
    npm install @anthropic-ai/bedrock-sdk@0
    ```

    The example in [List available models](https://platform.claude.com/docs/en/build-with-claude/claude-on-amazon-bedrock-legacy#list-available-models) also needs AWS’s Bedrock client. Install it with `npm install @aws-sdk/client-bedrock`.
  </Tab>

  <Tab title="C#">
    ```bash
    dotnet add package Anthropic.Bedrock --version 0.14.1
    ```

    If your project also references the `Anthropic` package, keep it below version 13.

    Set the `AWS_REGION` environment variable, because this version can’t use the region from your AWS configuration file.

    The example in [List available models](https://platform.claude.com/docs/en/build-with-claude/claude-on-amazon-bedrock-legacy#list-available-models) also needs AWS’s Bedrock client. Install it with `dotnet add package AWSSDK.Bedrock`.
  </Tab>

  <Tab title="Go">
    ```bash
    go get github.com/anthropics/anthropic-sdk-go/bedrock
    ```

    The example in [List available models](https://platform.claude.com/docs/en/build-with-claude/claude-on-amazon-bedrock-legacy#list-available-models) also needs AWS’s Bedrock client. Install it with `go get github.com/aws/aws-sdk-go-v2/service/bedrock`.
  </Tab>

  <Tab title="Java">
    <CodeGroup exclude="shell, python, typescript, csharp, go, php, ruby">
      ```groovy Gradle
      implementation("com.anthropic:anthropic-java:2.+")
      implementation("com.anthropic:anthropic-java-bedrock:2.+")
      ```

      ```xml Maven
      <dependency>
          <groupId>com.anthropic</groupId>
          <artifactId>anthropic-java</artifactId>
          <version>[2.0.0,3.0.0)</version>
      </dependency>
      <dependency>
          <groupId>com.anthropic</groupId>
          <artifactId>anthropic-java-bedrock</artifactId>
          <version>[2.0.0,3.0.0)</version>
      </dependency>
      ```

      ```java Java
      import com.anthropic.client.AnthropicClient;
      import com.anthropic.client.okhttp.AnthropicOkHttpClient;
      import com.anthropic.bedrock.backends.BedrockBackend;
      import com.anthropic.models.messages.MessageCreateParams;
      import com.anthropic.models.messages.Message;

      void main() {
          AnthropicClient client = AnthropicOkHttpClient.builder()
              .backend(BedrockBackend.fromEnv())
              .build();

          MessageCreateParams params = MessageCreateParams.builder()
              .model("global.anthropic.claude-opus-4-6-v1")
              .maxTokens(1024L)
              .addUserMessage("What is the capital of France?")
              .build();

          Message response = client.messages().create(params);
          response.content().stream()
              .flatMap(block -> block.text().stream())
              .forEach(textBlock -> IO.println(textBlock.text()));
      }
      ```
    </CodeGroup>

    The example in [List available models](https://platform.claude.com/docs/en/build-with-claude/claude-on-amazon-bedrock-legacy#list-available-models) also needs AWS’s Bedrock client. Add `software.amazon.awssdk:bedrock` to your build.
  </Tab>

  <Tab title="PHP">
    ```bash
    composer require "anthropic-ai/sdk:<1.0" aws/aws-sdk-php
    ```
  </Tab>

  <Tab title="Ruby">
    ```bash
    # Gemfile
    gem "anthropic", "~> 1.0"
    gem "aws-sdk-bedrockruntime"
    ```

    The example in [List available models](https://platform.claude.com/docs/en/build-with-claude/claude-on-amazon-bedrock-legacy#list-available-models) also needs AWS’s Bedrock client. Add `gem "aws-sdk-bedrock"` to your `Gemfile`.
  </Tab>

  <Tab title="Rust">
    ```bash
    cargo add anthropic --features bedrock
    cargo add tokio --features macros,rt-multi-thread
    ```

    The Rust SDK has no version from before API version `2026-10-21`. To call models numbered 4.6 or lower, set the client’s `anthropic-version` header to `bedrock-2023-05-31`.
  </Tab>

  <Tab title="Boto3 (Python)">
    ```bash
    pip install "boto3>=1.28.59"
    ```
  </Tab>
</Tabs>

## Accessing Bedrock

### Subscribe to Anthropic models

Go to the [AWS Console > Bedrock > Model Access](https://console.aws.amazon.com/bedrock/home?region=us-west-2#/modelaccess) and request access to Anthropic models. Note that Anthropic model availability varies by region. See the [AWS documentation on model availability by region](https://docs.aws.amazon.com/bedrock/latest/userguide/models-regions.html) for the latest information.

### Data retention

[Covered Models](https://platform.claude.com/docs/en/manage-claude/api-and-data-retention#model-specific-data-retention-requirements), including Claude Opus 5.6, require 30-day data retention unless you qualify to use them with zero data retention. If you need zero data retention, ask your account team whether you qualify.

Unless Anthropic or AWS has confirmed that your account can use Claude Opus 5.6 with zero data retention, it runs only in a [data retention mode](https://docs.aws.amazon.com/bedrock/latest/userguide/data-retention.html) that retains prompts and responses, such as `aws_review`:

* If your account already has data retention turned on, for example to use Claude Fable, prompts and responses for Claude Opus 5.6 are retained too. That setting applies across your AWS account in each region where you set it. A project can also have its own setting.
* If it’s turned off and your account isn’t confirmed for zero data retention, Amazon Bedrock rejects requests to this model. To turn on 30-day retention, open the model’s card from AWS’s [Anthropic model cards](https://docs.aws.amazon.com/bedrock/latest/userguide/model-cards-anthropic.html) and follow its instructions.

If you’re eligible for [Enterprise Frontier Safeguards on Amazon Bedrock](https://platform.claude.com/docs/en/manage-claude/enterprise-frontier-safeguards/setup-amazon-bedrock), your own use of this model can qualify for zero data retention. That doesn’t require an Amazon S3 bucket. Before you rely on it, confirm with AWS that zero data retention is on for your account. If you already have a bucket connected, ask AWS whether it receives this model’s data. The [Cyber Verification Program has its own requirements](https://platform.claude.com/docs/en/manage-claude/enterprise-frontier-safeguards/cyber-verification-program#amazon-bedrock).

If you need zero data retention, stay on Claude Opus 5.5 until your AWS or Anthropic account team confirms your account.

In AWS GovCloud (US), Claude Opus 5.6 is available only with zero data retention, to customers who are eligible for [Enterprise Frontier Safeguards](https://platform.claude.com/docs/en/manage-claude/enterprise-frontier-safeguards/overview). You don’t set up Enterprise Frontier Safeguards to get this access. Ask your AWS account team whether your account can use the model there.

### API model IDs

To call a model, pass its inference profile ID: a prefix, a period, and the base model ID. For example, global.anthropic.claude-opus-5-6 calls Claude Opus 5.6. The prefix sets where AWS routes the request through [cross-region inference](https://docs.aws.amazon.com/bedrock/latest/userguide/cross-region-inference.html) (CRIS). To learn how the prefixes affect routing and pricing, see [Global versus regional endpoints](https://platform.claude.com/docs/en/build-with-claude/claude-on-amazon-bedrock-legacy#global-vs-regional-endpoints).

In place of the inference profile ID, you can pass its full ARN: `arn:aws:bedrock:{region}:{account-id}:inference-profile/{inference-profile-id}`.

The following table gives each model’s base ID and the prefixes it takes:

| Model | Base Bedrock model ID | `global` | `us` | `eu` | `jp` | `au` |
| :---- | :---- | :---- | :---- | :---- | :---- | :---- |
| Claude Fable 5.2 | `anthropic.claude-fable-5-2` | Yes | Yes | Yes | No | No |
| Claude Mythos 5.2 ([limited availability](https://support.claude.com/articles/14604842)) | `anthropic.claude-mythos-5-2` | Yes | Yes | Yes | No | No |
| Claude Fable 5.1 | `anthropic.claude-fable-5-1` | Yes | Yes | No | No | No |
| Claude Mythos 5.1 ([limited availability](https://support.claude.com/articles/14604842)) | `anthropic.claude-mythos-5-1` | Yes | Yes | No | No | No |
| Claude Fable 5 | `anthropic.claude-fable-5` | Yes | Yes | No | No | No |
| Claude Opus 5.6 | `anthropic.claude-opus-5-6` | Yes | Yes | No | No | No |
| Claude Opus 5.5 | `anthropic.claude-opus-5-5` | Yes | Yes | Yes | Yes | Yes |
| Claude Opus 5 | `anthropic.claude-opus-5` | Yes | Yes | Yes | No | Yes |
| Claude Opus 4.8 | `anthropic.claude-opus-4-8` | Yes | Yes | Yes | Yes | Yes |
| Claude Opus 4.7 | `anthropic.claude-opus-4-7` | Yes | Yes | Yes | Yes | Yes |
| Claude Opus 4.6 | `anthropic.claude-opus-4-6-v1` | Yes | Yes | Yes | No | Yes |
| Claude Opus 4.5 ([deprecated](https://platform.claude.com/docs/en/about-claude/model-deprecations)) | `anthropic.claude-opus-4-5-20251101-v1:0` | Yes | Yes | Yes | No | No |
| Claude Opus 4.1 ([deprecated](https://platform.claude.com/docs/en/about-claude/model-deprecations)) | `anthropic.claude-opus-4-1-20250805-v1:0` | No | Yes | No | No | No |
| Claude Sonnet 5.6 | `anthropic.claude-sonnet-5-6` | Yes | Yes | No | No | No |
| Claude Sonnet 5.5 | `anthropic.claude-sonnet-5-5` | Yes | Yes | Yes | Yes | Yes |
| Claude Sonnet 5 | `anthropic.claude-sonnet-5` | Yes | Yes | Yes | No | Yes |
| Claude Sonnet 4.6 | `anthropic.claude-sonnet-4-6` | Yes | Yes | Yes | Yes | Yes |
| Claude Sonnet 4.5 ([deprecated](https://platform.claude.com/docs/en/about-claude/model-deprecations)) | `anthropic.claude-sonnet-4-5-20250929-v1:0` | Yes | Yes | Yes | Yes | Yes |
| Claude Haiku 5.5 | `anthropic.claude-haiku-5-5` | Yes | Yes | Yes | Yes | Yes |
| Claude Haiku 4.5 | `anthropic.claude-haiku-4-5-20251001-v1:0` | Yes | Yes | Yes | Yes | Yes |

In most AWS regions, a request that passes the base model ID with no prefix fails with an HTTP 400 error such as this one:

```text wrap
Invocation of model ID anthropic.claude-opus-5 with on-demand throughput isn’t supported. Retry your request with the ID or ARN of an inference profile that contains this model.
```

AWS adds prefixes over a model’s life, so the table can differ from AWS’s [Anthropic model cards](https://docs.aws.amazon.com/bedrock/latest/userguide/model-cards-anthropic.html). The cards list inference profile IDs and the regions where each one works. A card can also show regions where the base model ID works on its own.

The Claude Mythos models in the table are available only to organizations verified through Anthropic’s verification programs, such as the [Cyber Verification Program](https://support.claude.com/en/articles/14604842).

[Model deprecations](https://platform.claude.com/docs/en/about-claude/model-deprecations) defines the lifecycle terms (Deprecated, Retired). On partner-operated platforms, the partner sets lifecycle dates, which can differ from the Claude API schedule. For the current retirement date of any model on Amazon Bedrock, see [Amazon Bedrock’s model lifecycle page](https://docs.aws.amazon.com/bedrock/latest/userguide/model-lifecycle.html).

### List available models

To print the inference profile IDs that you can call from a region, run `aws bedrock list-inference-profiles --region us-west-2`. Replace `us-west-2` with your region.

The following examples print the base model IDs of all the Claude models available through Bedrock:

<CodeGroup exclude="shell">
  ```bash AWS CLI
  aws bedrock list-foundation-models --region=us-west-2 --by-provider anthropic --query "modelSummaries[*].modelId"
  ```

  ```python Boto3 (Python)
  import boto3

  bedrock = boto3.client(service_name="bedrock")
  response = bedrock.list_foundation_models(byProvider="anthropic")

  for summary in response["modelSummaries"]:
      print(summary["modelId"])
  ```

  ```typescript TypeScript
  import { BedrockClient, ListFoundationModelsCommand } from "@aws-sdk/client-bedrock";

  const client = new BedrockClient({ region: "us-west-2" });

  const command = new ListFoundationModelsCommand({ byProvider: "anthropic" });
  const response = await client.send(command);

  if (response.modelSummaries) {
    for (const summary of response.modelSummaries) {
      console.log(summary.modelId);
    }
  }
  ```

  ```csharp C#
  using Amazon;
  using Amazon.Bedrock;
  using Amazon.Bedrock.Model;

  var client = new AmazonBedrockClient(RegionEndpoint.USWest2);

  var request = new ListFoundationModelsRequest
  {
      ByProvider = "anthropic"
  };

  var response = await client.ListFoundationModelsAsync(request);

  foreach (var summary in response.ModelSummaries)
  {
      Console.WriteLine(summary.ModelId);
  }
  ```

  ```go Go
  import (
  	"context"
  	"fmt"
  	"log"

  	"github.com/aws/aws-sdk-go-v2/config"
  	"github.com/aws/aws-sdk-go-v2/service/bedrock"
  )
  // ...
  	cfg, err := config.LoadDefaultConfig(context.TODO(), config.WithRegion("us-west-2"))
  	if err != nil {
  		log.Fatal(err)
  	}

  	client := bedrock.NewFromConfig(cfg)

  	byProvider := "anthropic"
  	response, err := client.ListFoundationModels(context.TODO(), &bedrock.ListFoundationModelsInput{
  		ByProvider: &byProvider,
  	})
  	if err != nil {
  		log.Fatal(err)
  	}

  	for _, summary := range response.ModelSummaries {
  		fmt.Println(*summary.ModelId)
  	}
  ```

  ```java Java
  import software.amazon.awssdk.regions.Region;
  import software.amazon.awssdk.services.bedrock.BedrockClient;
  import software.amazon.awssdk.services.bedrock.model.ListFoundationModelsRequest;
  import software.amazon.awssdk.services.bedrock.model.ListFoundationModelsResponse;
  import software.amazon.awssdk.services.bedrock.model.FoundationModelSummary;

  void main() {
      BedrockClient client = BedrockClient.builder()
          .region(Region.US_WEST_2)
          .build();

      ListFoundationModelsRequest request = ListFoundationModelsRequest.builder()
          .byProvider("anthropic")
          .build();

      ListFoundationModelsResponse response = client.listFoundationModels(request);

      for (FoundationModelSummary summary : response.modelSummaries()) {
          IO.println(summary.modelId());
      }

      client.close();
  }
  ```

  ```php PHP
  <?php

  use Aws\Bedrock\BedrockClient;

  $client = new BedrockClient([
      'region' => 'us-west-2',
      'version' => 'latest'
  ]);

  $result = $client->listFoundationModels([
      'byProvider' => 'anthropic'
  ]);

  foreach ($result['modelSummaries'] as $summary) {
      echo $summary['modelId'] . PHP_EOL;
  }
  ```

  ```ruby Ruby
  require "aws-sdk-bedrock"

  client = Aws::Bedrock::Client.new(region: "us-west-2")

  response = client.list_foundation_models({
    by_provider: "anthropic"
  })

  response.model_summaries.each do |summary|
    puts summary.model_id
  end
  ```
</CodeGroup>

### Making requests

Before you call a [Covered Model](https://platform.claude.com/docs/en/manage-claude/api-and-data-retention#model-specific-data-retention-requirements), such as Claude Opus 5.6, make sure that you meet its [data retention requirement](https://platform.claude.com/docs/en/build-with-claude/claude-on-amazon-bedrock-legacy#data-retention).

The following examples show how to generate text from Claude on Bedrock:

<Tabs>
  <Tab title="cURL">
    cURL signs the request with the AWS credentials in environment variables. For a model ID that contains a colon, use cURL 8.9.0 or later, which signs that path correctly.

    ```bash
    # Set the variables from your AWS CLI configuration
    eval "$(aws configure export-credentials --format env)"

    curl https://bedrock-runtime.us-west-2.amazonaws.com/model/global.anthropic.claude-opus-5-6/invoke \
      --aws-sigv4 "aws:amz:us-west-2:bedrock" \
      -u "$AWS_ACCESS_KEY_ID:$AWS_SECRET_ACCESS_KEY" \
      -H "x-amz-security-token: $AWS_SESSION_TOKEN" \
      -H "content-type: application/json" \
      -d '{
        "anthropic_version": "bedrock-2023-05-31",
        "max_tokens": 1024,
        "messages": [{"role": "user", "content": "Hello, world"}]
      }'
    ```
  </Tab>

  <Tab title="CLI">
    The [latest version of `ant`](https://platform.claude.com/docs/en/cli-sdks-libraries/cli/quickstart#installation) sends this request to `bedrock-runtime` when you set `ANTHROPIC_BEDROCK_REGION` or pass `--bedrock-region`. It signs the request with credentials from the default AWS credential chain, unless `AWS_BEARER_TOKEN_BEDROCK` is set.

    These settings take precedence over the region and can send the request elsewhere, so leave them unset:

    * `ANTHROPIC_API_KEY` and `ANTHROPIC_AUTH_TOKEN`
    * An `ant` profile set with `--profile` or `ANTHROPIC_PROFILE`
    * [Workload Identity Federation](https://platform.claude.com/docs/en/manage-claude/workload-identity-federation) variables
    * Settings for other cloud platforms

    To check, run `ant auth status` with the same region setting, and confirm that the `Bedrock` row is marked `(active)`.

    ```bash
    ANTHROPIC_BEDROCK_REGION=us-west-2 ant messages create \
      --model global.anthropic.claude-opus-5-6 \
      --max-tokens 1024 \
      --message '{role: user, content: "Hello, world"}'
    ```

    By default, the CLI sends [API version `2026-10-21`](https://platform.claude.com/docs/en/api/versioning), which the models numbered 4.6 or lower in the [model table](https://platform.claude.com/docs/en/build-with-claude/claude-on-amazon-bedrock-legacy#api-model-ids) don’t support on Amazon Bedrock. To call them, set `anthropic_version` to `bedrock-2023-05-31` in a [request body on stdin](https://platform.claude.com/docs/en/cli-sdks-libraries/cli/using#stdin), as in [Send a beta through InvokeModel](https://platform.claude.com/docs/en/build-with-claude/claude-on-amazon-bedrock-legacy#send-a-beta-through-invoke-model).
  </Tab>

  <Tab title="Python">
    ```python
    from anthropic import AnthropicBedrock

    client = AnthropicBedrock(
        # Authenticate by either providing the following keys or using the default AWS credential providers, such as
        # using ~/.aws/credentials or the "AWS_SECRET_ACCESS_KEY" and "AWS_ACCESS_KEY_ID" environment variables.
        aws_access_key="<access key>",
        aws_secret_key="<secret key>",
        # Temporary credentials can be used with aws_session_token.
        # Read more at https://docs.aws.amazon.com/IAM/latest/UserGuide/id_credentials_temp.html.
        aws_session_token="<session_token>",
        # aws_region changes the AWS region to which the request is made. If it is not provided, the SDK reads
        # AWS_REGION / AWS_DEFAULT_REGION, then the region configured for your boto3 session or AWS profile
        # (including ~/.aws/config), and raises ValueError if no region can be resolved.
        aws_region="us-west-2",
    )

    message = client.messages.create(
        model="global.anthropic.claude-opus-4-6-v1",
        max_tokens=256,
        messages=[{"role": "user", "content": "Hello, world"}],
    )
    print(message.content)
    ```
  </Tab>

  <Tab title="TypeScript">
    ```typescript
    import AnthropicBedrock from "@anthropic-ai/bedrock-sdk";

    const client = new AnthropicBedrock({
      // Authenticate by either providing the following keys or using
      // the default AWS credential providers, such as
      // ~/.aws/credentials or the "AWS_SECRET_ACCESS_KEY" and
      // "AWS_ACCESS_KEY_ID" environment variables.
      awsAccessKey: "<access key>",
      awsSecretKey: "<secret key>",

      // Temporary credentials can be used with awsSessionToken.
      // Read more at https://docs.aws.amazon.com/IAM/latest/UserGuide/id_credentials_temp.html.
      awsSessionToken: "<session_token>",

      // awsRegion changes the AWS region to which the request
      // is made. By default, the SDK reads AWS_REGION, and if
      // that's not present, defaults to us-east-1. Note that
      // the SDK does not read ~/.aws/config for the region.
      awsRegion: "us-west-2"
    });

    const message = await client.messages.create({
      model: "global.anthropic.claude-opus-4-6-v1",
      max_tokens: 256,
      messages: [{ role: "user", content: "Hello, world" }]
    });
    console.log(message);
    ```
  </Tab>

  <Tab title="C#">
    ```csharp
    using Anthropic.Bedrock;
    using Anthropic.Models.Messages;

    AnthropicBedrockClient client = new(
        await AnthropicBedrockCredentialsHelper.FromEnv()
        ?? throw new InvalidOperationException("AWS credentials not configured.")
    );

    var response = await client.Messages.Create(new MessageCreateParams
    {
        Model = "global.anthropic.claude-opus-4-6-v1",
        MaxTokens = 256,
        Messages = [new() { Role = Role.User, Content = "Hello, world" }],
    });

    Console.WriteLine(
        string.Join("", response.Content
            .Select(block => block.Value)
            .OfType<TextBlock>()
            .Select(textBlock => textBlock.Text)));
    ```
  </Tab>

  <Tab title="Go">
    ```go
    import (
    	"context"
    	"fmt"

    	"github.com/anthropics/anthropic-sdk-go"
    	"github.com/anthropics/anthropic-sdk-go/bedrock"
    )
    // ...
    	// Uses default AWS credential provider chain
    	client := anthropic.NewClient(
    		bedrock.WithLoadDefaultConfig(context.Background()),
    	)

    	message, err := client.Messages.New(context.Background(), anthropic.MessageNewParams{
    		Model:     "global.anthropic.claude-opus-4-6-v1",
    		MaxTokens: 256,
    		Messages: []anthropic.MessageParam{
    			anthropic.NewUserMessage(anthropic.NewTextBlock("Hello, world")),
    		},
    	})
    	if err != nil {
    		panic(err)
    	}
    	fmt.Println(message.Content)
    ```
  </Tab>

  <Tab title="Java">
    ```java
    import com.anthropic.bedrock.backends.BedrockBackend;
    import com.anthropic.client.AnthropicClient;
    import com.anthropic.client.okhttp.AnthropicOkHttpClient;
    import com.anthropic.models.messages.Message;
    import com.anthropic.models.messages.MessageCreateParams;

    void main() {
        // Uses default AWS credential provider chain
        AnthropicClient client = AnthropicOkHttpClient.builder()
            .backend(BedrockBackend.fromEnv())
            .build();

        Message message = client
            .messages()
            .create(
                MessageCreateParams.builder()
                    .model("global.anthropic.claude-opus-4-6-v1")
                    .maxTokens(256)
                    .addUserMessage("Hello, world")
                    .build()
            );

        IO.println(message.content());
    }
    ```
  </Tab>

  <Tab title="PHP">
    ```php
    <?php

    use Anthropic\Bedrock;

    $client = Bedrock\Client::withCredentials(
        accessKeyId: getenv('AWS_ACCESS_KEY_ID'),
        secretAccessKey: getenv('AWS_SECRET_ACCESS_KEY'),
        region: 'us-west-2',
        securityToken: getenv('AWS_SESSION_TOKEN'),
    );

    $message = $client->messages->create(
        maxTokens: 256,
        messages: [
            ['role' => 'user', 'content' => 'Hello, world']
        ],
        model: 'global.anthropic.claude-opus-4-6-v1',
    );
    echo $message->content[0]->text;
    ```
  </Tab>

  <Tab title="Ruby">
    ```ruby
    require "anthropic"

    client = Anthropic::BedrockClient.new

    message = client.messages.create(
      model: "global.anthropic.claude-opus-4-6-v1",
      max_tokens: 256,
      messages: [{role: "user", content: "Hello, world"}]
    )

    puts message.content.first.text
    ```
  </Tab>

  <Tab title="Rust">
    ```rust
    use anthropic::{
        platforms::bedrock,
        types::messages::{MessageCreateParams, MessageParam},
    };

    #[tokio::main]
    async fn main() -> anthropic::Result<()> {
        // Uses the default AWS credential providers, such as ~/.aws/credentials or the
        // AWS_ACCESS_KEY_ID and AWS_SECRET_ACCESS_KEY environment variables.
        let client = bedrock::ClientBuilder::from_env()
            .region("us-west-2")
            // Required for models numbered 4.6 or lower
            .default_header("anthropic-version", "bedrock-2023-05-31")
            .build()?;

        let model = "global.anthropic.claude-opus-4-6-v1";
        let question = MessageParam::user("Hello, world");
        let params = MessageCreateParams::builder()
            .model(model)
            .max_tokens(256)
            .messages([question])
            .build();
        let message = client.messages().create(params).await?;
        println!("{}", message.text());
        Ok(())
    }
    ```
  </Tab>

  <Tab title="Boto3 (Python)">
    ```python
    import boto3
    import json

    bedrock = boto3.client(service_name="bedrock-runtime")
    body = json.dumps(
        {
            "max_tokens": 256,
            "messages": [{"role": "user", "content": "Hello, world"}],
            "anthropic_version": "bedrock-2023-05-31",
        }
    )

    response = bedrock.invoke_model(
        body=body, modelId="global.anthropic.claude-opus-5-6"
    )

    response_body = json.loads(response.get("body").read())
    print(response_body.get("content"))
    ```
  </Tab>
</Tabs>

For details, see [SDKs, CLI, and libraries](https://platform.claude.com/docs/en/cli-sdks-libraries/overview) and the [Amazon Bedrock documentation](https://docs.aws.amazon.com/bedrock/).

### Send a beta through InvokeModel

The SDK and the `ant` CLI call the InvokeModel API on this endpoint. InvokeModel reads betas from the `anthropic_beta` array in the request body, not from a header.

If you use the SDK, install the version in [Install an SDK for accessing Bedrock](https://platform.claude.com/docs/en/build-with-claude/claude-on-amazon-bedrock-legacy#install-an-sdk-for-accessing-bedrock).

This request sends the `compact-2026-09-04` beta to summarize a conversation with [compaction on demand on Bedrock](https://platform.claude.com/docs/en/build-with-claude/claude-on-amazon-bedrock-legacy#compaction-on-demand-on-bedrock):

<CodeGroup>
  <CodeGroupItem>
    ```bash cURL
    curl https://bedrock-runtime.us-west-2.amazonaws.com/model/global.anthropic.claude-opus-5-6/invoke \
      --aws-sigv4 "aws:amz:us-west-2:bedrock" \
      -u "$AWS_ACCESS_KEY_ID:$AWS_SECRET_ACCESS_KEY" \
      -H "x-amz-security-token: $AWS_SESSION_TOKEN" \
      -H "content-type: application/json" \
      -d '{
        "anthropic_version": "bedrock-2023-05-31",
        "anthropic_beta": ["compact-2026-09-04"],
        "max_tokens": 16000,
        "messages": [
          {"role": "user", "content": "Name the main entities for a recipe app."},
          {"role": "assistant", "content": "Recipe, Ingredient, and Step."},
          {"role": "user", "content": "Now suggest field names for Recipe."}
        ],
        "compaction": {"type": "summarize"}
      }'
    ```

    To set the credential variables, see [Making requests](https://platform.claude.com/docs/en/build-with-claude/claude-on-amazon-bedrock-legacy#making-requests).
  </CodeGroupItem>

  <CodeGroupItem>
    ```bash CLI
    ANTHROPIC_BEDROCK_REGION=us-west-2 ant beta:messages create \
      --beta compact-2026-09-04 <<'YAML'
    anthropic_version: bedrock-2023-05-31
    model: global.anthropic.claude-opus-5-6
    max_tokens: 16000
    messages:
      - role: user
        content: Name the main entities for a recipe app.
      - role: assistant
        content: Recipe, Ingredient, and Step.
      - role: user
        content: Now suggest field names for Recipe.
    compaction:
      type: summarize
    YAML
    ```

    The CLI puts the beta in the request body. For the API version and the settings to leave unset, see [Making requests](https://platform.claude.com/docs/en/build-with-claude/claude-on-amazon-bedrock-legacy#making-requests).
  </CodeGroupItem>

  ```python Python
  from anthropic import AnthropicBedrock

  client = AnthropicBedrock(aws_region="us-west-2")

  response = client.beta.messages.create(
      model="global.anthropic.claude-opus-4-6-v1",
      max_tokens=16000,
      # The SDK puts this in the request body
      betas=["compact-2026-09-04"],
      messages=[
          {"role": "user", "content": "Name the main entities for a recipe app."},
          {"role": "assistant", "content": "Recipe, Ingredient, and Step."},
          {"role": "user", "content": "Now suggest field names for Recipe."},
      ],
      compaction={"type": "summarize"},
  )
  print(f"Stop reason: {response.stop_reason}")
  ```

  ```typescript TypeScript
  import AnthropicBedrock from "@anthropic-ai/bedrock-sdk";

  const client = new AnthropicBedrock({ awsRegion: "us-west-2" });

  const response = await client.beta.messages.create({
    model: "global.anthropic.claude-opus-4-6-v1",
    max_tokens: 16000,
    // The SDK puts this in the request body
    betas: ["compact-2026-09-04"],
    messages: [
      { role: "user", content: "Name the main entities for a recipe app." },
      { role: "assistant", content: "Recipe, Ingredient, and Step." },
      { role: "user", content: "Now suggest field names for Recipe." }
    ],
    compaction: { type: "summarize" }
  });
  console.log(`Stop reason: ${response.stop_reason}`);
  ```

  ```csharp C#
  using Anthropic.Bedrock;
  using Anthropic.Models.Beta;
  using Anthropic.Models.Beta.Messages;

  AnthropicBedrockClient client = new(
      await AnthropicBedrockCredentialsHelper.FromEnv()
      ?? throw new InvalidOperationException("AWS credentials not configured.")
  );

  var response = await client.Beta.Messages.Create(new MessageCreateParams
  {
      Model = "global.anthropic.claude-opus-4-6-v1",
      MaxTokens = 16000,
      // The SDK puts this in the request body
      Betas = [AnthropicBeta.Compact2026_09_04],
      Messages =
      [
          new() { Role = Role.User, Content = "Name the main entities for a recipe app." },
          new() { Role = Role.Assistant, Content = "Recipe, Ingredient, and Step." },
          new() { Role = Role.User, Content = "Now suggest field names for Recipe." },
      ],
      Compaction = new BetaCompactionConfig(), // type defaults to "summarize"
  });

  Console.WriteLine($"Stop reason: {response.StopReason?.Raw()}");
  ```

  ```go Go
  import (
  	"context"
  	"fmt"
  	"log"

  	"github.com/anthropics/anthropic-sdk-go"
  	"github.com/anthropics/anthropic-sdk-go/bedrock"
  )
  // ...
  	ctx := context.Background()
  	client := anthropic.NewClient(bedrock.WithLoadDefaultConfig(ctx))

  	response, err := client.Beta.Messages.New(ctx, anthropic.BetaMessageNewParams{
  		Model:     "global.anthropic.claude-opus-4-6-v1",
  		MaxTokens: 16000,
  		// The SDK puts this in the request body
  		Betas: []anthropic.AnthropicBeta{anthropic.AnthropicBetaCompact2026_09_04},
  		Messages: []anthropic.BetaMessageParam{
  			anthropic.NewBetaUserMessage(
  				anthropic.NewBetaTextBlock("Name the main entities for a recipe app."),
  			),
  			{
  				Role: anthropic.BetaMessageParamRoleAssistant,
  				Content: []anthropic.BetaContentBlockParamUnion{
  					anthropic.NewBetaTextBlock("Recipe, Ingredient, and Step."),
  				},
  			},
  			anthropic.NewBetaUserMessage(
  				anthropic.NewBetaTextBlock("Now suggest field names for Recipe."),
  			),
  		},
  		Compaction: anthropic.BetaCompactionConfigUnionParam{
  			OfSummarize: &anthropic.BetaSummarizeCompactionParam{},
  		},
  	})
  	if err != nil {
  		log.Fatal(err)
  	}
  	fmt.Println("Stop reason:", response.StopReason)
  ```

  ```java Java
  import com.anthropic.bedrock.backends.BedrockBackend;
  import com.anthropic.client.okhttp.AnthropicOkHttpClient;
  import com.anthropic.models.beta.AnthropicBeta;
  import com.anthropic.models.beta.messages.BetaCompactionConfig;
  import com.anthropic.models.beta.messages.MessageCreateParams;

  void main() {
      var client = AnthropicOkHttpClient.builder()
          .backend(BedrockBackend.fromEnv())
          .build();

      var params = MessageCreateParams.builder()
          .model("global.anthropic.claude-opus-4-6-v1")
          .maxTokens(16000)
          // The SDK puts this in the request body
          .addBeta(AnthropicBeta.COMPACT_2026_09_04)
          .addUserMessage("Name the main entities for a recipe app.")
          .addAssistantMessage("Recipe, Ingredient, and Step.")
          .addUserMessage("Now suggest field names for Recipe.")
          .compaction(BetaCompactionConfig.builder().build()) // type defaults to "summarize"
          .build();

      var response = client.beta().messages().create(params);
      response.stopReason().ifPresent(reason -> IO.println("Stop reason: " + reason));
  }
  ```

  ```php PHP
  use Anthropic\Bedrock\Client;
  use Anthropic\Beta\AnthropicBeta;
  use Anthropic\Beta\Messages\BetaCompactionConfig;

  $client = Client::fromEnvironment(region: 'us-west-2');

  $response = $client->beta->messages->create(
      model: 'global.anthropic.claude-opus-4-6-v1',
      maxTokens: 16000,
      // The SDK puts this in the request body
      betas: [AnthropicBeta::COMPACT_2026_09_04],
      messages: [
          ['role' => 'user', 'content' => 'Name the main entities for a recipe app.'],
          ['role' => 'assistant', 'content' => 'Recipe, Ingredient, and Step.'],
          ['role' => 'user', 'content' => 'Now suggest field names for Recipe.'],
      ],
      compaction: BetaCompactionConfig::with(), // type defaults to 'summarize'
  );

  echo "Stop reason: {$response->stopReason}", PHP_EOL;
  ```

  ```ruby Ruby
  client = Anthropic::BedrockClient.new(aws_region: "us-west-2")

  response = client.beta.messages.create(
    model: "global.anthropic.claude-opus-4-6-v1",
    max_tokens: 16000,
    messages: [
      { role: "user", content: "Name the main entities for a recipe app." },
      { role: "assistant", content: "Recipe, Ingredient, and Step." },
      { role: "user", content: "Now suggest field names for Recipe." }
    ],
    compaction: { type: "summarize" },
    # This SDK version sends betas as a header, so set the body field instead
    request_options: { extra_body: { anthropic_beta: ["compact-2026-09-04"] } }
  )
  puts "Stop reason: #{response.stop_reason}"
  ```

  ```rust Rust
  use anthropic::{
      platforms::bedrock,
      types::beta::{
          AnthropicBeta,
          messages::{BetaCompactionConfig, BetaMessageParam, MessageCreateParams},
      },
  };

  #[tokio::main]
  async fn main() -> anthropic::Result<()> {
      let client = bedrock::ClientBuilder::from_env()
          .region("us-west-2")
          // Required for models numbered 4.6 or lower
          .default_header("anthropic-version", "bedrock-2023-05-31")
          .build()?;

      let params = MessageCreateParams::builder()
          .model("global.anthropic.claude-opus-4-6-v1")
          .max_tokens(16_000)
          // The SDK puts this in the request body
          .add_beta(AnthropicBeta::Compact2026_09_04)
          .messages([
              BetaMessageParam::user("Name the main entities for a recipe app."),
              BetaMessageParam::assistant("Recipe, Ingredient, and Step."),
              BetaMessageParam::user("Now suggest field names for Recipe."),
          ])
          .compaction(BetaCompactionConfig::summarize())
          .build();
      let response = client.beta().messages().create(params).await?;
      if let Some(stop_reason) = response.stop_reason {
          println!("Stop reason: {stop_reason}");
      }
      Ok(())
  }
  ```

  ```python Boto3 (Python)
  import json

  import boto3

  bedrock = boto3.client(service_name="bedrock-runtime", region_name="us-west-2")

  body = {
      "anthropic_version": "bedrock-2023-05-31",
      "anthropic_beta": ["compact-2026-09-04"],
      "max_tokens": 16000,
      "messages": [
          {"role": "user", "content": "Name the main entities for a recipe app."},
          {"role": "assistant", "content": "Recipe, Ingredient, and Step."},
          {"role": "user", "content": "Now suggest field names for Recipe."},
      ],
      "compaction": {"type": "summarize"},
  }

  response = bedrock.invoke_model(
      modelId="global.anthropic.claude-opus-5-6", body=json.dumps(body)
  )
  message = json.loads(response["body"].read())
  print(f"Stop reason: {message['stop_reason']}")
  ```
</CodeGroup>

To send a different beta, replace the compaction beta name and parameter with the ones for your beta.

### Bearer token authentication

You can authenticate with Bedrock using bearer tokens instead of AWS credentials. This is useful in corporate environments where teams need access to Bedrock without managing AWS credentials, IAM roles, or account-level permissions.

Set the `AWS_BEARER_TOKEN_BEDROCK` environment variable to your token. The SDK reads the variable when it resolves credentials from the environment.

You can also pass the token to an SDK client. These examples send a request with a bearer token:

<Tabs>
  <Tab title="cURL">
    This section shows how to configure a bearer token in an SDK client, which also reads the token from the `AWS_BEARER_TOKEN_BEDROCK` environment variable. To make direct HTTP requests with a bearer token, see the [Amazon Bedrock documentation](https://docs.aws.amazon.com/bedrock/).
  </Tab>

  <Tab title="CLI">
    The `ant` CLI reads the token from the `AWS_BEARER_TOKEN_BEDROCK` environment variable. For the settings to leave unset and the models that need an earlier API version, see [Making requests](https://platform.claude.com/docs/en/build-with-claude/claude-on-amazon-bedrock-legacy#making-requests).

    ```bash
    AWS_BEARER_TOKEN_BEDROCK="your-bearer-token" \
      ANTHROPIC_BEDROCK_REGION=us-west-2 \
      ant messages create \
        --model us.anthropic.claude-opus-5-6 \
        --max-tokens 1024 \
        --message '{role: user, content: "Hello!"}'
    ```
  </Tab>

  <Tab title="Python">
    ```python
    from anthropic import AnthropicBedrock

    client = AnthropicBedrock(
        api_key="your-bearer-token",
        aws_region="us-west-2",
    )

    message = client.messages.create(
        model="us.anthropic.claude-opus-4-6-v1",
        max_tokens=1024,
        messages=[{"role": "user", "content": "Hello!"}],
    )
    print(message.content)
    ```
  </Tab>

  <Tab title="TypeScript">
    ```typescript
    import AnthropicBedrock from "@anthropic-ai/bedrock-sdk";

    const client = new AnthropicBedrock({
      apiKey: "your-bearer-token",
      awsRegion: "us-west-2"
    });

    const message = await client.messages.create({
      model: "us.anthropic.claude-opus-4-6-v1",
      max_tokens: 1024,
      messages: [{ role: "user", content: "Hello!" }]
    });
    console.log(message);
    ```
  </Tab>

  <Tab title="C#">
    ```csharp
    using Anthropic.Bedrock;
    using Anthropic.Models.Messages;

    var client = new AnthropicBedrockClient(
        new AnthropicBedrockApiTokenCredentials
        {
            BearerToken = "your-bearer-token",
            Region = "us-west-2",
        }
    );

    var response = await client.Messages.Create(new MessageCreateParams
    {
        Model = "us.anthropic.claude-opus-4-6-v1",
        MaxTokens = 1024,
        Messages = [new() { Role = Role.User, Content = "Hello!" }],
    });
    ```
  </Tab>

  <Tab title="Go">
    ```go
    import (
    	"context"
    	"fmt"

    	"github.com/anthropics/anthropic-sdk-go"
    	"github.com/anthropics/anthropic-sdk-go/bedrock"
    	"github.com/aws/aws-sdk-go-v2/aws"
    )
    // ...
    	cfg := aws.Config{
    		Region:                  "us-west-2",
    		BearerAuthTokenProvider: bedrock.NewStaticBearerTokenProvider("your-bearer-token"),
    	}
    	client := anthropic.NewClient(
    		bedrock.WithConfig(cfg),
    	)

    	message, err := client.Messages.New(context.TODO(), anthropic.MessageNewParams{
    		Model:     "us.anthropic.claude-opus-4-6-v1",
    		MaxTokens: 1024,
    		Messages: []anthropic.MessageParam{
    			anthropic.NewUserMessage(anthropic.NewTextBlock("Hello!")),
    		},
    	})
    	if err != nil {
    		panic(err)
    	}
    	fmt.Println(message.Content[0].Text)
    ```
  </Tab>

  <Tab title="Java">
    ```java
    import com.anthropic.bedrock.backends.BedrockBackend;
    import com.anthropic.client.AnthropicClient;
    import com.anthropic.client.okhttp.AnthropicOkHttpClient;
    import com.anthropic.models.messages.MessageCreateParams;
    import software.amazon.awssdk.regions.Region;

    void main() {
        // Option 1: Set AWS_BEARER_TOKEN_BEDROCK environment variable and use fromEnv()
        AnthropicClient client = AnthropicOkHttpClient.builder()
            .backend(BedrockBackend.fromEnv())
            .build();

        // Option 2: Provide the token programmatically
        client = AnthropicOkHttpClient.builder()
            .backend(BedrockBackend.builder()
                .apiKey("your-bearer-token")
                .region(Region.US_WEST_2)
                .build())
            .build();

        MessageCreateParams params = MessageCreateParams.builder()
            .model("us.anthropic.claude-opus-4-6-v1")
            .maxTokens(1024)
            .addUserMessage("Hello!")
            .build();

        client.messages().create(params).content().stream()
            .flatMap(block -> block.text().stream())
            .forEach(textBlock -> IO.println(textBlock.text()));
    }
    ```
  </Tab>

  <Tab title="PHP">
    ```php
    <?php

    use Anthropic\Bedrock;

    $client = Bedrock\Client::withApiKey('your-bearer-token', 'us-west-2');

    $message = $client->messages->create(
        maxTokens: 1024,
        messages: [
            ['role' => 'user', 'content' => 'Hello!']
        ],
        model: 'us.anthropic.claude-opus-4-6-v1',
    );
    echo $message->content[0]->text;
    ```
  </Tab>

  <Tab title="Ruby">
    ```ruby
    require "anthropic"

    client = Anthropic::BedrockClient.new(
      api_key: "your-bearer-token",
      aws_region: "us-west-2"
    )

    message = client.messages.create(
      model: "us.anthropic.claude-opus-4-6-v1",
      max_tokens: 1024,
      messages: [{role: "user", content: "Hello!"}]
    )
    puts message.content.first.text
    ```
  </Tab>

  <Tab title="Rust">
    ```rust
    use anthropic::{
        platforms::bedrock,
        types::messages::{MessageCreateParams, MessageParam},
    };

    #[tokio::main]
    async fn main() -> anthropic::Result<()> {
        let client = bedrock::ClientBuilder::from_env()
            .auth(bedrock::Auth::ApiKey("your-bearer-token".into()))
            .region("us-west-2")
            // Required for models numbered 4.6 or lower
            .default_header("anthropic-version", "bedrock-2023-05-31")
            .build()?;

        let model = "us.anthropic.claude-opus-4-6-v1";
        let question = MessageParam::user("Hello!");
        let params = MessageCreateParams::builder()
            .model(model)
            .max_tokens(1024)
            .messages([question])
            .build();
        let message = client.messages().create(params).await?;
        println!("{}", message.text());
        Ok(())
    }
    ```
  </Tab>
</Tabs>

## Activity logging

Bedrock provides an [invocation logging service](https://docs.aws.amazon.com/bedrock/latest/userguide/model-invocation-logging.html) that allows you to log the prompts and completions associated with your usage.

Anthropic recommends that you log your activity on at least a 30-day rolling basis to understand your activity and investigate any potential misuse.

<Note>
  Turning on this service does not give AWS or Anthropic any access to your content.
</Note>

## Feature support

To check a feature that isn’t listed here, find it in [Features overview](https://platform.claude.com/docs/en/build-with-claude/overview) and read the Availability section on its page. That section calls this endpoint Amazon Bedrock (`bedrock-runtime`).

### Supported feature highlights

* [Messages API](https://platform.claude.com/docs/en/api/messages/create)
* [Prompt caching](https://platform.claude.com/docs/en/build-with-claude/prompt-caching)
* [Token counting](https://platform.claude.com/docs/en/build-with-claude/token-counting) on [select models](https://platform.claude.com/docs/en/build-with-claude/token-counting#feature-availability), through Amazon Bedrock’s [`CountTokens` API](https://docs.aws.amazon.com/bedrock/latest/userguide/count-tokens.html) with an AWS SDK
* [Thinking](https://platform.claude.com/docs/en/build-with-claude/thinking)
* [Tool use](https://platform.claude.com/docs/en/agents-and-tools/tool-use/overview), including the [Bash tool](https://platform.claude.com/docs/en/agents-and-tools/tool-use/bash-tool), [Computer use tool](https://platform.claude.com/docs/en/agents-and-tools/tool-use/computer-use-tool), [Memory tool](https://platform.claude.com/docs/en/agents-and-tools/tool-use/memory-tool), and [Text editor tool](https://platform.claude.com/docs/en/agents-and-tools/tool-use/text-editor-tool)
* [Citations](https://platform.claude.com/docs/en/build-with-claude/citations)
* [Compaction on demand on Bedrock](https://platform.claude.com/docs/en/build-with-claude/claude-on-amazon-bedrock-legacy#compaction-on-demand-on-bedrock), in beta on [supported models](https://platform.claude.com/docs/en/build-with-claude/compaction-on-demand#feature-availability) through the InvokeModel API
* [Structured outputs](https://platform.claude.com/docs/en/build-with-claude/structured-outputs)
* [Resumable Messages](https://platform.claude.com/docs/en/build-with-claude/resumption), in beta, through the InvokeModel API
* [User profiles](https://platform.claude.com/docs/en/manage-claude/user-profiles), on [models that accept a user profile ID](https://platform.claude.com/docs/en/manage-claude/user-profiles/platforms#amazon-bedrock-models) (send the ID in the [request body](https://platform.claude.com/docs/en/manage-claude/user-profiles/platforms#send-the-id-on-amazon-bedrock), not in a header)

### Features not supported

* Input sources (URL sources for images and documents, Files API)
* Server-side tools (code execution, web search, web fetch, advisor)
* Agent infrastructure (Agent Skills, MCP connector, programmatic tool calling)
* API endpoints (Message Batches, Models, Admin, Compliance, Usage and Cost)
* Claude Managed Agents
* Server-side fallback (the [`fallbacks` parameter](https://platform.claude.com/docs/en/build-with-claude/refusals-and-fallback/server-side-fallback); use the [client-side fallback](https://platform.claude.com/docs/en/build-with-claude/refusals-and-fallback/client-side-fallback) pattern instead)
* Automatic prompt caching (the [top-level `cache_control` field](https://platform.claude.com/docs/en/build-with-claude/prompt-caching#automatic-caching); use [explicit cache breakpoints](https://platform.claude.com/docs/en/build-with-claude/prompt-caching#explicit-cache-breakpoints) instead)

### Computer use and browser use toolsets on Bedrock

The [computer use](https://platform.claude.com/docs/en/agents-and-tools/tool-use/computer-use-tool) and [browser use](https://platform.claude.com/docs/en/agents-and-tools/tool-use/browser-use-tool) toolsets are available through the InvokeModel API on select models. Both toolsets work on the same models. For the list, see the entry for Amazon Bedrock (`bedrock-runtime`) in [Availability of the browser use tool](https://platform.claude.com/docs/en/agents-and-tools/tool-use/browser-use-tool#feature-availability).

To use one, add an entry of type `computer_toolset_20260801` or `browser_toolset_20260801` to the `tools` array.

### PDF support on Bedrock

[PDF support](https://platform.claude.com/docs/en/build-with-claude/pdf-support) is available on Bedrock through both the Converse API and the InvokeModel API.

### Mid-conversation system messages on Bedrock

[Mid-conversation system messages](https://platform.claude.com/docs/en/build-with-claude/mid-conversation-system-messages) are available through the InvokeModel API on select models. For the list, see the entry for Amazon Bedrock (`bedrock-runtime`) in [Availability of mid-conversation system messages](https://platform.claude.com/docs/en/build-with-claude/mid-conversation-system-messages#feature-availability). This feature is not available on Claude Sonnet 5. If your model doesn’t support it, [migrate to a supported model](https://platform.claude.com/docs/en/about-claude/models/migration-guide) or use the top-level `system` field instead.

**For Converse API users:** the Converse API accepts system instructions through its top-level [`system` parameter](https://docs.aws.amazon.com/bedrock/latest/APIReference/API_runtime_Converse.html). To add system instructions mid-conversation, use the InvokeModel API.

#### Per-message effort

In an InvokeModel request, a `role: "system"` message can set `output_config.effort` to [change effort mid-conversation](https://platform.claude.com/docs/en/build-with-claude/effort-per-message). Per-message effort is in beta, and the request needs both of the following:

* The `mid-conversation-output-config-2026-07-01` beta, sent as shown in [Send a beta through InvokeModel](https://platform.claude.com/docs/en/build-with-claude/claude-on-amazon-bedrock-legacy#send-a-beta-through-invoke-model)
* A model listed for Amazon Bedrock (`bedrock-runtime`) in [Availability of per-message effort](https://platform.claude.com/docs/en/build-with-claude/effort-per-message#feature-availability)

If either is missing, the request can return the 400 error `messages.N.output_config: Extra inputs are not permitted`. `N` is the index of the `system` message in `messages`.

### Compaction on demand on Bedrock

[Compaction on demand](https://platform.claude.com/docs/en/build-with-claude/compaction-on-demand) is in beta. To use it, call the InvokeModel API, not the Converse API. For the supported models, see the entry for Amazon Bedrock (`bedrock-runtime`) in [Availability of compaction on demand](https://platform.claude.com/docs/en/build-with-claude/compaction-on-demand#feature-availability).

The request in [Send a beta through InvokeModel](https://platform.claude.com/docs/en/build-with-claude/claude-on-amazon-bedrock-legacy#send-a-beta-through-invoke-model) asks for a summary, and the response holds one `compaction` content block. Send the `compact-2026-09-04` beta the same way on every later request that includes that block. For the response and where the block goes next, see [Request a summary](https://platform.claude.com/docs/en/build-with-claude/compaction-on-demand#request-a-summary) and [Continue from the summary](https://platform.claude.com/docs/en/build-with-claude/compaction-on-demand#continue-from-the-summary) on the Compaction on demand page.

### Context window

On `bedrock-runtime`, Claude 4.6 and later models have a [1M-token context window](https://platform.claude.com/docs/en/build-with-claude/context-windows). Claude Opus 4.5, Claude Opus 4.1, Claude Sonnet 4.5, and Claude Haiku 4.5 have a 200k-token context window.

Bedrock limits request payloads to 20 MB. When sending large documents or many images, you might reach this limit before the token limit.

## Global versus regional endpoints

Bedrock offers two endpoint types:

* **Global endpoints:** Dynamic routing for maximum availability
* **Regional endpoints:** Guaranteed data routing through specific geographic regions

The table in [API model IDs](https://platform.claude.com/docs/en/build-with-claude/claude-on-amazon-bedrock-legacy#api-model-ids) shows which endpoint types each model offers. The `global` prefix is the global endpoint. The other prefixes are regional endpoints, each named for its geography, such as `au` for Australia and `jp` for Japan.

### When to use each option

**Global endpoints (recommended):**

* Provide maximum availability and uptime
* Dynamically route requests to regions with available capacity
* Carry no pricing premium
* Work best for applications where data residency is flexible

**Regional endpoints (CRIS):**

* Route traffic through specific geographic regions
* Are required for data residency and compliance requirements
* Carry a 10 percent [pricing premium](https://platform.claude.com/docs/en/about-claude/pricing#cloud-platform-pricing) over global endpoints on Claude 4.5 and later models outside AWS GovCloud

### Implementation

**Using global endpoints:**

To use global endpoints, add the `global.` prefix to the base model ID:

<Tabs>
  <Tab title="cURL">
    To set the credential variables, see [Making requests](https://platform.claude.com/docs/en/build-with-claude/claude-on-amazon-bedrock-legacy#making-requests).

    ```bash
    curl https://bedrock-runtime.us-west-2.amazonaws.com/model/global.anthropic.claude-opus-5-6/invoke \
      --aws-sigv4 "aws:amz:us-west-2:bedrock" \
      -u "$AWS_ACCESS_KEY_ID:$AWS_SECRET_ACCESS_KEY" \
      -H "x-amz-security-token: $AWS_SESSION_TOKEN" \
      -H "content-type: application/json" \
      -d '{
        "anthropic_version": "bedrock-2023-05-31",
        "max_tokens": 1024,
        "messages": [{"role": "user", "content": "Hello, world"}]
      }'
    ```
  </Tab>

  <Tab title="CLI">
    For the settings to leave unset and the models that need an earlier API version, see [Making requests](https://platform.claude.com/docs/en/build-with-claude/claude-on-amazon-bedrock-legacy#making-requests).

    ```bash
    ANTHROPIC_BEDROCK_REGION=us-west-2 ant messages create \
      --model global.anthropic.claude-opus-5-6 \
      --max-tokens 1024 \
      --message '{role: user, content: "Hello, world"}'
    ```
  </Tab>

  <Tab title="Python">
    ```python
    from anthropic import AnthropicBedrock

    client = AnthropicBedrock(aws_region="us-west-2")

    message = client.messages.create(
        model="global.anthropic.claude-opus-4-6-v1",
        max_tokens=256,
        messages=[{"role": "user", "content": "Hello, world"}],
    )
    ```
  </Tab>

  <Tab title="TypeScript">
    ```typescript
    import AnthropicBedrock from "@anthropic-ai/bedrock-sdk";

    const client = new AnthropicBedrock({
      awsRegion: "us-west-2"
    });

    const message = await client.messages.create({
      model: "global.anthropic.claude-opus-4-6-v1",
      max_tokens: 256,
      messages: [{ role: "user", content: "Hello, world" }]
    });
    ```
  </Tab>

  <Tab title="C#">
    ```csharp
    using Anthropic.Bedrock;
    using Anthropic.Models.Messages;

    // C# Bedrock client uses model IDs with region prefix for global routing
    AnthropicBedrockClient client = new(
        await AnthropicBedrockCredentialsHelper.FromEnv()
        ?? throw new InvalidOperationException("AWS credentials not configured.")
    );

    var response = await client.Messages.Create(new MessageCreateParams
    {
        // Use "global." prefix for global cross-region inference
        Model = "global.anthropic.claude-opus-4-6-v1",
        MaxTokens = 256,
        Messages = [new() { Role = Role.User, Content = "Hello, world" }],
    });
    ```
  </Tab>

  <Tab title="Go">
    ```go
    import (
    	"context"

    	"github.com/anthropics/anthropic-sdk-go"
    	"github.com/anthropics/anthropic-sdk-go/bedrock"
    )
    // ...
    	// Uses default AWS credential provider chain
    	client := anthropic.NewClient(
    		bedrock.WithLoadDefaultConfig(context.Background()),
    	)

    	message, _ := client.Messages.New(context.Background(), anthropic.MessageNewParams{
    		Model:     "global.anthropic.claude-opus-4-6-v1",
    		MaxTokens: 256,
    		Messages: []anthropic.MessageParam{
    			anthropic.NewUserMessage(anthropic.NewTextBlock("Hello, world")),
    		},
    	})
    ```
  </Tab>

  <Tab title="Java">
    ```java
    import com.anthropic.bedrock.backends.BedrockBackend;
    import com.anthropic.client.AnthropicClient;
    import com.anthropic.client.okhttp.AnthropicOkHttpClient;
    import com.anthropic.models.messages.MessageCreateParams;

    void main() {
        // Uses default AWS credential provider chain
        AnthropicClient client = AnthropicOkHttpClient.builder()
            .backend(BedrockBackend.fromEnv())
            .build();

        var message = client
            .messages()
            .create(
                MessageCreateParams.builder()
                    .model("global.anthropic.claude-opus-4-6-v1")
                    .maxTokens(256)
                    .addUserMessage("Hello, world")
                    .build()
            );
    }
    ```
  </Tab>

  <Tab title="PHP">
    ```php
    <?php

    use Anthropic\Bedrock;

    $client = Bedrock\Client::fromEnvironment();

    $message = $client->messages->create(
        maxTokens: 256,
        messages: [
            ['role' => 'user', 'content' => 'Hello, world']
        ],
        model: 'global.anthropic.claude-opus-4-6-v1',
    );
    ```
  </Tab>

  <Tab title="Ruby">
    ```ruby
    require "anthropic"

    # Default credentials resolve region from AWS_REGION env var
    client = Anthropic::BedrockClient.new

    message = client.messages.create(
      # Use "global." prefix for global cross-region inference
      model: "global.anthropic.claude-opus-4-6-v1",
      max_tokens: 256,
      messages: [{role: "user", content: "Hello, world"}]
    )
    ```
  </Tab>

  <Tab title="Rust">
    ```rust
    use anthropic::{
        platforms::bedrock,
        types::messages::{MessageCreateParams, MessageParam},
    };

    #[tokio::main]
    async fn main() -> anthropic::Result<()> {
        let client = bedrock::ClientBuilder::from_env()
            .region("us-west-2")
            // Required for models numbered 4.6 or lower
            .default_header("anthropic-version", "bedrock-2023-05-31")
            .build()?;

        let model = "global.anthropic.claude-opus-4-6-v1";
        let question = MessageParam::user("Hello, world");
        let params = MessageCreateParams::builder()
            .model(model)
            .max_tokens(256)
            .messages([question])
            .build();
        let message = client.messages().create(params).await?;
        Ok(())
    }
    ```
  </Tab>
</Tabs>

**Using regional endpoints (CRIS):**

To use regional endpoints, replace the `global.` prefix with a [regional prefix that your model takes](https://platform.claude.com/docs/en/build-with-claude/claude-on-amazon-bedrock-legacy#api-model-ids), such as `us.`. Send the request to an AWS region that the prefix covers, such as `us-west-2` for `us.` or `ap-southeast-2` for `au.`:

<Tabs>
  <Tab title="cURL">
    To set the credential variables, see [Making requests](https://platform.claude.com/docs/en/build-with-claude/claude-on-amazon-bedrock-legacy#making-requests).

    ```bash
    curl https://bedrock-runtime.us-west-2.amazonaws.com/model/us.anthropic.claude-opus-5-6/invoke \
      --aws-sigv4 "aws:amz:us-west-2:bedrock" \
      -u "$AWS_ACCESS_KEY_ID:$AWS_SECRET_ACCESS_KEY" \
      -H "x-amz-security-token: $AWS_SESSION_TOKEN" \
      -H "content-type: application/json" \
      -d '{
        "anthropic_version": "bedrock-2023-05-31",
        "max_tokens": 1024,
        "messages": [{"role": "user", "content": "Hello, world"}]
      }'
    ```
  </Tab>

  <Tab title="CLI">
    For the settings to leave unset and the models that need an earlier API version, see [Making requests](https://platform.claude.com/docs/en/build-with-claude/claude-on-amazon-bedrock-legacy#making-requests).

    ```bash
    ANTHROPIC_BEDROCK_REGION=us-west-2 ant messages create \
      --model us.anthropic.claude-opus-5-6 \
      --max-tokens 1024 \
      --message '{role: user, content: "Hello, world"}'
    ```
  </Tab>

  <Tab title="Python">
    ```python
    from anthropic import AnthropicBedrock

    client = AnthropicBedrock(aws_region="us-west-2")

    # Using US regional endpoint (CRIS)
    message = client.messages.create(
        model="us.anthropic.claude-opus-4-6-v1",  # Regional prefix
        max_tokens=256,
        messages=[{"role": "user", "content": "Hello, world"}],
    )
    ```
  </Tab>

  <Tab title="TypeScript">
    ```typescript
    import AnthropicBedrock from "@anthropic-ai/bedrock-sdk";

    const client = new AnthropicBedrock({
      awsRegion: "us-west-2"
    });

    // Using US regional endpoint (CRIS)
    const message = await client.messages.create({
      model: "us.anthropic.claude-opus-4-6-v1", // Regional prefix
      max_tokens: 256,
      messages: [{ role: "user", content: "Hello, world" }]
    });
    ```
  </Tab>

  <Tab title="C#">
    ```csharp
    using Anthropic.Bedrock;
    using Anthropic.Models.Messages;

    // Default credentials resolve region from AWS_REGION env var
    AnthropicBedrockClient client = new(
        await AnthropicBedrockCredentialsHelper.FromEnv()
        ?? throw new InvalidOperationException("AWS credentials not configured.")
    );

    // Using US regional endpoint (CRIS)
    var response = await client.Messages.Create(new MessageCreateParams
    {
        Model = "us.anthropic.claude-opus-4-6-v1", // Regional prefix
        MaxTokens = 256,
        Messages = [new() { Role = Role.User, Content = "Hello, world" }],
    });
    ```
  </Tab>

  <Tab title="Go">
    ```go
    import (
    	"context"

    	"github.com/anthropics/anthropic-sdk-go"
    	"github.com/anthropics/anthropic-sdk-go/bedrock"
    )
    // ...
    	// Uses default AWS credential provider chain
    	client := anthropic.NewClient(
    		bedrock.WithLoadDefaultConfig(context.Background()),
    	)

    	// Using US regional endpoint (CRIS)
    	message, _ := client.Messages.New(context.Background(), anthropic.MessageNewParams{
    		Model:     "us.anthropic.claude-opus-4-6-v1", // Regional prefix
    		MaxTokens: 256,
    		Messages: []anthropic.MessageParam{
    			anthropic.NewUserMessage(anthropic.NewTextBlock("Hello, world")),
    		},
    	})
    ```
  </Tab>

  <Tab title="Java">
    ```java
    import com.anthropic.bedrock.backends.BedrockBackend;
    import com.anthropic.client.AnthropicClient;
    import com.anthropic.client.okhttp.AnthropicOkHttpClient;
    import com.anthropic.models.messages.MessageCreateParams;

    void main() {
        // Uses default AWS credential provider chain
        AnthropicClient client = AnthropicOkHttpClient.builder()
            .backend(BedrockBackend.fromEnv())
            .build();

        // Using US regional endpoint (CRIS)
        var message = client
            .messages()
            .create(
                MessageCreateParams.builder()
                    .model("us.anthropic.claude-opus-4-6-v1") // Regional prefix
                    .maxTokens(256)
                    .addUserMessage("Hello, world")
                    .build()
            );
    }
    ```
  </Tab>

  <Tab title="PHP">
    ```php
    <?php

    use Anthropic\Bedrock;

    $client = Bedrock\Client::fromEnvironment();

    $message = $client->messages->create(
        maxTokens: 256,
        messages: [
            ['role' => 'user', 'content' => 'Hello, world']
        ],
        model: 'us.anthropic.claude-opus-4-6-v1',
    );
    ```
  </Tab>

  <Tab title="Ruby">
    ```ruby
    require "anthropic"

    # Using US regional endpoint (CRIS)
    client = Anthropic::BedrockClient.new(aws_region: "us-west-2")

    message = client.messages.create(
      model: "us.anthropic.claude-opus-4-6-v1", # Regional prefix
      max_tokens: 256,
      messages: [{role: "user", content: "Hello, world"}]
    )
    ```
  </Tab>

  <Tab title="Rust">
    ```rust
    use anthropic::{
        platforms::bedrock,
        types::messages::{MessageCreateParams, MessageParam},
    };

    #[tokio::main]
    async fn main() -> anthropic::Result<()> {
        let client = bedrock::ClientBuilder::from_env()
            .region("us-west-2")
            // Required for models numbered 4.6 or lower
            .default_header("anthropic-version", "bedrock-2023-05-31")
            .build()?;

        // Using US regional endpoint (CRIS)
        let model = "us.anthropic.claude-opus-4-6-v1"; // Regional prefix
        let question = MessageParam::user("Hello, world");
        let params = MessageCreateParams::builder()
            .model(model)
            .max_tokens(256)
            .messages([question])
            .build();
        let message = client.messages().create(params).await?;
        Ok(())
    }
    ```
  </Tab>
</Tabs>

## Additional resources

* **Bedrock pricing:** [Amazon Bedrock pricing page](https://aws.amazon.com/bedrock/pricing/)
* **AWS pricing documentation:** [Bedrock pricing guide](https://docs.aws.amazon.com/bedrock/latest/userguide/bedrock-pricing.html)
* **AWS blog post:** [Introducing Claude Sonnet 4.5 in Amazon Bedrock](https://aws.amazon.com/blogs/aws/introducing-claude-sonnet-4-5-in-amazon-bedrock-anthropics-most-intelligent-model-best-for-coding-and-complex-agents/)
* **Anthropic pricing details:** [Cloud platform pricing](https://platform.claude.com/docs/en/about-claude/pricing#cloud-platform-pricing)