---
title: Claude Platform on AWS
url: https://platform.claude.com/docs/en/build-with-claude/claude-platform-on-aws
description: Access Claude's full platform capabilities through AWS with Anthropic-managed infrastructure.
---

Claude Platform on AWS gives you the full Anthropic platform experience, including the Messages API, Agent Skills, code execution, and beta features, accessible through your AWS account. Unlike [Amazon Bedrock](https://platform.claude.com/docs/en/build-with-claude/claude-in-amazon-bedrock), where AWS operates the inference stack, Anthropic operates Claude Platform on AWS. AWS provides the authentication layer (SigV4 or API key), IAM-based access control, and billing integration through AWS Marketplace.

<Note>
  The SDK supports Claude Platform on AWS.
</Note>

## How the platform integration works

Claude models run on Anthropic-managed infrastructure. This is a commercial integration for billing and access through AWS. Anthropic is the data processor for inference inputs and outputs. AWS processes billing and identity metadata under the marketplace model. Customers using Claude through Claude Platform on AWS are subject to Anthropic’s [data use terms](https://www.anthropic.com/legal).

Anthropic uses AWS infrastructure to process your API requests, run model inference, and store your workspace content (such as prompts, outputs, files, Skills, and batches). For workspaces created before September 18, 2026, 00:00 UTC, Anthropic might process requests, store data, and run inference outside AWS. In either case, subservices might change without notice. Set the [`inference_geo`](https://platform.claude.com/docs/en/build-with-claude/claude-platform-on-aws#data-residency) parameter for each request to pin inference to a specific geography.

### Data retention

Claude Platform on AWS follows the same data retention policy as the first-party Claude API. Zero Data Retention (ZDR) is available on request. Contact your Anthropic account representative to enable it for your organization.

A ZDR arrangement might not apply to every model. [Covered Models](https://platform.claude.com/docs/en/manage-claude/api-and-data-retention#model-specific-data-retention-requirements), including Claude Opus 5.6, require 30-day data retention unless your organization qualifies to use them under ZDR. Ask your account representative whether you qualify. If you don’t qualify, keep workloads that need ZDR on a model without this requirement, or see the [other ways to use a Covered Model](https://platform.claude.com/docs/en/manage-claude/api-and-data-retention#model-specific-data-retention-requirements).

## Claude Platform on AWS versus Amazon Bedrock

Both offerings let you use Claude through AWS, but they differ in architecture, API surface, and feature availability.

| Aspect | Claude Platform on AWS | [Amazon Bedrock (`bedrock-mantle`)](https://platform.claude.com/docs/en/build-with-claude/claude-in-amazon-bedrock) | [Amazon Bedrock (`bedrock-runtime`)](https://platform.claude.com/docs/en/build-with-claude/claude-on-amazon-bedrock-legacy) |
| ----- | ----- | ----- | ----- |
| **Who operates the stack** | Anthropic | AWS | AWS |
| **API surface** | Claude API (`/v1/{endpoint}`) | Messages API at `/anthropic/v1/messages` | Bedrock Converse / InvokeModel |
| **Feature availability** | Typically same-day as Claude API (see [feature limitations](https://platform.claude.com/docs/en/build-with-claude/claude-platform-on-aws#features-not-supported)) | Follows the Amazon Bedrock release schedule | Follows the Amazon Bedrock release schedule |
| **Beta features** | Pass through with `anthropic-beta` headers (see [feature limitations](https://platform.claude.com/docs/en/build-with-claude/claude-platform-on-aws#features-not-supported)) | The beta features Amazon Bedrock supports, through the `anthropic-beta` header | The beta features Amazon Bedrock supports, through the `anthropic_beta` field of the InvokeModel request body |
| **Authentication** | AWS IAM (SigV4) or [Claude Platform on AWS API key](https://platform.claude.com/docs/en/build-with-claude/claude-platform-on-aws#api-key-authentication) | AWS IAM (SigV4) or Amazon Bedrock API key | AWS IAM (SigV4) or Amazon Bedrock API key |
| **Billing** | AWS Marketplace | AWS (native service) | AWS (native service) |
| **Base URL** | `aws-external-anthropic.{region}.api.aws` | `bedrock-mantle.{region}.api.aws` | `bedrock-runtime.{region}.amazonaws.com` |
| **SDK client** | `AnthropicAWS` (typescript: `AnthropicAws`; csharp: `AnthropicAwsClient`; go: `anthropicaws.NewClient()`; java: `AwsBackend`; php: `Anthropic\Aws\Client`; ruby: `Anthropic::AWSClient`; rust: `aws::Client`), in beta | `AnthropicBedrockMantle` | `AnthropicBedrock` / Bedrock SDK |
| **Console** | Claude Console (`platform.claude.com`, access through the AWS Console) | Bedrock Console | Bedrock Console |
| **Rate limits and quotas** | Managed by Anthropic | Managed by AWS | Managed by AWS |
| **Inference data processor** | Anthropic | AWS | AWS |

If you need AWS-operated Claude, see [Claude in Amazon Bedrock](https://platform.claude.com/docs/en/build-with-claude/claude-in-amazon-bedrock). Claude Platform on AWS uses a separate capacity pool from both the first-party Claude API and Amazon Bedrock. You can run workloads on more than one platform and fail over between them.

[AWS PrivateLink](https://docs.aws.amazon.com/vpc/latest/privatelink/what-is-privatelink.html) is supported for connecting your VPC to the Claude Platform on AWS endpoint (see [Connect through AWS PrivateLink](https://platform.claude.com/docs/en/build-with-claude/claude-platform-on-aws#connect-through-aws-privatelink)).

**When to choose Bedrock:** Some organizations in regulated industries require FedRAMP High or need AWS to be the sole data processor. These organizations should use [Claude in Amazon Bedrock](https://platform.claude.com/docs/en/build-with-claude/claude-in-amazon-bedrock). Bedrock runs entirely on AWS-controlled infrastructure with AWS as the operating party.

**Which offering are you using?** Claude is available through several distinct products:

* **Claude Platform on AWS (this page):** The Claude API platform billed through AWS Marketplace. Managed in the [Claude Console](https://platform.claude.com/docs/en/build-with-claude/claude-platform-on-aws#using-the-claude-console) and the AWS Console.
* **[Claude in Amazon Bedrock](https://platform.claude.com/docs/en/build-with-claude/claude-in-amazon-bedrock):** An AWS-native service. Managed in the Amazon Bedrock console and billed as AWS service usage.
* **Claude Enterprise procured through AWS Marketplace:** A [claude.ai](https://claude.ai) plan (the Claude chat product), not an API platform. Managed at claude.ai, and its account and migration behavior differ from what this page describes. See the [Claude Help Center](https://support.claude.com).
* **Direct Anthropic accounts:** The first-party Claude API and claude.ai plans billed by Anthropic. Managed in the Claude Console and at claude.ai.

## Set up your account

Setting up Claude Platform on AWS takes four phases: sign up on the AWS Console service page, complete your Anthropic organization setup, note your workspace ID, and sign in to the Claude Console.

<Note>
  Signing up through the AWS Console provisions a new Anthropic organization tied to your AWS account. This organization is separate from any existing organizations your company has with Anthropic, including Claude Enterprise organizations procured through AWS Marketplace. API keys, workspaces, and Claude Console settings from a first-party Anthropic organization don’t carry over.

  If you have an existing Amazon Bedrock private offer, contact your Anthropic or AWS account representative before signing up so your discount applies from your first request. Discounts cannot be applied retroactively to usage incurred before your private offer is accepted. See [Private offers](https://platform.claude.com/docs/en/about-claude/pricing#private-offers).
</Note>

<Steps>
  <Step title="Sign up in the AWS Console">
    1. Open the [AWS Console](https://console.aws.amazon.com/) and navigate to the **Claude Platform on AWS** service page.
    2. Click **Sign up**.
    3. On the Sign-up page, review the terms (Anthropic’s End User License Agreement, the AWS Privacy Notice, and the AWS Customer Agreement) and select the agreement checkbox.
    4. Click **Continue**.

    The page shows a **Sign-up in progress** banner. Stay on the page. Sign-up takes a few minutes while AWS handles the AWS Marketplace subscription for you, then redirects you automatically.

    If your organization has a private offer from Anthropic, the Console looks it up and prompts you to accept it in AWS Marketplace. See [Private offers](https://platform.claude.com/docs/en/about-claude/pricing#private-offers) for details.

    <Note>
      When you use Claude Platform on AWS, Anthropic processes and stores your content (such as prompts and outputs) on AWS infrastructure. For workspaces created before September 18, 2026, 00:00 UTC, Anthropic might process and store that content outside AWS. Anthropic’s [data use policies](https://www.anthropic.com/legal) describe how content and metadata are processed and stored.
    </Note>
  </Step>

  <Step title="Set up your Anthropic organization">
    After sign-up completes, you’re redirected to `platform.claude.com/partner-signup`.

    1. Enter the email address of your organization’s owner and click **Get started**.
    2. Check that email inbox for a setup link and follow it. If your browser shows a **Signed in as a different account** page, click **Log out and continue**.
    3. Complete the organization details form (organization name, entity type, country, intended use) and click **Complete setup**.

    Completing setup creates your Anthropic organization and accepts Anthropic’s Commercial Terms of Service and Usage Policy. The AWS Console service page now shows a sidebar with **Home**, **API keys**, **Quickstart**, and **Workspaces**.
  </Step>

  <Step title="Create your workspace and note its ID">
    After you complete setup, the AWS Console prompts you to create a workspace. See [Workspace scoping](https://platform.claude.com/docs/en/build-with-claude/claude-platform-on-aws#workspace-scoping) for details on region binding and IAM resource scoping, and [Managing workspaces](https://platform.claude.com/docs/en/build-with-claude/claude-platform-on-aws#managing-workspaces) for creating additional workspaces.

    Find the workspace ID under **Workspaces** on the AWS Console **Claude Platform on AWS** service page or in the [Claude Console](https://platform.claude.com/docs/en/build-with-claude/claude-platform-on-aws#using-the-claude-console). Workspace IDs use the format `wrkspc_` followed by an alphanumeric identifier.
  </Step>

  <Step title="Sign in to the Claude Console">
    Access to the Claude Console is federated through AWS IAM:

    1. Assume an IAM role with the `aws-external-anthropic:AssumeConsole` permission. See [Console access](https://platform.claude.com/docs/en/api/claude-platform-on-aws-iam-actions#console-access).
    2. On the **Claude Platform on AWS** service page, select **Admin** or **Developer** and click **Sign in**. The AWS Console issues a JWT and redirects you to `platform.claude.com`. On first sign-in, the platform provisions your Claude Console user just-in-time.

    When you’re signed in through the AWS Console, the Claude Console scopes to your Claude Platform on AWS organization. An **Account managed by AWS** indicator appears in the bottom-left of the Claude Console sidebar.
  </Step>
</Steps>

### Moving from an existing Anthropic organization

Signing up for Claude Platform on AWS always provisions a new Anthropic organization tied to your AWS account. There is no in-place conversion: an existing organization, such as a first-party Claude API organization, can’t become a Claude Platform on AWS organization.

Plan a move from an existing organization as a cutover to a new one:

* **Create the new organization first.** Sign up through the AWS Console (see [Set up your account](https://platform.claude.com/docs/en/build-with-claude/claude-platform-on-aws#set-up-your-account)). If your move involves a private offer, complete sign-up before the offer is accepted: discounts apply from acceptance, not retroactively. See [Private offers](https://platform.claude.com/docs/en/about-claude/pricing#private-offers).
* **Recreate access and configuration.** API keys, workspaces, and Claude Console settings don’t carry over from an existing organization. Create workspaces in the new organization and switch your applications to [Claude Platform on AWS authentication](https://platform.claude.com/docs/en/build-with-claude/claude-platform-on-aws#authentication).
* **Update your integration.** Claude Platform on AWS serves the Claude API (`/v1/{endpoint}`), so request and response shapes are unchanged from the first-party Claude API. What changes is the base URL, the authentication method, and the `anthropic-workspace-id` header on inference and resource requests; see [Making requests](https://platform.claude.com/docs/en/build-with-claude/claude-platform-on-aws#making-requests). Some platform features differ; see [Features not supported](https://platform.claude.com/docs/en/build-with-claude/claude-platform-on-aws#features-not-supported).
* **Cut over on your own schedule.** The new organization is independent of your existing one, and both can serve traffic in parallel. There’s no need for a hard cutover: shift workloads gradually until all of your traffic is on the new organization.

Once the new organization is running, the differences are concentrated in billing and authentication, which are handled through AWS:

* **Billing** moves to AWS Marketplace: usage is billed in Claude Consumption Units rather than prepaid credits (see [Billing](https://platform.claude.com/docs/en/build-with-claude/claude-platform-on-aws#billing)). You set spend limits in the Claude Console (see [Spend limits](https://platform.claude.com/docs/en/build-with-claude/claude-platform-on-aws#spend-limits)). During the transition, billing stays separate: the existing organization keeps its current billing.
* **Authentication and access** move to AWS: requests authenticate with AWS credentials or with API keys generated in the AWS Console, not the Claude Console (see [Authentication](https://platform.claude.com/docs/en/build-with-claude/claude-platform-on-aws#authentication)). You manage organization membership in AWS IAM, not in the Claude Console (see [Available pages](https://platform.claude.com/docs/en/build-with-claude/claude-platform-on-aws#available-pages)). The Anthropic SDK has a separate client class for Claude Platform on AWS (see [Install an SDK](https://platform.claude.com/docs/en/build-with-claude/claude-platform-on-aws#install-an-sdk)).
* **Day-to-day API usage** works the way it does on the first-party Claude API, except where noted in the [feature limitations](https://platform.claude.com/docs/en/build-with-claude/claude-platform-on-aws#features-not-supported). Before shifting production traffic, check your rate limits. New organizations are placed on the Start tier, and you can request higher limits in the Claude Console (see [Rate limits and quotas](https://platform.claude.com/docs/en/build-with-claude/claude-platform-on-aws#rate-limits-and-quotas)).

For Claude Enterprise (claude.ai) organizations, which behave differently, see the [offering comparison](https://platform.claude.com/docs/en/build-with-claude/claude-platform-on-aws#claude-platform-on-aws-vs-amazon-bedrock).

### Troubleshooting account setup

* **“Sign-up failed: Failed to enable OutboundWebIdentityFederation”:** If you see this banner on first submit, click **Continue** again. The IAM enablement can take a moment to take effect.
* **No progress indicator during sign-up:** Sign-up takes a few minutes. The page shows a static **Sign-up in progress** banner without a progress bar while AWS provisions your account.
* **“Signed in as a different account” after following the setup link:** Click **Log out and continue**. The page reauthenticates you with the email address you entered.
* **“Not found” message during sign-in:** This message might appear briefly during redirect. You can dismiss it.
* **Usage page shows no data after your first API call:** Usage data can take a few minutes to appear in the Claude Console.
* **“Outbound web identity federation is disabled” on your first API call:** Enable federation once per account. See [Enable outbound web identity federation](https://platform.claude.com/docs/en/build-with-claude/claude-platform-on-aws#enable-outbound-web-identity-federation).
* **403 `permission_error` that names `sts:GetWebIdentityToken` or `sts:TagGetWebIdentityToken`:** Grant both actions to the IAM principal that the error message names. See [IAM policies](https://platform.claude.com/docs/en/build-with-claude/claude-platform-on-aws#iam-policies).

## Before making API calls

Ensure you have:

1. An active AWS account with a subscription to Claude Platform on AWS (see [Set up your account](https://platform.claude.com/docs/en/build-with-claude/claude-platform-on-aws#set-up-your-account)).
2. The [AWS CLI](https://docs.aws.amazon.com/cli/latest/userguide/cli-chap-welcome.html) installed and configured.
3. **Outbound web identity federation enabled** on your AWS account, a one-time setup step (see [Enable outbound web identity federation](https://platform.claude.com/docs/en/build-with-claude/claude-platform-on-aws#enable-outbound-web-identity-federation)).
4. Your workspace ID (see [Obtain your workspace ID](https://platform.claude.com/docs/en/build-with-claude/claude-platform-on-aws#obtain-your-workspace-id)).
5. IAM permission to call the API: the `aws-external-anthropic:CreateInference` action on your workspace, plus the `sts:GetWebIdentityToken` and `sts:TagGetWebIdentityToken` actions (see [IAM policies](https://platform.claude.com/docs/en/build-with-claude/claude-platform-on-aws#iam-policies)).
6. IAM permission for the `aws-external-anthropic:CallWithBearerToken` action if you authenticate with an API key (see [API key authentication](https://platform.claude.com/docs/en/build-with-claude/claude-platform-on-aws#api-key-authentication)).

### Enable outbound web identity federation

The Claude Platform on AWS gateway calls `sts:GetWebIdentityToken` server-side to mint a JWT it forwards to Anthropic. This STS capability is **disabled by default** on every AWS account. Enable it once for each account:

```bash CLI
aws iam enable-outbound-web-identity-federation
```

If the response is `[ERROR] (FeatureEnabled) ... already enabled`, the setting is already on for your account and you can move on. Verify and retrieve your account’s issuer URL:

```bash CLI
aws iam get-outbound-web-identity-federation-info
```

<Warning>
  Without this step, every request returns `"Outbound web identity federation is disabled for your account"`. This is the most common setup error.
</Warning>

### Obtain your workspace ID

You create a workspace from the AWS Console after completing account setup (see [Set up your account](https://platform.claude.com/docs/en/build-with-claude/claude-platform-on-aws#set-up-your-account)). Workspaces are bound to a single AWS region. You can find the workspace ID in the [Claude Console](https://platform.claude.com/docs/en/build-with-claude/claude-platform-on-aws#using-the-claude-console) under **Workspaces** or in the **Workspaces** section of the AWS Console service page.

Set the `ANTHROPIC_AWS_WORKSPACE_ID` and `AWS_REGION` environment variables so the SDK clients read them automatically:

```bash CLI
# Replace these values with your workspace ID and its AWS region
export ANTHROPIC_AWS_WORKSPACE_ID='wrkspc_01AbCdEf23GhIj'
export AWS_REGION='us-west-2'
```

Pass `aws_region` (typescript, php: `awsRegion`; go: `AWSRegion`; java, rust: `.region()`; csharp: `AwsClientOptions.AwsRegion`) when you create the client, or set `AWS_REGION`. All AWS commercial regions are supported. For how the client finds a region, see [Region resolution](https://platform.claude.com/docs/en/build-with-claude/claude-platform-on-aws#region-resolution).

## Authentication

Claude Platform on AWS supports two authentication methods: AWS IAM with Signature Version 4 (SigV4) request signing (primary) and API key authentication. Both use the same base URL and request format.

### SigV4 authentication

SigV4 is the enterprise-native path and integrates with your existing AWS IAM policies, roles, and auditing. Configure AWS credentials using a method that the SDK supports. The [AWS default credential provider chain](https://docs.aws.amazon.com/sdkref/latest/guide/standardized-credentials.html) includes:

* Environment variables (`AWS_ACCESS_KEY_ID`, `AWS_SECRET_ACCESS_KEY`, `AWS_SESSION_TOKEN`)
* Shared credentials file (`~/.aws/credentials`)
* Shared config file (`~/.aws/config`) including SSO and `credential_process`
* Web identity (`AWS_WEB_IDENTITY_TOKEN_FILE` and `AWS_ROLE_ARN`) for IRSA and GitHub Actions
* ECS container credentials
* EC2 instance metadata service (IMDS)

Verify that your credentials are working:

```bash CLI
aws sts get-caller-identity
```

### API key authentication

For simpler integration paths (local development and scripts), you can authenticate with an API key instead of SigV4. Set the `ANTHROPIC_AWS_API_KEY` environment variable or pass `api_key` (typescript, php: `apiKey`; go: `APIKey`; java: `.apiKey()`; csharp: `AwsClientOptions.ApiKey`; rust: `Auth::ApiKey`) when you create the client.

Generate API keys in the **AWS Console** under **Claude Platform on AWS → API keys**. Click **Generate a key**, then copy the key value. Principals that use API keys need the same IAM permissions as principals that sign requests with SigV4, including two STS actions (see [IAM policies](https://platform.claude.com/docs/en/build-with-claude/claude-platform-on-aws#iam-policies)). Also grant the `aws-external-anthropic:CallWithBearerToken` IAM action to the principals that should be allowed to use API key authentication.

<Note>
  API keys for Claude Platform on AWS are managed in the AWS Console, not the Claude Console. Keys created in the standard Claude Console at [platform.claude.com](https://platform.claude.com/) (for first-party API access) don’t work with the Claude Platform on AWS endpoint.
</Note>

#### Short-term API keys

For workloads that need to hand a credential to a separate process (such as an LLM gateway, a serverless function, or a tool that supports bearer-token authentication but not SigV4), generate a short-term API key from your AWS credentials instead of provisioning a long-lived key in the AWS Console.

AWS publishes token-generator libraries for [JavaScript](https://github.com/aws/token-generator-for-aws-external-anthropic-js), [Python](https://github.com/aws/token-generator-for-aws-external-anthropic-python), and [Java](https://github.com/aws/token-generator-for-aws-external-anthropic-java). Each library reads your AWS credentials through the standard provider chain and returns a time-limited token that you send as `Authorization: Bearer <token>`. Token lifetime defaults to 12 hours and is capped at the lesser of your requested duration, your AWS credentials’ expiry, and 12 hours. See the linked repository READMEs for installation and full configuration options.

Pass the generated token to the SDK the same way you’d pass an AWS Console-generated API key:

<CodeGroup exclude="shell, csharp, go, php, ruby">
  ```python Python
  from token_generator_for_aws_external_anthropic import TokenGenerator
  from anthropic import AnthropicAWS

  token = TokenGenerator(region="us-west-2").get_token()

  client = AnthropicAWS(api_key=token, aws_region="us-west-2")
  ```

  ```typescript TypeScript
  import { getTokenProvider } from "@aws/token-generator-for-aws-external-anthropic";
  import AnthropicAws from "@anthropic-ai/aws-sdk";

  const tokenProvider = getTokenProvider({ region: "us-west-2" });
  const token = await tokenProvider();

  const client = new AnthropicAws({ apiKey: token, awsRegion: "us-west-2" });
  ```

  ```java Java
  import software.amazon.awsexternalanthropic.token.TokenGenerator;
  import software.amazon.awssdk.regions.Region;
  import com.anthropic.aws.backends.AwsBackend;
  import com.anthropic.client.AnthropicClient;
  import com.anthropic.client.okhttp.AnthropicOkHttpClient;

  void main() {
      String token = TokenGenerator.builder()
          .region(Region.US_WEST_2)
          .build()
          .getToken();

      AnthropicClient client = AnthropicOkHttpClient.builder()
          .backend(AwsBackend.builder()
              .apiKey(token)
              .region(Region.US_WEST_2)
              .workspaceId(System.getenv("ANTHROPIC_AWS_WORKSPACE_ID"))
              .build())
          .build();
  }
  ```
</CodeGroup>

If you can generate the token locally, your process already has SigV4 credentials, and SigV4 authentication is usually the simpler choice. Use short-term keys when the process making API calls is separate from the process that holds AWS credentials.

The SDK does not refresh short-term keys automatically. When a token expires, generate a new one and construct a new client. The principal whose AWS credentials you use to generate the token needs the permissions described in [API key authentication](https://platform.claude.com/docs/en/build-with-claude/claude-platform-on-aws#api-key-authentication).

### Credential precedence

The platform-specific client resolves authentication in the following order, starting with what you pass when you create it:

1. `api_key` (typescript, php: `apiKey`; go: `APIKey`; java: `.apiKey()`; csharp: `AwsClientOptions.ApiKey`; rust: `Auth::ApiKey`) → `Authorization: Bearer` header
2. `aws_access_key` (typescript, php: `awsAccessKey`; go: `AWSAccessKey`; java: `.awsAccessKey()`; csharp: `AwsClientOptions.AwsAccessKey`; rust: `Auth::provider()`) + `aws_secret_key` (ruby: `aws_secret_access_key`; typescript, php: `awsSecretAccessKey`; go: `AWSSecretAccessKey`; java: `.awsSecretAccessKey()`; csharp: `AwsClientOptions.AwsSecretAccessKey`; rust: `aws_credential_types::Credentials`) → AWS SigV4
3. `aws_profile` (typescript, php: `awsProfile`; go: `AWSProfile`; java: `.awsProfile()`; csharp: `AwsClientOptions.AwsProfile`; rust: `Auth::Profile`) → AWS SigV4 with named profile
4. `ANTHROPIC_AWS_API_KEY` environment variable → `Authorization: Bearer` header
5. Default AWS credential provider chain → AWS SigV4

### Region resolution

If you don’t set `aws_region` (typescript, php: `awsRegion`; go: `AWSRegion`; java, rust: `.region()`; csharp: `AwsClientOptions.AwsRegion`), the client reads `AWS_REGION` from the environment. Every SDK except Java then tries `AWS_DEFAULT_REGION`. The TypeScript and Rust SDKs then check your AWS config file. The Java SDK reads the environment only when you call `AwsBackend.fromEnv()`, which uses the [default AWS Region provider chain](https://docs.aws.amazon.com/sdk-for-java/latest/developer-guide/region-selection.html). That chain also checks your AWS config file and EC2 instance metadata.

The client needs a region to sign requests with SigV4 and to build the base URL. There is no default, so `AnthropicAWS` (typescript: `AnthropicAws`; csharp: `AnthropicAwsClient`; go: `anthropicaws.NewClient()`; java: `AwsBackend`; php: `Anthropic\Aws\Client`; ruby: `Anthropic::AWSClient`; rust: `aws::Client`) fails with an error if it needs a region and can’t find one. With an API key and a base URL in the `ANTHROPIC_AWS_BASE_URL` environment variable, it doesn’t need a region.

## Install an SDK

The [client SDK](https://platform.claude.com/docs/en/cli-sdks-libraries/overview) supports Claude Platform on AWS and provides `AnthropicAWS` (typescript: `AnthropicAws`; csharp: `AnthropicAwsClient`; go: `anthropicaws.NewClient()`; java: `AwsBackend`; php: `Anthropic\Aws\Client`; ruby: `Anthropic::AWSClient`; rust: `aws::Client`), which handles SigV4 signing, region-based base URL construction, and the `anthropic-workspace-id` header.

<Tabs>
  <Tab title="Python">
    ```bash
    pip install -U "anthropic[aws]"
    ```

    <Tip>
      On macOS with Homebrew Python or other externally managed Python environments, `pip install` can fail with a PEP 668 `externally-managed-environment` error. Create and activate a virtual environment first: `python3 -m venv .venv && source .venv/bin/activate`.
    </Tip>
  </Tab>

  <Tab title="TypeScript">
    ```bash
    npm install @anthropic-ai/aws-sdk
    ```
  </Tab>

  <Tab title="C#">
    ```bash
    dotnet add package Anthropic.Aws
    ```
  </Tab>

  <Tab title="Go">
    ```bash
    go get github.com/anthropics/anthropic-sdk-go/v2/aws
    ```
  </Tab>

  <Tab title="Java">
    <Tabs>
      <Tab title="Gradle">
        ```kotlin
        implementation("com.anthropic:anthropic-java:3.27.0")
        implementation("com.anthropic:anthropic-java-aws:3.27.0")
        ```
      </Tab>

      <Tab title="Maven">
        ```xml
        <dependency>
            <groupId>com.anthropic</groupId>
            <artifactId>anthropic-java</artifactId>
            <version>3.27.0</version>
        </dependency>
        <dependency>
            <groupId>com.anthropic</groupId>
            <artifactId>anthropic-java-aws</artifactId>
            <version>3.27.0</version>
        </dependency>
        ```
      </Tab>
    </Tabs>
  </Tab>

  <Tab title="PHP">
    ```bash
    composer require anthropic-ai/sdk aws/aws-sdk-php
    ```
  </Tab>

  <Tab title="Ruby">
    ```bash
    gem install anthropic aws-sdk-core
    ```
  </Tab>

  <Tab title="Rust">
    ```bash
    cargo add anthropic --features aws
    cargo add tokio --features macros,rt-multi-thread
    ```
  </Tab>
</Tabs>

<Note>
  The SDK client for Claude Platform on AWS is in beta.
</Note>

## Available models

The following models are available on Claude Platform on AWS:

| Model | Model ID |
| :---- | :---- |
| Claude Fable 5.2 | `claude-fable-5-2` |
| Claude Fable 5.1 | `claude-fable-5-1` |
| Claude Fable 5 | `claude-fable-5` |
| Claude Opus 5.6 | `claude-opus-5-6` |
| Claude Opus 5.5 | `claude-opus-5-5` |
| Claude Opus 5 | `claude-opus-5` |
| Claude Opus 4.8 | `claude-opus-4-8` |
| Claude Opus 4.7 | `claude-opus-4-7` |
| Claude Opus 4.6 | `claude-opus-4-6` |
| Claude Opus 4.5 ([deprecated](https://platform.claude.com/docs/en/about-claude/model-deprecations)) | `claude-opus-4-5` |
| Claude Sonnet 5.6 | `claude-sonnet-5-6` |
| Claude Sonnet 5.5 | `claude-sonnet-5-5` |
| Claude Sonnet 5 | `claude-sonnet-5` |
| Claude Sonnet 4.6 | `claude-sonnet-4-6` |
| Claude Haiku 5.5 | `claude-haiku-5-5` |
| Claude Haiku 4.5 | `claude-haiku-4-5` |

Model IDs are identical to the first-party Claude API. There are no Bedrock-style ARNs or `anthropic.` prefixes.

New models typically launch on Claude Platform on AWS the same day as the first-party Claude API.

Claude Platform on AWS follows the first-party Claude API’s lifecycle schedule. For deprecation and retirement dates, see [Model deprecations](https://platform.claude.com/docs/en/about-claude/model-deprecations).

Let Claude Code migrate your code to a newer model

```text
/claude-api migrate this project to the latest Claude Opus model
```

## Making requests

Claude Platform on AWS uses the same API endpoints as the first-party Claude API. The differences are the base URL, the authentication method, and the `anthropic-workspace-id` header, which identifies the [workspace](https://platform.claude.com/docs/en/build-with-claude/claude-platform-on-aws#workspaces) a request targets. The header is required on inference and resource requests, such as calls to the Messages API, Models API, Files API, and Claude Managed Agents endpoints. Requests to the [Admin API](https://platform.claude.com/docs/en/manage-claude/admin-api) don’t require it.

Before running these examples, complete the steps in [Before making API calls](https://platform.claude.com/docs/en/build-with-claude/claude-platform-on-aws#before-making-api-calls). If you have a Zero Data Retention (ZDR) arrangement, [check that it applies to Claude Opus 5.6](https://platform.claude.com/docs/en/build-with-claude/claude-platform-on-aws#data-retention) before you call that model.

<CodeGroup>
  ```bash cURL
  # Replace us-west-2 with your AWS region in both the URL and --aws-sigv4
  # Omit the x-amz-security-token header if you use long-term IAM user credentials
  curl "https://aws-external-anthropic.us-west-2.api.aws/v1/messages" \
    --aws-sigv4 "aws:amz:us-west-2:aws-external-anthropic" \
    -u "$AWS_ACCESS_KEY_ID:$AWS_SECRET_ACCESS_KEY" \
    -H "x-amz-security-token: $AWS_SESSION_TOKEN" \
    -H "content-type: application/json" \
    -H "anthropic-version: 2026-10-21" \
    -H "anthropic-workspace-id: $ANTHROPIC_AWS_WORKSPACE_ID" \
    -d '{
      "model": "claude-opus-5-6",
      "max_tokens": 1024,
      "messages": [
        {"role": "user", "content": "Hello!"}
      ]
    }'
  ```

  ```bash CLI
  # Replace us-west-2 with your AWS region
  # ant reads ANTHROPIC_API_KEY. Generate a key in the AWS Console
  # (see API key authentication).
  export ANTHROPIC_API_KEY="YOUR_AWS_API_KEY"

  ant messages create \
    --base-url https://aws-external-anthropic.us-west-2.api.aws \
    --workspace-id "$ANTHROPIC_AWS_WORKSPACE_ID" \
    --model claude-opus-5-6 \
    --max-tokens 1024 \
    --message '{role: user, content: "Hello!"}'
  ```

  ```python Python
  from anthropic import AnthropicAWS

  client = AnthropicAWS()

  message = client.messages.create(
      model="claude-opus-5-6",
      max_tokens=1024,
      messages=[{"role": "user", "content": "Hello!"}],
  )
  print(message)
  ```

  ```typescript TypeScript
  import AnthropicAws from "@anthropic-ai/aws-sdk";

  const client = new AnthropicAws();

  const message = await client.messages.create({
    model: "claude-opus-5-6",
    max_tokens: 1024,
    messages: [{ role: "user", content: "Hello!" }]
  });
  console.log(message);
  ```

  ```csharp C#
  using Anthropic;
  using Anthropic.Aws;
  using Anthropic.Models.Messages;

  var client = new AnthropicAwsClient();

  var message = await client.Messages.Create(new()
  {
      Model = Model.ClaudeOpus5_6,
      MaxTokens = 1024,
      Messages = [new UserMessageParam { Content = "Hello!" }]
  });

  Console.WriteLine(message);
  ```

  ```go Go
  client, err := anthropicaws.NewClient(context.Background(), anthropicaws.ClientConfig{})
  if err != nil {
  	panic(err)
  }

  message, err := client.Messages.New(context.Background(), anthropic.MessageNewParams{
  	Model:     anthropic.ModelClaudeOpus5_6,
  	MaxTokens: 1024,
  	Messages: []anthropic.MessageParam{
  		anthropic.NewUserMessage(anthropic.NewTextBlock("Hello!")),
  	},
  })
  if err != nil {
  	panic(err)
  }

  fmt.Println(message)
  ```

  ```java Java
  import com.anthropic.aws.backends.AwsBackend;
  import com.anthropic.client.AnthropicClient;
  import com.anthropic.client.okhttp.AnthropicOkHttpClient;
  import com.anthropic.models.messages.Message;
  import com.anthropic.models.messages.MessageCreateParams;
  import com.anthropic.models.messages.Model;

  void main() {
      AnthropicClient client = AnthropicOkHttpClient.builder()
          .backend(AwsBackend.fromEnv())
          .build();

      Message message = client.messages().create(
          MessageCreateParams.builder()
              .model(Model.CLAUDE_OPUS_5_6)
              .maxTokens(1024)
              .addUserMessage("Hello!")
              .build()
      );

      IO.println(message);
  }
  ```

  ```php PHP
  use Anthropic\Aws\Client;
  use Anthropic\Messages\Model;

  $client = new Client();

  $message = $client->messages->create(
      model: Model::CLAUDE_OPUS_5_6,
      maxTokens: 1024,
      messages: [['role' => 'user', 'content' => 'Hello!']],
  );

  echo $message;
  ```

  ```ruby Ruby
  require "anthropic"

  client = Anthropic::AWSClient.new

  message = client.messages.create(
    model: Anthropic::Model::CLAUDE_OPUS_5_6,
    max_tokens: 1024,
    messages: [{ role: "user", content: "Hello!" }]
  )

  puts message
  ```

  ```rust Rust
  use anthropic::{
      platforms::aws,
      types::messages::{MessageCreateParams, MessageParam, Model},
  };

  let client = aws::Client::from_env()?;

  let question = MessageParam::user("Hello!");
  let params = MessageCreateParams::new(Model::ClaudeOpus5_6, [question], 1024);
  let message = client.messages().create(params).await?;
  println!("{message:#?}");
  ```
</CodeGroup>

The client reads `AWS_REGION` and `ANTHROPIC_AWS_WORKSPACE_ID` from the environment. You can override either by passing `aws_region` (typescript, php: `awsRegion`; go: `AWSRegion`; java, rust: `.region()`; csharp: `AwsClientOptions.AwsRegion`) or `workspace_id` (typescript, php: `workspaceId`; go: `WorkspaceID`; java: `.workspaceId()`; csharp: `AwsClientOptions.WorkspaceId`; rust: `.workspace_id()`) when you create the client. The client fails with an error if it can’t find the workspace ID, or if it needs a region and can’t find one.

<Note>
  The `x-amz-security-token` header (cURL) is only required for temporary credentials such as IAM roles, SSO, or STS. Omit it when using long-term IAM user credentials. The SDK clients handle this automatically based on the credential source.
</Note>

The `--aws-sigv4` value follows the format `aws:amz:<region>:<service>`. The SigV4 service name is `aws-external-anthropic`, and the region must match the region in your endpoint URL. A mismatch in either produces a generic signature-rejection error rather than a specific diagnostic.

### Context window

Context-window sizes on Claude Platform on AWS are identical to the first-party Claude API. See [Context windows](https://platform.claude.com/docs/en/build-with-claude/context-windows) for per-model limits.

### Connect through AWS PrivateLink

To connect your VPC to the Claude Platform on AWS endpoint through AWS PrivateLink, create an interface VPC endpoint in your workspace’s AWS region. For the procedure, see [Access an AWS service using an interface VPC endpoint](https://docs.aws.amazon.com/vpc/latest/privatelink/create-interface-endpoint.html) in the AWS documentation.

The endpoint service name follows this format:

```text wrap
com.amazonaws.{region}.aws-external-anthropic
```

For example:

```text wrap
com.amazonaws.us-east-2.aws-external-anthropic
```

The endpoint service name is a different string from the hostname in the base URL, `aws-external-anthropic.{region}.api.aws`. That hostname is the service’s private DNS name. With private DNS enabled on the interface endpoint, it resolves to that endpoint inside your VPC. The SDK client and cURL requests keep the same base URL.

## Feature support

Claude Platform on AWS uses Claude API endpoints directly, which means you get full feature parity with the first-party Claude API (except where noted in the [feature limitations](https://platform.claude.com/docs/en/build-with-claude/claude-platform-on-aws#features-not-supported)):

* **Feature access:** Because Anthropic operates both platforms, most new features and beta headers become available on Claude Platform on AWS without a separate integration step. See [feature limitations](https://platform.claude.com/docs/en/build-with-claude/claude-platform-on-aws#features-not-supported) for exceptions.
* **Beta features:** Pass the standard `anthropic-beta` header to access beta features, as you would with the Claude API.
* **Agent Skills:** Use pre-built and custom [Agent Skills](https://platform.claude.com/docs/en/agents-and-tools/agent-skills/overview) with the same `container.skills` parameter as the Claude API. All pre-built Skills (PowerPoint, Excel, Word, PDF) work without extra setup.
* **Code execution:** Run code in Anthropic’s managed sandbox using the [code execution tool](https://platform.claude.com/docs/en/agents-and-tools/tool-use/code-execution-tool).
* **Tool use:** All [tool use capabilities](https://platform.claude.com/docs/en/agents-and-tools/tool-use/overview) are available.
* **Thinking:** [Adaptive thinking](https://platform.claude.com/docs/en/build-with-claude/thinking), the [effort parameter](https://platform.claude.com/docs/en/build-with-claude/effort), and, on the models that support it, [extended thinking](https://platform.claude.com/docs/en/build-with-claude/extended-thinking) work with the same parameters as the Claude API.
* **Streaming:** Full SSE streaming support for real-time responses.
* **Batch processing:** Submit batch requests for high-throughput workloads.
* **Prompt caching:** Cache tools, system prompts, and message history to reduce latency and cost. All prompt caching capabilities (5-minute TTL, 1-hour TTL, and automatic caching) are available.
* **Files API:** Upload and reference files across requests.
* **Customer-managed encryption keys (CMEK):** [CMEK](https://platform.claude.com/docs/en/manage-claude/cmek) is available with [AWS KMS](https://platform.claude.com/docs/en/manage-claude/cmek-aws-kms) keys only. Google Cloud KMS and Azure Key Vault keys cannot be registered. The key must be a single-region KMS key in the same AWS account and region as the workspace it is attached to, and its key policy must grant access to the `aws-external-anthropic.amazonaws.com` service principal; see [Set up CMEK on Claude Platform on AWS](https://platform.claude.com/docs/en/manage-claude/cmek-claude-platform-on-aws). Register and attach keys in the [Claude Console](https://platform.claude.com/docs/en/build-with-claude/claude-platform-on-aws#using-the-claude-console); the external key endpoints are also available, authorized through [IAM actions](https://platform.claude.com/docs/en/api/claude-platform-on-aws-iam-actions#encryption-keys). There is no separate validation step: the key is implicitly validated when you attach it to a workspace (the attach call performs an encrypt/decrypt round), so a key policy problem surfaces at attach time rather than at registration.
* **Compliance API:** With the Admin role and the `UpdateComplianceSettings` IAM action, you can turn on the [Compliance API](https://platform.claude.com/docs/en/manage-claude/compliance-api) in the [Claude Console](https://platform.claude.com/docs/en/build-with-claude/claude-platform-on-aws#using-the-claude-console). After it’s on, you can read its [Activity Feed](https://platform.claude.com/docs/en/manage-claude/compliance-activity-feed) and use the [Safety Cases API](https://platform.claude.com/docs/en/manage-claude/enterprise-frontier-safeguards/safety-cases-api?cloud=aws#get-access) with AWS credentials. The Safety Cases API is in beta. See [Set up the Compliance API](https://platform.claude.com/docs/en/manage-claude/compliance-api-access#set-up-the-compliance-api).

See the [comparison table](https://platform.claude.com/docs/en/build-with-claude/claude-platform-on-aws#claude-platform-on-aws-vs-amazon-bedrock) for feature-availability differences from Amazon Bedrock.

### Claude Managed Agents

[Claude Managed Agents](https://platform.claude.com/docs/en/managed-agents/overview) is available on Claude Platform on AWS, including [agents](https://platform.claude.com/docs/en/managed-agents/agent-setup), [environments](https://platform.claude.com/docs/en/managed-agents/environments), [sessions](https://platform.claude.com/docs/en/managed-agents/sessions), [scheduled deployments](https://platform.claude.com/docs/en/managed-agents/scheduled-deployments), [credential vaults](https://platform.claude.com/docs/en/managed-agents/vaults), [memory stores](https://platform.claude.com/docs/en/managed-agents/memory), [webhooks](https://platform.claude.com/docs/en/managed-agents/webhooks), [multiagent orchestration](https://platform.claude.com/docs/en/managed-agents/multiagent-orchestration), and [self-hosted sandboxes](https://platform.claude.com/docs/en/managed-agents/self-hosted-sandboxes).

Sessions and self-hosted workers on Claude Platform on AWS differ from first-party Claude Managed Agents in three ways:

* **Autonomous-session reauthentication:** A session can run autonomously, without any [user events](https://platform.claude.com/docs/en/managed-agents/reference#event-types), for up to 6 hours. After 6 hours, the session requires reauthentication before it continues. To reauthenticate, send any user-role event to the session (see [Session event stream](https://platform.claude.com/docs/en/managed-agents/events-and-streaming)).
* **[Memory stores in self-hosted sandboxes](https://platform.claude.com/docs/en/managed-agents/self-hosted-sandboxes-memory):** A session that runs on a self-hosted environment cannot attach memory stores; a session that includes one is rejected at creation. Sessions on cloud environments attach memory stores as usual. On first-party Claude Managed Agents, sessions on both cloud and self-hosted environments can attach memory stores.
* **[Worker authentication on self-hosted environments](https://platform.claude.com/docs/en/managed-agents/self-hosted-sandboxes#prerequisites):** A worker authenticates with AWS IAM (SigV4) or an [API key generated in the AWS Console](https://platform.claude.com/docs/en/build-with-claude/claude-platform-on-aws#api-key-authentication), not an environment key. Environment keys generated in the Claude Console don’t work with the Claude Platform on AWS endpoint.

### HIPAA readiness

HIPAA readiness is available on Claude Platform on AWS. To enable it in the Claude Console, you need the following:

* **A private offer:** Your organization needs an active [private offer](https://platform.claude.com/docs/en/about-claude/pricing#private-offers) for Claude Platform on AWS. After you accept the offer, the **HIPAA compliance** card in the Claude Console can take a day or more to appear.
* **An organization without ZDR:** If your organization has a Zero Data Retention (ZDR) arrangement, set up a separate organization in another AWS account. The separate organization also needs an active private offer.
* **The Admin role:** [Sign in to the Claude Console](https://platform.claude.com/docs/en/build-with-claude/claude-platform-on-aws#signing-in) with this role.

If your organization doesn’t meet these requirements or the **HIPAA compliance** card still doesn’t appear, contact your Anthropic account representative or the [Anthropic sales team](https://claude.com/contact-sales).

HIPAA readiness applies to your whole organization, and it doesn’t carry over from another Anthropic organization. Before you enable it, check the [feature eligibility table](https://platform.claude.com/docs/en/manage-claude/api-and-data-retention#feature-eligibility) and [What HIPAA readiness does not cover](https://platform.claude.com/docs/en/manage-claude/api-and-data-retention#what-hipaa-readiness-does-not-cover). For requirements, covered features, and what to confirm with your Anthropic account representative, see the [HIPAA Implementation Guide](https://trust.anthropic.com/resources).

<Warning>
  After you enable HIPAA readiness for your organization, the configuration is permanent. An administrator can’t disable it.
</Warning>

To accept Anthropic’s Business Associate Agreement (BAA), follow the steps in [Enable in the Console (standard BAA)](https://platform.claude.com/docs/en/manage-claude/api-and-data-retention#enable-in-the-console-standard-baa).

When you accept, Anthropic emails a record of your acceptance to the email address entered during [account setup](https://platform.claude.com/docs/en/build-with-claude/claude-platform-on-aws#set-up-your-account). Keep the following in mind:

* **A copy for a second address:** Before you accept, you can enter one more address in the same domain as the account setup address. If the account setup address uses a public email provider, you can’t add a second address.
* **Customer-managed encryption keys:** If any workspace has a [customer-managed encryption key](https://platform.claude.com/docs/en/manage-claude/cmek), Anthropic might not email the record. After you accept, download the BAA from the card instead.

### Features not supported

The following capabilities are not currently available on Claude Platform on AWS:

* **Parts of the Admin API:** For details, see the Claude Platform on AWS part of [Cloud platforms](https://platform.claude.com/docs/en/manage-claude/admin-api#cloud-platforms) on the Admin API page. To manage organization membership, use AWS IAM instead of the Admin API.
* **Workspace member management:** Adding or removing users from individual workspaces is not available. AWS IAM policies on workspace ARNs control access.
* **Claude Code workspace and Claude Code Analytics API:** The Claude Code workspace with automatic rate limits is not available. Claude Code usage appears in the general usage view rather than a dedicated screen.
* **OAuth authentication:** Not supported. Use SigV4 or API key authentication.
* **Fast mode:** Not available on Claude Platform on AWS.
* **Signing in with Claude (beta):** To support [signing in with Claude](https://platform.claude.com/docs/en/manage-claude/oauth-apps/sign-in-with-claude), create your app in an organization on the first-party Claude API instead.
* **OpenAI-compatible API endpoints:** Not available on Claude Platform on AWS.
* **MCP tunnels:** Only MCP servers exposed over the public internet are supported.
* **Linked billing (beta):** [Linked billing](https://platform.claude.com/docs/en/manage-claude/oauth-apps/linked-billing) is not available on Claude Platform on AWS.
* **Workload authorization grants (beta):** [Workload authorization grants](https://platform.claude.com/docs/en/managed-agents/workload-authorization-grants) are not available on Claude Platform on AWS.

## Data residency

Claude Platform on AWS supports the following inference geographies:

* **US:** Inference stays within US data centers. A 1.1x pricing multiplier applies.
* **Global:** Inference can route to any Anthropic-operated data center worldwide. Standard pricing applies.

<Note>
  The AWS region your workspace is bound to controls which gateway endpoint you call and where AWS-side resources (IAM, CloudTrail, billing) are scoped. It does not pin where model inference runs. To pin inference to a specific geography, set `inference_geo` on each request or configure a workspace default.
</Note>

Set the inference geography for each request with the `inference_geo` parameter:

<CodeGroup>
  ```bash cURL
  # Replace us-west-2 with your AWS region in both the URL and --aws-sigv4
  # Omit the x-amz-security-token header if you use long-term IAM user credentials
  curl "https://aws-external-anthropic.us-west-2.api.aws/v1/messages" \
    --aws-sigv4 "aws:amz:us-west-2:aws-external-anthropic" \
    -u "$AWS_ACCESS_KEY_ID:$AWS_SECRET_ACCESS_KEY" \
    -H "x-amz-security-token: $AWS_SESSION_TOKEN" \
    -H "content-type: application/json" \
    -H "anthropic-version: 2026-10-21" \
    -H "anthropic-workspace-id: $ANTHROPIC_AWS_WORKSPACE_ID" \
    -d '{
      "model": "claude-opus-5-6",
      "max_tokens": 1024,
      "inference_geo": "us",
      "messages": [
        {"role": "user", "content": "Hello!"}
      ]
    }'
  ```

  ```bash CLI
  # Replace us-west-2 with your AWS region
  # ant reads ANTHROPIC_API_KEY. Generate a key in the AWS Console
  # (see API key authentication).
  export ANTHROPIC_API_KEY="YOUR_AWS_API_KEY"

  ant messages create \
    --base-url https://aws-external-anthropic.us-west-2.api.aws \
    --workspace-id "$ANTHROPIC_AWS_WORKSPACE_ID" \
    --model claude-opus-5-6 \
    --max-tokens 1024 \
    --inference-geo us \
    --message '{role: user, content: "Hello!"}'
  ```

  ```python Python
  from anthropic import AnthropicAWS

  client = AnthropicAWS()
  message = client.messages.create(
      model="claude-opus-5-6",
      max_tokens=1024,
      inference_geo="us",
      messages=[{"role": "user", "content": "Hello!"}],
  )
  print(message)
  ```

  ```typescript TypeScript
  import AnthropicAws from "@anthropic-ai/aws-sdk";
  const client = new AnthropicAws();
  const message = await client.messages.create({
    model: "claude-opus-5-6",
    max_tokens: 1024,
    inference_geo: "us",
    messages: [{ role: "user", content: "Hello!" }]
  });
  console.log(message);
  ```

  ```csharp C#
  using Anthropic;
  using Anthropic.Aws;
  using Anthropic.Models.Messages;

  var client = new AnthropicAwsClient();

  var message = await client.Messages.Create(new()
  {
      Model = Model.ClaudeOpus5_6,
      MaxTokens = 1024,
      InferenceGeo = "us",
      Messages = [new UserMessageParam { Content = "Hello!" }]
  });

  Console.WriteLine(message);
  ```

  ```go Go
  client, err := anthropicaws.NewClient(context.Background(), anthropicaws.ClientConfig{})
  if err != nil {
  	panic(err)
  }

  message, err := client.Messages.New(context.Background(), anthropic.MessageNewParams{
  	Model:        anthropic.ModelClaudeOpus5_6,
  	MaxTokens:    1024,
  	InferenceGeo: anthropic.String("us"),
  	Messages: []anthropic.MessageParam{
  		anthropic.NewUserMessage(anthropic.NewTextBlock("Hello!")),
  	},
  })
  if err != nil {
  	panic(err)
  }

  fmt.Println(message)
  ```

  ```java Java
  import com.anthropic.aws.backends.AwsBackend;
  import com.anthropic.client.AnthropicClient;
  import com.anthropic.client.okhttp.AnthropicOkHttpClient;
  import com.anthropic.models.messages.Message;
  import com.anthropic.models.messages.MessageCreateParams;
  import com.anthropic.models.messages.Model;

  void main() {
      AnthropicClient client = AnthropicOkHttpClient.builder()
          .backend(AwsBackend.fromEnv())
          .build();

      Message message = client.messages().create(
          MessageCreateParams.builder()
              .model(Model.CLAUDE_OPUS_5_6)
              .maxTokens(1024)
              .inferenceGeo("us")
              .addUserMessage("Hello!")
              .build()
      );

      IO.println(message);
  }
  ```

  ```php PHP
  use Anthropic\Aws\Client;
  use Anthropic\Messages\Model;

  $client = new Client();

  $message = $client->messages->create(
      model: Model::CLAUDE_OPUS_5_6,
      maxTokens: 1024,
      inferenceGeo: 'us',
      messages: [['role' => 'user', 'content' => 'Hello!']],
  );

  echo $message;
  ```

  ```ruby Ruby
  require "anthropic"

  client = Anthropic::AWSClient.new

  message = client.messages.create(
    model: Anthropic::Model::CLAUDE_OPUS_5_6,
    max_tokens: 1024,
    inference_geo: "us",
    messages: [{ role: "user", content: "Hello!" }]
  )

  puts message
  ```

  ```rust Rust
  use anthropic::{
      platforms::aws,
      types::messages::{MessageCreateParams, MessageParam, Model},
  };

  let client = aws::Client::from_env()?;

  let question = MessageParam::user("Hello!");
  let params =
      MessageCreateParams::new(Model::ClaudeOpus5_6, [question], 1024).inference_geo("us");
  let message = client.messages().create(params).await?;
  println!("{message:#?}");
  ```
</CodeGroup>

If you omit `inference_geo`, the request uses the workspace’s `default_inference_geo` if one is configured, otherwise `global`.

The `inference_geo` parameter is supported on Claude 4.6 and later models. Requests with `inference_geo` on earlier models return a 400 error. See [Data residency](https://platform.claude.com/docs/en/manage-claude/data-residency#model-availability) for model availability details.

Workspace-level inference geography controls (`allowed_inference_geos` and `default_inference_geo`) are also available on Claude Platform on AWS. See [Workspace-level restrictions](https://platform.claude.com/docs/en/manage-claude/data-residency#workspace-level-restrictions).

## Workspaces

Inference and resource requests on Claude Platform on AWS target a workspace. You pass the workspace’s ID in the `anthropic-workspace-id` header on these API calls. Workspace IDs use the tagged format `wrkspc_` followed by an alphanumeric identifier (for example, `wrkspc_01AbCdEf23GhIj`). See [Obtain your workspace ID](https://platform.claude.com/docs/en/build-with-claude/claude-platform-on-aws#obtain-your-workspace-id) if you don’t have it yet.

### Workspace scoping

Workspaces are bound to a single AWS region. A workspace created in `us-west-2` can only be accessed through the `us-west-2` endpoint. Usage, quotas, cost, files, batches, and Skills all roll up by workspace, giving you per-region breakdowns in the Claude Console.

Workspaces also serve as the primary IAM resource for Claude Platform on AWS. You grant or deny access to specific workspaces through AWS IAM policies using the workspace ARN. The ARN’s resource segment is the same `wrkspc_`-prefixed ID you pass in the `anthropic-workspace-id` header:

```text wrap
arn:aws:aws-external-anthropic:{region}:{account-id}:workspace/{workspace-id}
```

For example:

```text wrap
arn:aws:aws-external-anthropic:us-west-2:123456789012:workspace/wrkspc_01AbCdEf23GhIj
```

See [IAM policies](https://platform.claude.com/docs/en/build-with-claude/claude-platform-on-aws#iam-policies) for policy examples.

### Managing workspaces

Create additional workspaces, rename a workspace, or archive a workspace from the AWS Console **Workspaces** page or with the [Admin API](https://platform.claude.com/docs/en/manage-claude/admin-api) workspace endpoints. These endpoints don’t require the `anthropic-workspace-id` header. Create and list act on the organization; get, update, and archive take the workspace ID in the URL path. A new workspace is bound to the AWS region of the endpoint you call to create it (see [Workspace scoping](https://platform.claude.com/docs/en/build-with-claude/claude-platform-on-aws#workspace-scoping)). With the Admin role, you can also create, rename, and archive workspaces from the Claude Console **Workspaces** page.

## Using the Claude Console

Claude Platform on AWS uses the standard Claude Console at [platform.claude.com](https://platform.claude.com/). When you sign in from the AWS Console, an **Account managed by AWS** indicator appears in the bottom-left of the Claude Console sidebar, and the Console scopes to your Claude Platform on AWS organization. It provides usage analytics, cost breakdowns, rate limit visibility, workspace management, and pages for managing files, Agent Skills, batch jobs, and Claude Managed Agents resources (agents, sessions, environments, credential vaults, memory stores, and webhooks).

### Signing in

Access to the Claude Console is federated through AWS IAM. See [Set up your account](https://platform.claude.com/docs/en/build-with-claude/claude-platform-on-aws#set-up-your-account) for the full first-time sign-in flow. In short:

1. Assume an IAM role with the `aws-external-anthropic:AssumeConsole` permission. See [Console access](https://platform.claude.com/docs/en/api/claude-platform-on-aws-iam-actions#console-access).
2. Navigate to the Claude Platform on AWS page in the [AWS Console](https://console.aws.amazon.com/).
3. Select **Admin** or **Developer** and click **Sign in**. The AWS Console issues a JWT and redirects you to `platform.claude.com`. On first sign-in, the platform provisions your Claude Console user just-in-time.

Two Claude Console roles are available: **Admin** and **Developer**. The Admin role grants access to all Claude Console pages and settings available for Claude Platform on AWS. The Developer role grants read access to usage, cost, and rate limit information. On pages such as **Workspaces**, **Agents**, and **Credential vaults**, what either role can view and manage depends on the principal’s IAM policies. To limit which role a principal can select, allow `AssumeConsole` only in an IAM statement that has a condition on `aws-external-anthropic:Capability` (`admin` or `developer`). Any other statement that allows it, such as one that allows `aws-external-anthropic:*`, allows both roles.

### Available pages

The **Through AWS gateway** column indicates whether the page reads and writes data through the AWS gateway, where [IAM actions for Claude Platform on AWS](https://platform.claude.com/docs/en/api/claude-platform-on-aws-iam-actions) govern access. Where a page or part of a page doesn’t go through the gateway, its requests reach Anthropic directly and bypass IAM action checks.

| Page | Available | Through AWS gateway | Notes |
| ----- | ----- | ----- | ----- |
| **Usage** | Yes | No | View token usage by model, workspace, and dimension. Data can take a few minutes to appear after a request. |
| **Cost** | Yes | No | View cost breakdowns by model and workspace. AWS Cost Explorer shows the aggregated [Claude Consumption Unit (CCU)](https://platform.claude.com/docs/en/build-with-claude/claude-platform-on-aws#billing) line item. |
| **Rate limits** | Yes | No (except the **Request higher limits** button) | View rate limits. With the Admin role, you can also request higher limits; see [Rate limits and quotas](https://platform.claude.com/docs/en/build-with-claude/claude-platform-on-aws#rate-limits-and-quotas). |
| **Logs** | Yes (Admin role) | No | View per-request metadata such as time, model, workspace, token counts, and status. Log entries do not include prompts or responses. |
| **Workspaces** | Yes | Yes (except spend limits) | View per-region workspaces. With the Admin role, you can also create, rename, and archive workspaces. |
| **Encryption keys** | Yes | Yes | A section of the [Data retention](https://platform.claude.com/data-controls/retention#encryption-keys) page (`platform.claude.com/data-controls/retention`) in the Claude Console, shown while **Organization** is selected in the dropdown menu at the top of the page. Register AWS KMS keys there (Admin role), as described in [Set up CMEK on Claude Platform on AWS](https://platform.claude.com/docs/en/manage-claude/cmek-claude-platform-on-aws). To attach a registered key to a workspace, select the workspace from that dropdown menu, then select the key under **Encryption key**. |
| **HIPAA compliance** | Yes (Admin role) | No | A card in [Data retention in the Claude Console](https://platform.claude.com/data-controls/retention) (`platform.claude.com/data-controls/retention`), for organizations with an active private offer. See [how to enable HIPAA readiness](https://platform.claude.com/docs/en/build-with-claude/claude-platform-on-aws#hipaa-readiness). |
| **Files** | Yes | Yes | View and manage uploaded files. |
| **Skills** | Yes | Yes | View and manage Agent Skills. |
| **Batches** | Yes | Yes | View and manage batch processing jobs. |
| **Agents** | Yes | Yes (except the **Observability** tab) | View and manage agent definitions. An agent’s **Observability** tab shows its session analytics. |
| **Agents overview** | Yes | No (except the list of agents) | View session counts, error rates, and active time for the agents in a workspace. |
| **Sessions** | Yes | Yes | View agent sessions and event history. |
| **Environments** | Yes | Yes | View and manage cloud sandbox configurations for sessions. |
| **Credential vaults** | Yes | Yes | View and manage credential vaults for session authentication. |
| **Memory stores** | Yes | Yes | View and manage persistent agent memory. |
| **Webhooks** | Yes | Yes | View and manage webhook endpoints. |
| **Compliance** | Yes (Admin role) | No (except the **Compliance API** toggle) | Turn on the Compliance API. For the IAM action that the toggle needs, see [Set up the Compliance API](https://platform.claude.com/docs/en/manage-claude/compliance-api-access#set-up-the-compliance-api). |
| **API keys** | No | N/A | Manage API keys in the AWS Console (**Claude Platform on AWS → API keys**). See [API key authentication](https://platform.claude.com/docs/en/build-with-claude/claude-platform-on-aws#api-key-authentication). |
| **Members** | No | N/A | Not applicable. AWS IAM manages access. |
| **Spend limits** | Yes | No | View spend limits. With the Admin role, you can also set monthly limits for your organization and its workspaces; see [Spend limits](https://platform.claude.com/docs/en/build-with-claude/claude-platform-on-aws#spend-limits). AWS Marketplace manages invoicing. View cost breakdowns on the **Cost** page. |
| **Claude Code** | No | N/A | View Claude Code usage on the **Usage** page. |

### Switching organizations

The Claude Console does not support organization switching for Claude Platform on AWS. To access a different organization, sign out and reauthenticate through the AWS Console using the IAM role for that organization’s AWS account.

## Rate limits and quotas

New organizations on Claude Platform on AWS are placed on the Start tier. Anthropic manages rate limits directly, not through AWS quota systems.

Usage tiers are fixed steps: each tier pairs rate limits with a [monthly spend cap](https://platform.claude.com/docs/en/build-with-claude/claude-platform-on-aws#spend-limits), and moving to a higher tier raises both. For tier details and per-model limits, see [Rate limits](https://platform.claude.com/docs/en/api/rate-limits).

Claude Platform on AWS is also subject to [ramp limits](https://platform.claude.com/docs/en/api/rate-limits#ramp-limits), which cap how fast your organization’s token usage on a model can grow.

Organizations on Claude Platform on AWS can move to a higher usage tier automatically as they build a history of paid AWS Marketplace invoices. The badge on the **Rate limits** page shows **Custom tier** for every organization on Claude Platform on AWS, whatever its usage tier.

To request higher limits or a higher tier, use the form in the Claude Console:

1. [Sign in to the Claude Console](https://platform.claude.com/docs/en/build-with-claude/claude-platform-on-aws#signing-in) with the Admin role.

2. Go to [Rate limits in the Claude Console](https://platform.claude.com/spending/rate-limits) (`platform.claude.com/spending/rate-limits`) and click **Request higher limits**.

   <Frame caption="The button is at the top right of the Rate limits page.">
     ![Header of the Rate limits page in the Claude Console, with a Custom tier badge and the Request higher limits button.](https://platform.claude.com/docs/images/rate-limits/request-higher-limits-button.png)
   </Frame>

3. Fill in every field. Rough estimates are fine for the numbers:

   * In **Which models?**, choose the models that need higher limits.
   * Under **Peak tokens per minute**, enter your peak **Input** and **Output** tokens (not daily totals). In **Input**, leave out tokens read from the cache. For most models, they don’t count toward input-token limits (see [Cache-aware ITPM](https://platform.claude.com/docs/en/api/rate-limits#cache-aware-itpm)). The numbers apply to each model you chose. If a model needs different numbers, add them in the next field.
   * In **What are you building, and why do you need higher limits?**, describe your use case and the reason you need higher limits. If you need a higher tier or spend cap, say so here.
   * In **Expected monthly spend**, enter a whole number of US dollars.
   * In **Contact email**, enter one email address for the reply.

   <Frame caption="The form, with an example request.">
     ![Request higher limits form with fields for models, peak tokens per minute, reason, monthly spend, and contact email.](https://platform.claude.com/docs/images/rate-limits/request-higher-limits-form.png)
   </Frame>

4. Click **Send request**.

Anthropic support reviews your request and replies to the contact email address. Your organization can send one request every 24 hours.

**Request higher limits** goes through the [AWS gateway](https://platform.claude.com/docs/en/build-with-claude/claude-platform-on-aws#available-pages), so the IAM principal you sign in with also needs these IAM actions. Both are account-scoped, so grant them with `"Resource": "*"` (see [IAM policies](https://platform.claude.com/docs/en/build-with-claude/claude-platform-on-aws#iam-policies)):

* **See the button:** `aws-external-anthropic:ListAccountRateLimitIncreaseRequests`. Without this action, the page shows **Contact sales** instead, with no error message.
* **Send a request:** `aws-external-anthropic:CreateAccountRateLimitIncreaseRequest`. Without this action, the form shows an error when you send the request.

The `AnthropicFullAccess` managed policy grants both actions. For a different policy, including the other AWS managed policies, read the policy document: each action needs a statement with `"Resource": "*"` that allows it. A statement for workspace ARNs doesn’t grant them, even with a `List*` or `Create*` wildcard.

Your organization can’t use the form if it has HIPAA readiness enabled, a Zero Data Retention (ZDR) arrangement, or [customer-managed encryption keys (CMEK) turned on](https://platform.claude.com/docs/en/manage-claude/cmek#availability). Even with both IAM actions, the page shows **Contact sales**, or the form shows an error when you send the request. Contact your Anthropic account representative or [Anthropic support](https://support.claude.com) with the same details instead.

Any other organization can also contact its account representative or Anthropic support.

## Billing

Claude Platform on AWS bills through [AWS Marketplace](https://aws.amazon.com/marketplace). Usage is denominated in Claude Consumption Units (CCUs), metered hourly, and invoiced monthly in arrears on your AWS bill. CCUs are not prepaid credits. There is no CCU balance or commitment.

For the CCU price, conversion mechanics, discount application, and per-model token rates, see [Claude Platform on AWS pricing](https://platform.claude.com/docs/en/about-claude/pricing#claude-platform-on-aws-pricing).

### Spend limits

The Start, Build, and Scale usage tiers each carry a monthly spend cap; see the [per-tier spend caps](https://platform.claude.com/docs/en/api/rate-limits#spend-limits) for current values. When your organization’s usage for the calendar month reaches its tier’s cap, API requests fail with HTTP 429 (see the [spend-cap error](https://platform.claude.com/docs/en/api/rate-limits#reaching-your-spend-cap)). Retrying doesn’t succeed until 00:00 UTC on the first day of the next month, or until your organization moves to a higher tier. To raise the cap, or to restore access sooner, request a higher tier (see [Rate limits and quotas](https://platform.claude.com/docs/en/build-with-claude/claude-platform-on-aws#rate-limits-and-quotas)).

With the Admin role, you can also set your own monthly spend limits below the cap, in US dollars at list prices. First, [open the Claude Console](https://platform.claude.com/docs/en/build-with-claude/claude-platform-on-aws#using-the-claude-console) and go to [Spend limits in the Claude Console](https://platform.claude.com/spending/spend-limits) (`platform.claude.com/spending/spend-limits`). A limit needs at least one email recipient. Add one to **Email recipients** under **Organization limit**, which covers both kinds of limit. For a workspace limit, a recipient under **Workspace limits** is enough. Then set the limit:

* **Organization spend limit:** Under **Organization limit**, click **Set limit** or **Adjust limit** next to **Monthly spend limit**.
* **Workspace spend limits:** Under **Workspace limits**, select a workspace from the dropdown menu. Then click **Set limit** or **Adjust limit** next to **Monthly spend limit**.

When usage reaches a limit you set, requests fail with HTTP 400 (see the [spend limit error](https://platform.claude.com/docs/en/api/rate-limits#setting-your-own-spend-limit)) until 00:00 UTC on the first day of the next month, or until you raise or remove the limit.

Spend is calculated at list prices and can take about 2 hours to reflect recent usage. As a result, usage can exceed the cap or a limit before requests start failing. The overshoot is billed.

Who gets an email notice depends on what stopped your requests:

* **Tier cap:** Your organization’s **Email recipients** and the email address used at AWS Marketplace sign-up.
* **Organization spend limit:** Your organization’s **Email recipients** only.
* **Workspace spend limit:** The workspace’s **Email recipients**, which you set under **Workspace limits**, or your organization’s if the workspace has none. The AWS Marketplace sign-up address also gets the notice.

Role-based recipients, such as all admins, aren’t available on Claude Platform on AWS.

## Monitoring and logging

AWS CloudTrail can capture all requests that go through the AWS gateway. It can’t capture Claude Console requests that reach Anthropic directly, such as those from the pages marked **No** under **Through AWS gateway** in [Available pages](https://platform.claude.com/docs/en/build-with-claude/claude-platform-on-aws#available-pages). Workspace, external key, telemetry destination, compliance, vault, webhook, and rate limit increase request operations are logged as Management events by default. Inference, batch, file, skill, model, user profile, usage and cost report, and Claude Managed Agents operations (other than vaults and webhooks) are classified as Data events. Data events require explicit data event logging configuration, which incurs additional CloudTrail charges. See the [IAM actions reference](https://platform.claude.com/docs/en/api/claude-platform-on-aws-iam-actions#route-to-action-mapping) for the full event type classification and the [AWS CloudTrail documentation](https://docs.aws.amazon.com/awscloudtrail/latest/userguide/) for configuration details.

### Request IDs

Each response includes two request IDs in the response headers:

* **AWS request ID (`x-amzn-requestid`):** The primary ID, indexed in CloudTrail. Use this when investigating requests through AWS tooling or when contacting AWS support.
* **Anthropic request ID (`request-id`):** The secondary ID. Use this when contacting Anthropic support.

<CodeGroup>
  ```bash cURL
  # Replace us-west-2 with your AWS region in both the URL and --aws-sigv4
  # -i includes the response headers in the output
  # Omit the x-amz-security-token header if you use long-term IAM user credentials
  curl -i "https://aws-external-anthropic.us-west-2.api.aws/v1/messages" \
    --aws-sigv4 "aws:amz:us-west-2:aws-external-anthropic" \
    -u "$AWS_ACCESS_KEY_ID:$AWS_SECRET_ACCESS_KEY" \
    -H "x-amz-security-token: $AWS_SESSION_TOKEN" \
    -H "content-type: application/json" \
    -H "anthropic-version: 2026-10-21" \
    -H "anthropic-workspace-id: $ANTHROPIC_AWS_WORKSPACE_ID" \
    -d '{
      "model": "claude-opus-5-6",
      "max_tokens": 1024,
      "messages": [
        {"role": "user", "content": "Hello!"}
      ]
    }'
  ```

  ```bash CLI
  # Replace us-west-2 with your AWS region
  # ant reads ANTHROPIC_API_KEY. Generate a key in the AWS Console
  # (see API key authentication).
  export ANTHROPIC_API_KEY="YOUR_AWS_API_KEY"

  # --debug prints the HTTP response, including the X-Amzn-Requestid and
  # Request-Id headers, to stderr
  ant --debug messages create \
    --base-url https://aws-external-anthropic.us-west-2.api.aws \
    --workspace-id "$ANTHROPIC_AWS_WORKSPACE_ID" \
    --model claude-opus-5-6 \
    --max-tokens 1024 \
    --message '{role: user, content: "Hello!"}'
  ```

  ```python Python
  from anthropic import AnthropicAWS

  client = AnthropicAWS()

  response = client.messages.with_raw_response.create(
      model="claude-opus-5-6",
      max_tokens=1024,
      messages=[{"role": "user", "content": "Hello!"}],
  )

  print(response.headers.get("x-amzn-requestid"))  # AWS request ID
  print(response.headers.get("request-id"))  # Anthropic request ID

  message = response.parse()
  print(message.content)
  ```

  ```typescript TypeScript
  import AnthropicAws from "@anthropic-ai/aws-sdk";

  const client = new AnthropicAws();

  const { data: message, response } = await client.messages
    .create({
      model: "claude-opus-5-6",
      max_tokens: 1024,
      messages: [{ role: "user", content: "Hello!" }]
    })
    .withResponse();

  console.log(response.headers.get("x-amzn-requestid")); // AWS request ID
  console.log(response.headers.get("request-id")); // Anthropic request ID
  console.log(message.content);
  ```

  ```csharp C#
  using Anthropic;
  using Anthropic.Aws;
  using Anthropic.Models.Messages;

  var client = new AnthropicAwsClient();

  using var response = await client.WithRawResponse.Messages.Create(new()
  {
      Model = Model.ClaudeOpus5_6,
      MaxTokens = 1024,
      Messages = [new UserMessageParam { Content = "Hello!" }]
  });

  Console.WriteLine(response.GetHeaderValues("x-amzn-requestid").First()); // AWS request ID
  Console.WriteLine(response.RequestID); // Anthropic request ID
  Console.WriteLine(await response.Deserialize());
  ```

  ```go Go
  client, err := anthropicaws.NewClient(context.Background(), anthropicaws.ClientConfig{})
  if err != nil {
  	panic(err)
  }

  var response *http.Response
  message, err := client.Messages.New(
  	context.Background(),
  	anthropic.MessageNewParams{
  		Model:     anthropic.ModelClaudeOpus5_6,
  		MaxTokens: 1024,
  		Messages: []anthropic.MessageParam{
  			anthropic.NewUserMessage(anthropic.NewTextBlock("Hello!")),
  		},
  	},
  	option.WithResponseInto(&response),
  )
  if err != nil {
  	panic(err)
  }

  fmt.Println(response.Header.Get("x-amzn-requestid")) // AWS request ID
  fmt.Println(response.Header.Get("request-id"))       // Anthropic request ID
  fmt.Println(message.Content)
  ```

  ```java Java
  import com.anthropic.aws.backends.AwsBackend;
  import com.anthropic.client.AnthropicClient;
  import com.anthropic.client.okhttp.AnthropicOkHttpClient;
  import com.anthropic.core.http.HttpResponseFor;
  import com.anthropic.models.messages.Message;
  import com.anthropic.models.messages.MessageCreateParams;
  import com.anthropic.models.messages.Model;

  void main() {
      AnthropicClient client = AnthropicOkHttpClient.builder()
          .backend(AwsBackend.fromEnv())
          .build();

      HttpResponseFor<Message> response = client.messages().withRawResponse().create(
          MessageCreateParams.builder()
              .model(Model.CLAUDE_OPUS_5_6)
              .maxTokens(1024)
              .addUserMessage("Hello!")
              .build()
      );

      IO.println(response.headers().values("x-amzn-requestid").get(0)); // AWS request ID
      IO.println(response.requestId().orElse(null)); // Anthropic request ID
      IO.println(response.parse().content());
  }
  ```

  ```php PHP
  use Anthropic\Aws\Client;
  use Anthropic\Messages\Model;

  $client = new Client();

  $response = $client->messages->raw->create([
      'model' => Model::CLAUDE_OPUS_5_6,
      'maxTokens' => 1024,
      'messages' => [['role' => 'user', 'content' => 'Hello!']],
  ]);

  echo $response->getHeaderLine('x-amzn-requestid') . "\n"; // AWS request ID
  echo $response->getHeaderLine('request-id') . "\n"; // Anthropic request ID
  echo $response->parse();
  ```

  ```ruby Ruby
  require "anthropic"

  client = Anthropic::AWSClient.new

  # Read response headers in per-request middleware, which receives the
  # raw HTTP response before the SDK parses it
  aws_request_id = nil
  anthropic_request_id = nil
  read_request_ids = lambda do |request, call_next|
    response = call_next.call(request)
    # Keys in response.headers are lowercase
    aws_request_id = response.headers["x-amzn-requestid"]
    anthropic_request_id = response.headers["request-id"]
    response
  end

  message = client.messages.create(
    model: Anthropic::Model::CLAUDE_OPUS_5_6,
    max_tokens: 1024,
    messages: [{ role: "user", content: "Hello!" }],
    request_options: { middleware: [read_request_ids] }
  )

  puts aws_request_id # AWS request ID
  puts anthropic_request_id # Anthropic request ID
  puts message.content
  ```

  ```rust Rust
  use anthropic::{
      platforms::aws,
      types::messages::{MessageCreateParams, MessageParam, Model},
  };

  let client = aws::Client::from_env()?;

  let question = MessageParam::user("Hello!");
  let params = MessageCreateParams::new(Model::ClaudeOpus5_6, [question], 1024);
  let response = client.messages().create(params).with_response().await?;

  let headers = response.headers();
  println!("{:?}", headers.get("x-amzn-requestid")); // AWS request ID
  println!("{:?}", headers.get("request-id")); // Anthropic request ID

  let message = response.into_body();
  println!("{:#?}", message.content);
  ```
</CodeGroup>

Anthropic recommends logging your activity on at least a 30-day rolling basis to understand usage patterns and investigate issues.

<Note>
  AWS CloudTrail is configured within your AWS account. Enabling logging does not provide AWS or Anthropic access to your content beyond what is necessary for billing and service operation.
</Note>

## Migrating from Amazon Bedrock

If you currently use Claude on Bedrock, migrating to Claude Platform on AWS requires changes throughout your integration. SigV4 signing remains supported, but the signing context, base URL, API format, model IDs, SDK client and package, streaming format, request headers, and region availability all change. Claude Platform on AWS also provisions a new Anthropic organization. The following table summarizes the differences.

### What changes

The migration delta depends on which Bedrock integration you’re coming from. The following table shows both [Claude in Amazon Bedrock (`bedrock-mantle`)](https://platform.claude.com/docs/en/build-with-claude/claude-in-amazon-bedrock) (Messages API at `bedrock-mantle.{region}.api.aws`) and [Claude on Amazon Bedrock (`bedrock-runtime`)](https://platform.claude.com/docs/en/build-with-claude/claude-on-amazon-bedrock-legacy) (the InvokeModel and Converse APIs).

| Aspect | From [Amazon Bedrock (`bedrock-mantle`)](https://platform.claude.com/docs/en/build-with-claude/claude-in-amazon-bedrock) | From [Amazon Bedrock (`bedrock-runtime`)](https://platform.claude.com/docs/en/build-with-claude/claude-on-amazon-bedrock-legacy) | To Claude Platform on AWS |
| ----- | ----- | ----- | ----- |
| **Base URL** | `bedrock-mantle.{region}.api.aws` | `bedrock-runtime.{region}.amazonaws.com` | `aws-external-anthropic.{region}.api.aws` |
| **API format** | Messages API at `/anthropic/v1/messages` | Bedrock Converse / InvokeModel | Claude API (`/v1/{endpoint}`) |
| **Model IDs** | anthropic.claude-haiku-4-5 | anthropic.claude-haiku-4-5-20251001-v1:0 (with a `us.` or `global.` inference profile prefix) | claude-haiku-4-5 |
| **SDK client** | `AnthropicBedrockMantle` | `AnthropicBedrock` / Bedrock SDK | Platform-specific client (see [Install an SDK](https://platform.claude.com/docs/en/build-with-claude/claude-platform-on-aws#install-an-sdk)), in beta |
| **SDK package** | `anthropic[bedrock]` (typescript: `@anthropic-ai/bedrock-sdk`; csharp: `Anthropic.Bedrock`; go: `github.com/anthropics/anthropic-sdk-go/v2/bedrock`; java: `com.anthropic:anthropic-java-bedrock`; php: `anthropic-ai/sdk`; ruby: `anthropic`; rust: `anthropic --features bedrock`) | `anthropic[bedrock]` (typescript: `@anthropic-ai/bedrock-sdk`; csharp: `Anthropic.Bedrock`; go: `github.com/anthropics/anthropic-sdk-go/bedrock`; java: `com.anthropic:anthropic-java-bedrock`; php: `anthropic-ai/sdk`; ruby: `anthropic`; rust: `anthropic --features bedrock`), or the AWS SDK | `anthropic[aws]` (typescript: `@anthropic-ai/aws-sdk`; csharp: `Anthropic.Aws`; go: `github.com/anthropics/anthropic-sdk-go/v2/aws`; java: `com.anthropic:anthropic-java-aws`; php: `anthropic-ai/sdk`; ruby: `anthropic`; rust: `anthropic --features aws`) (see [Install an SDK](https://platform.claude.com/docs/en/build-with-claude/claude-platform-on-aws#install-an-sdk)) |
| **SigV4 service name and IAM action namespace** | `bedrock-mantle` | `bedrock` | `aws-external-anthropic`, plus two STS actions (see [IAM policies](https://platform.claude.com/docs/en/build-with-claude/claude-platform-on-aws#iam-policies)) |
| **API key, if you use one** | Amazon Bedrock API key | Amazon Bedrock API key | A new [Claude Platform on AWS API key](https://platform.claude.com/docs/en/build-with-claude/claude-platform-on-aws#api-key-authentication), plus the IAM permissions to use it |
| **Streaming format** | SSE | AWS EventStream | SSE (same as Claude API) |
| **Workspace header** | Not applicable | Not applicable | `anthropic-workspace-id`, required on inference and resource requests |
| **Region availability** | See [Amazon Bedrock regions](https://docs.aws.amazon.com/bedrock/latest/userguide/bedrock-regions.html) | See [Amazon Bedrock regions](https://docs.aws.amazon.com/bedrock/latest/userguide/bedrock-regions.html) | All AWS commercial regions |
| **Anthropic organization** | None required | None required | New organization created at sign-up. Existing organizations can’t be converted (see [Moving from an existing Anthropic organization](https://platform.claude.com/docs/en/build-with-claude/claude-platform-on-aws#moving-from-an-existing-anthropic-organization)) |

If you’re on Claude in Amazon Bedrock, the request body format is already the Messages API. The changes are the base URL, SigV4 service name, model IDs, and the added `anthropic-workspace-id` header. If you’re on the InvokeModel or Converse API, you’ll also rewrite the request and response shapes to the Messages API format. See [Claude on Amazon Bedrock (`bedrock-runtime`)](https://platform.claude.com/docs/en/build-with-claude/claude-on-amazon-bedrock-legacy) for the request-shape mapping.

### What you gain

* Typically same-day access to new models and features (see [feature limitations](https://platform.claude.com/docs/en/build-with-claude/claude-platform-on-aws#features-not-supported))
* Agent Skills for document generation (PowerPoint, Excel, Word, PDF)
* Code execution in Anthropic’s managed sandbox
* More Claude API beta features, through the `anthropic-beta` header (see [feature limitations](https://platform.claude.com/docs/en/build-with-claude/claude-platform-on-aws#features-not-supported))
* Claude Console for quota visibility and usage analytics
* Direct Anthropic support

### What stays the same

* AWS IAM with SigV4 as an authentication method
* AWS as the invoicing party. The billing channel changes from native AWS service to AWS Marketplace (see [Commercial considerations](https://platform.claude.com/docs/en/build-with-claude/claude-platform-on-aws#commercial-considerations)).
* AWS commitment retirement

### Migration pitfalls

Before your first request, [enable outbound web identity federation](https://platform.claude.com/docs/en/build-with-claude/claude-platform-on-aws#enable-outbound-web-identity-federation) once for each AWS account that hasn’t used Claude Platform on AWS. Without it, every request fails with a federation error. Bedrock doesn’t require this step.

<Warning>
  **Zero Data Retention (ZDR) is opt-in on Claude Platform on AWS.** Before migrating production workloads that depend on data-retention guarantees, confirm that ZDR is enabled for your organization and [applies to the models you use](https://platform.claude.com/docs/en/build-with-claude/claude-platform-on-aws#data-retention).
</Warning>

The two platforms handle your data differently:

* **Bedrock:** AWS is the data processor and Anthropic does not retain inference inputs or outputs. Anthropic’s ZDR program does not apply there.
* **Claude Platform on AWS:** Anthropic processes inference data as an independent data processor. ZDR follows the first-party Claude API policy: it is available on request through your Anthropic account representative.

The data retention requirement for Covered Models applies on both platforms. To learn where each platform keeps that data, see [Model-specific data retention requirements](https://platform.claude.com/docs/en/manage-claude/api-and-data-retention#model-specific-data-retention-requirements).

### Commercial considerations

* **Anthropic terms of service:** Using Claude Platform on AWS requires accepting Anthropic’s Commercial Terms of Service and Usage Policy. If your organization hasn’t already accepted these (for example, if you’ve only used Claude through Bedrock), you’re prompted during account setup. See [Set up your account](https://platform.claude.com/docs/en/build-with-claude/claude-platform-on-aws#set-up-your-account).
* **Discounts and private offers:** Negotiated discounts and AWS Marketplace private offers don’t transfer automatically between Bedrock and Claude Platform on AWS. Work with your Anthropic account representative to set up commercial terms for Claude Platform on AWS.

## IAM policies

Claude Platform on AWS integrates with AWS IAM for access control. You grant or deny access to specific API actions on specific workspaces using standard IAM policy syntax.

The SigV4 service name and IAM action namespace is `aws-external-anthropic`. Actions follow the pattern `aws-external-anthropic:<Action>` (for example, `aws-external-anthropic:CreateInference`).

Every principal that calls the API, with SigV4 or an API key, also needs permission for two AWS STS actions: `sts:GetWebIdentityToken` and `sts:TagGetWebIdentityToken`. The Claude Platform on AWS gateway calls STS as that principal to get a JWT it forwards to Anthropic (see [Enable outbound web identity federation](https://platform.claude.com/docs/en/build-with-claude/claude-platform-on-aws#enable-outbound-web-identity-federation)). If either permission is missing, requests fail with a 403 `permission_error` whose message names the denied action, even when the `aws-external-anthropic` actions are granted.

If the principal has the `AnthropicFullAccess`, `AnthropicLimitedAccess`, or `AnthropicReadOnlyAccess` AWS managed policy, or administrator access, it already has both actions. A custom policy must grant them, as the following example does. The example allows `sts:GetWebIdentityToken` only when the gateway makes the call and names one of Anthropic’s two audiences, as those managed policies do.

### Example: deny batch inference

The following policy allows real-time inference while blocking batch processing:

```json
{
  "Version": "2012-10-17",
  "Statement": [
    {
      "Effect": "Allow",
      "Action": [
        "aws-external-anthropic:CreateInference",
        "aws-external-anthropic:CountTokens",
        "aws-external-anthropic:GetModel",
        "aws-external-anthropic:ListModels",
        "aws-external-anthropic:GetWorkspace"
      ],
      "Resource": "arn:aws:aws-external-anthropic:*:*:workspace/*"
    },
    {
      "Effect": "Allow",
      "Action": ["aws-external-anthropic:ListWorkspaces", "sts:TagGetWebIdentityToken"],
      "Resource": "*"
    },
    {
      "Effect": "Allow",
      "Action": "sts:GetWebIdentityToken",
      "Resource": "*",
      "Condition": {
        "ForAnyValue:StringEquals": {
          "sts:IdentityTokenAudience": [
            "https://api.anthropic.com",
            "https://platform.claude.com"
          ]
        },
        "StringEquals": {
          "aws:CalledViaLast": "aws-external-anthropic.amazonaws.com"
        }
      }
    },
    {
      "Effect": "Deny",
      "Action": [
        "aws-external-anthropic:CreateBatchInference",
        "aws-external-anthropic:GetBatchInference",
        "aws-external-anthropic:ListBatchInferences"
      ],
      "Resource": "*"
    }
  ]
}
```

The `GetBatchInference` action authorizes both the batch metadata route and the batch results route. Denying it blocks both reads. For a Deny-only policy suitable for ZDR-sensitive workloads, see [Feature lockdown for a ZDR-sensitive workspace](https://platform.claude.com/docs/en/api/claude-platform-on-aws-iam-actions#feature-lockdown-for-a-zdr-sensitive-workspace).

<Note>
  `ListWorkspaces` is account-scoped, so it appears in a separate Allow statement with `"Resource": "*"`. Specifying a workspace ARN on an account-scoped action has no effect (see [Provisioning automation](https://platform.claude.com/docs/en/api/claude-platform-on-aws-iam-actions#provisioning-automation)).

  This policy assumes AWS SigV4 authentication. If the principal authenticates with an API key, also add `aws-external-anthropic:CallWithBearerToken` to the `"Resource": "*"` Allow statement that holds `ListWorkspaces`. `CallWithBearerToken` is a route-less authentication-layer action that does not bind to a workspace ARN. See [Per-customer workspace isolation](https://platform.claude.com/docs/en/api/claude-platform-on-aws-iam-actions#per-customer-workspace-isolation) for a policy that grants it.
</Note>

### Managed policies

AWS provides five managed policies (`AnthropicFullAccess`, `AnthropicReadOnlyAccess`, `AnthropicInferenceAccess`, `AnthropicLimitedAccess`, and `AnthropicSelfHostedEnvironmentAccess`) for common access patterns. For the actions each policy grants, see [Managed policies](https://platform.claude.com/docs/en/api/claude-platform-on-aws-iam-actions#managed-policies) in IAM actions for Claude Platform on AWS. The same page has the complete list of IAM actions, the route-to-action mapping, and additional policy examples.

## Next steps

<CardGroup cols={2}>
  <Card title="Features overview" icon="stack" href="https://platform.claude.com/docs/en/build-with-claude/overview">
    Explore Claude’s advanced features and capabilities.
  </Card>

  <Card title="Pricing" icon="chart" href="https://platform.claude.com/docs/en/about-claude/pricing#claude-platform-on-aws-pricing">
    Learn about Claude Platform on AWS pricing and Claude Consumption Unit rates.
  </Card>

  <Card title="Model deprecations" icon="arrow-clockwise" href="https://platform.claude.com/docs/en/about-claude/model-deprecations">
    As safer and more capable models launch, Anthropic regularly retires older ones. See all API deprecations, along with recommended replacements.
  </Card>
</CardGroup>

## Additional resources

<CardGroup cols={2}>
  <Card title="Claude Console" icon="browser" href="https://platform.claude.com/">
    View usage, cost, and workspaces in the Claude Console. Sign in through the AWS Console.
  </Card>

  <Card title="Claude in Amazon Bedrock (bedrock-mantle)" icon="cloud" href="https://platform.claude.com/docs/en/build-with-claude/claude-in-amazon-bedrock">
    Use AWS-operated Claude if you need AWS as the sole data processor.
  </Card>

  <Card title="AWS Marketplace" icon="coins" href="https://aws.amazon.com/marketplace">
    Manage your AWS Marketplace subscription and billing.
  </Card>
</CardGroup>
